---
title: List remote sessions
url: https://platform.claude.com/docs/en/api/compliance/apps/sessions/remote/list
---

# List remote sessions

**GET** `/v1/compliance/apps/sessions/remote`

List remote sessions (Cowork sessions that run in Anthropic-managed
cloud environments) across the organizations the key may read.

Each entry carries session metadata only; retrieve a session's
transcript from the messages endpoint. By default the list spans every
such organization; pass up to 500 `organization_ids[]` values to
narrow it. Pass 1 to 10 `user_ids[]` values to scope the
list to specific users: that filter matches the session's owning user,
so agent-owned sessions are excluded whenever it is set. Bound results
in time with the `created_at` range parameters (`created_at.gte`,
`created_at.gt`, `created_at.lt`, `created_at.lte`; RFC 3339). To list
the sessions with transcript activity since a time, use
`order_by=updated_at` with `updated_at.gte` or `updated_at.gt`.

Results are sorted newest first by `created_at`, or, with
`order_by=updated_at`, least recently active first, with at most `limit`
sessions per page (default 100, maximum 500). Pagination is
forward-only: pass the response's `next_page` value back as `page` to
retrieve the next page, and stop when `next_page` is null.

Returns 403 with the `error_code` `organization_compliance_restricted` in
`error.details` when an organization the request covers, or the key's own
organization, has compliance settings that do not allow its remote
sessions to be listed through the Compliance API. No sessions are
returned, and the error does not say which organization it is.

## Query parameters

- `created_at: optional object`

  - `gt: optional string`

    Filter remote sessions created after this time (RFC 3339 format). See `created_at.gte` for polling advice.

    format: date-time

  - `gte: optional string`

    Filter remote sessions created at or after this time (RFC 3339 format). A session can join the list some time after its `created_at`, behind sessions already returned, so when polling, start each window well before the previous poll began and deduplicate by `id`. An overlap does not cover every such session; omit the time filters to list those too.

    format: date-time

  - `lt: optional string`

    Filter remote sessions created before this time (RFC 3339 format)

    format: date-time

  - `lte: optional string`

    Filter remote sessions created at or before this time (RFC 3339 format)

    format: date-time

- `limit: optional number`

  Maximum results (default: 100, max: 500)

  default: 100, minimum: 1, maximum: 500

- `order_by: optional "created_at" or "updated_at"`

  Sort key. `created_at` (default) lists the newest sessions first. `updated_at` lists the least recently active first. It requires `updated_at.gte` or `updated_at.gt` on every page, within the last 30 days on the first, and allows no other filter except `organization_ids[]`.

  default: created_at

  - `"created_at"`

  - `"updated_at"`

- `"organization_ids[]": optional array of string`

  Filter to specific child organization identifiers. Omit to enumerate every child organization the key may read.

  maxItems: 500

- `page: optional string`

  Opaque pagination token from a previous response's `next_page` field. Pass this to retrieve the next page of results. Clients should treat this value as an opaque string and not attempt to parse or interpret its contents, as the format may change without notice.

- `"project_ids[]": optional array of string`

  Filter to the sessions of up to 10 projects. Takes only the ID of a project whose `is_coordinated` is true; any other project's ID is a 400. Also a 400 when the projects hold more than 5,000 sessions between them. Requires exactly one organization; cannot be combined with `user_ids[]`.

  maxItems: 10

- `updated_at: optional object`

  - `gt: optional string`

    Filter to sessions with transcript activity after this time, or shortly before it (RFC 3339 format). Requires `order_by=updated_at`.

    format: date-time

  - `gte: optional string`

    Filter to sessions with transcript activity at or after this time, or shortly before it (RFC 3339 format). Requires `order_by=updated_at`.

    format: date-time

- `"user_ids[]": optional array of string`

  Filter to sessions owned by specific users (max 10 per request). Agent-owned sessions are excluded when this filter is set.

  maxItems: 10

## Headers

- `"anthropic-version": string`

  The version of the Claude API to use. Send an available version on every request. A request that sends any other value, including an empty one, returns a 400 error. This endpoint treats a request that omits this header as version `2023-06-01`; some other Compliance API endpoints return a 400 error instead.

  See [API versions](https://platform.claude.com/docs/en/api/versioning?sdk=http) for the available versions.

- `"x-api-key": optional string`

## Returns

- `data: array of object`

  - `id: string`

    Remote session identifier

  - `agent_id: string or null`

    Identifier of the automated agent that owns the session. Null for user-owned sessions. At most one of `user` and `agent_id` is set.

  - `claude_project_id: string or null`

    ID of the project the session is bound to, as the projects endpoints return it. Null when the session has no project binding.

  - `created_at: string`

    When the session was created (RFC 3339, UTC)

    format: date-time

  - `organization_uuid: string`

    UUID of the organization the session belongs to

  - `product_surface: string or null`

    The Claude product the session was created from. Currently `cowork_remote`, for Cowork sessions started on claude.ai web or mobile, `claude_tag`, for Claude Tag sessions started in Slack, `claude_in_slack_legacy`, for sessions of the earlier Claude in Slack app, and `claude_projects`, for the sessions of a project whose `is_coordinated` is true. More values will appear as other surfaces launch, so treat any unrecognized value as an unclassified surface rather than an error. Null for sessions created before this field was recorded, for surfaces that do not stamp it, and for unrecognized tag values.

  - `scheduled_task_id: string or null`

    ID of the scheduled task whose run started the session, prefixed `trig_`. The task may no longer exist. Null when no task is recorded, even if a task started or ran in the session.

  - `scheduled_task_trigger: "api" or "github_event" or "on_demand" or "scheduled" or null`

    What started the scheduled task's run that created the session: its schedule (`scheduled`), a GitHub event (`github_event`), a call to the task's endpoint (`api`) or a request to run it now (`on_demand`). More values may be added. Set only on sessions returned as the user's chat. Null when not known, and always on the list endpoint.

    - `"api"`

    - `"github_event"`

    - `"on_demand"`

    - `"scheduled"`

  - `slack: object or null`

    A Claude Tag session's Slack conversation: the thread, channel or direct message that the session serves now, or null while that is a thread with no first message yet; otherwise the most recent thread that it served; otherwise the whole channel that it was created for. A whole direct message is not named once its session stops serving it. Null for a session whose `product_surface` is not `claude_tag`, for every session while the list is not narrowed to the products that it serves, and where no conversation is recorded, so null does not show that the session served none. It can change, or become null, while the session exists, and that alone does not move `updated_at`. Always null on the messages endpoint.

    - `channel_id: string`

      Slack's identifier of the channel, e.g. `C0456EFGH`, or of the direct message, e.g. `D0789JKLM`.

    - `thread_id: string or null`

      Slack's identifier of the thread: the `ts` of its first message, e.g. `1700000000.000100`, which Slack and the Activity Feed name `thread_ts`. It is unique only within `channel_id`. Null when the conversation is a whole channel or direct message.

    - `workspace_id: string or null`

      Slack's identifier of the workspace, e.g. `T0123ABCD`, or of the Slack Enterprise Grid, e.g. `E0123ABCD`, where the conversation is recorded under the Grid and not one of its workspaces. Some older workspace identifiers also begin with `E`. Null when neither is recorded.

  - `started_by_user: object or null`

    The user who initiated an agent-owned session (for example, by mentioning Claude in Slack or via a scheduled trigger). Null for user-owned sessions — where the session's `user` started it — and for agent sessions with no human initiator. For initiators no longer a member of an organization the key may read, the object is populated with `email_address` null.

    - `id: string`

      User identifier

    - `email_address: string or null`

      User's email address. Null when the user is no longer a member of an organization the key may read — `id` remains set so attribution is preserved. The messages endpoint does not resolve email addresses; this field is always null there.

  - `status: string`

    Session lifecycle state. One of `active`, `paused`, `archived`, or `failed` — the lifecycle states the owning product surface exposes — plus `pending`, a brief transient state that resolves before any transcript content exists. The list endpoint includes `pending`; the messages endpoint returns 404 for it. Deleted sessions are not returned on either endpoint. Treat unrecognized values as an unknown state rather than an error.

  - `tags: map[string]`

    The tags set on the session itself, as each tag key's text mapped to its value's text. Empty when the session has no tags, while it is in a project, or when its tags aren't served. It can also be empty for a session stored under a customer-managed key, or if the organization's data is kept for a limited time, so empty doesn't always mean that the session has no tags.

  - `updated_at: string`

    When the session was last modified (RFC 3339, UTC)

    format: date-time

  - `user: object or null`

    The user who owns the session. Null for sessions owned by an automated agent rather than a user. At most one of `user` and `agent_id` is set. For users no longer a member of an organization the key may read, the object is populated with `email_address` null.

    - `id: string`

      User identifier

    - `email_address: string or null`

      User's email address. Null when the user is no longer a member of an organization the key may read — `id` remains set so attribution is preserved. The messages endpoint does not resolve email addresses; this field is always null there.

- `next_page: string or null`

  Opaque page token; pass as `page` to retrieve the next page. Null when no rows exist after this page. Treat this value as opaque; do not parse or store it long-term, as the format may change without notice.

## Example

```bash
curl https://api.anthropic.com/v1/compliance/apps/sessions/remote \
    -H 'anthropic-version: 2026-10-21' \
    -H "Authorization: Bearer $ANTHROPIC_COMPLIANCE_API_KEY"
```

### Response (200)

```json
{
  "data": [
    {
      "id": "cse_01A0000000000000000000000",
      "organization_uuid": "00000000-0000-0000-0000-000000000000",
      "user": {
        "id": "user_01A0000000000000000000000",
        "email_address": "user@example.com"
      },
      "status": "active",
      "created_at": "2026-01-02T03:04:05.000000Z",
      "updated_at": "2026-01-02T03:04:05.000000Z",
      "product_surface": "cowork_remote",
      "claude_project_id": "claude_proj_01Nm7PqRsTuVwXyZaBcDeFgH",
      "scheduled_task_id": "trig_01A0000000000000000000000"
    }
  ],
  "next_page": "page_AAE..."
}
```