---
title: Local
url: https://platform.claude.com/docs/en/api/compliance/apps/sessions/local
---

# Local

## List local sessions

**GET** `/v1/compliance/apps/sessions/local`

List local sessions across the organizations the key may read.

Results are ordered by `created_at` descending. Pagination is
forward-only via `next_page`; there is no reverse cursor.

### Query parameters

- `created_at: optional object`

  - `gt: optional string`

    Only return sessions whose first inference call is strictly after this time (RFC 3339; a UTC offset is required).

    format: date-time

  - `gte: optional string`

    Only return sessions whose first inference call is at or after this time (RFC 3339; a UTC offset is required).

    format: date-time

  - `lt: optional string`

    Only return sessions whose first inference call is strictly before this time (RFC 3339; a UTC offset is required).

    format: date-time

  - `lte: optional string`

    Only return sessions whose first inference call is at or before this time (RFC 3339; a UTC offset is required).

    format: date-time

- `limit: optional number`

  Maximum results (default: 100, max: 500)

  default: 100, minimum: 1, maximum: 500

- `page: optional string`

  Opaque pagination token from a previous response's `next_page` field. Pass this to retrieve the next page of results. Clients should treat this value as an opaque string and not attempt to parse or interpret its contents, as the format may change without notice.

- `updated_at: optional object`

  - `gte: optional string`

    Only return sessions whose last inference call is at or after this time (RFC 3339; a UTC offset is required). Combines with the `created_at` filters and does not change the ordering or pagination. Use it to poll for sessions that have been active since a previous pass — a session that becomes active later can only enter the result, never leave it.

    format: date-time

### Headers

- `"anthropic-version": string`

  The version of the Claude API to use. Send an available version on every request. A request that sends any other value, including an empty one, returns a 400 error. This endpoint treats a request that omits this header as version `2023-06-01`; some other Compliance API endpoints return a 400 error instead.

  See [API versions](https://platform.claude.com/docs/en/api/versioning?sdk=http) for the available versions.

- `"x-api-key": optional string`

### Returns

- `data: array of object`

  Page of local sessions, ordered by `created_at` descending; ties are broken by a fixed server-side order. `updated_at` never participates in the ordering; the `updated_at.gte` query parameter filters on it without changing the order or the pagination cursor.

  - `type: "compliance_local_session"`

    default: compliance_local_session

  - `id: string`

    Local session identifier, prefixed `clls_`. Unique within the parent organization. Treat as an opaque string; the format may change without notice.

  - `created_at: string`

    Timestamp of the session's first retained inference call (RFC 3339, UTC). When a session's activity spans the child organization's retention boundary, calls older than the boundary are no longer reflected, so this value is the timestamp of the earliest retained call: always strictly after the boundary, never the boundary itself.

    format: date-time

  - `organization_uuid: string`

    UUID of the child organization the session belongs to

  - `product_surface: string or null`

    The product the session ran in: `cowork` (Cowork in Claude Desktop on the user's machine); `claude_code` (Claude Code); `claude_science` (Claude Science); `claude_in_chrome` (the Claude in Chrome browser extension's built-in chat); `office_agents/excel`, `office_agents/powerpoint`, `office_agents/word` or `office_agents/outlook` (Claude for Microsoft 365, by app); `office_agents/google_docs`, `office_agents/google_sheets` or `office_agents/google_slides` (the Claude add-ins for Google Docs, Google Sheets, and Google Slides, by app); or `office_agents` alone (Claude for Microsoft 365 or one of the Google add-ins, app not identified). New values appear as coverage expands; treat unrecognized values as opaque. `null` when the surface was not recorded.

  - `tags: map[string]`

    The tags that the session's latest retained inference call was sent with, as each tag key's text mapped to its value's text. A tag change shows after the session's next call. Empty when that call had no tags, such as one made in a project, or when the organization's tags aren't served.

  - `truncated: boolean`

    True when the session has more inference calls than the service can return for one session (100,000). The messages endpoint then returns only the session's earliest calls, up to that many, and ends before the session does; `updated_at` is a lower bound on the latest call and can differ between the list and retrieve endpoints. False for every session within that bound.

    default: false

  - `updated_at: string`

    Timestamp of the session's last retained inference call (RFC 3339, UTC). Always at or after `created_at`. When a session's activity spans the child organization's retention boundary, calls older than the boundary are no longer reflected — but because retention removes only the oldest calls, this value (unlike `created_at`) is unaffected until the entire session has aged out. On the list endpoint this value is a lower bound: for a session still active at a page boundary or the upper end of a `created_at` window it can momentarily lag the session's true last activity. Retrieving the session, or its messages, always reflects the exact latest retained call.

    format: date-time

  - `user: object`

    The authenticated user at the time of the session. Always set; `user.id` is always populated. `user.email_address` is null when the user's account has been deleted or the user is no longer a member of an organization the key may read.

    - `id: string`

      User identifier (tagged ID, prefixed `user_`). Always set, so attribution survives after the user's account is deleted or the user leaves the organizations the key may read.

    - `email_address: string or null`

      User's email address. Null when the user's account has been deleted or the user is no longer a member of an organization the key may read. The messages endpoint does not resolve email addresses; this field is always null there.

  - `workspace_id: string or null`

    Workspace identifier (tagged ID, prefixed `wrkspc_`). Null for sessions not attributed to a workspace.

- `next_page: string or null`

  Opaque pagination cursor (prefixed `page_`) for the next page. Null when there is no further page. Treat as an opaque string; the format may change without notice.

### Example

```bash
curl https://api.anthropic.com/v1/compliance/apps/sessions/local \
    -H 'anthropic-version: 2026-10-21' \
    -H "Authorization: Bearer $ANTHROPIC_COMPLIANCE_API_KEY"
```

#### Response (200)

```json
{
  "data": [
    {
      "type": "compliance_local_session",
      "id": "clls_eyJ2IjoxLCJvIjoiOWEx…",
      "organization_uuid": "9a1e0000-0000-0000-0000-000000000000",
      "workspace_id": "wrkspc_01SvYKoWVRVHoEbwESNvzYdR",
      "user": {
        "id": "user_01GpKpLmNoPqRsTuVwXyZaBc",
        "email_address": "engineer@example.com"
      },
      "product_surface": "cowork",
      "created_at": "2026-07-09T14:02:11Z",
      "updated_at": "2026-07-09T15:47:33Z"
    }
  ]
}
```

## Retrieve a local session

**GET** `/v1/compliance/apps/sessions/local/{local_session_id}`

Retrieve one local session.

The response is the same session object the list endpoint returns,
with `user.email_address` resolved the same way. Retention is
enforced when the response is served: a session whose every
inference call has aged out returns 404.

### Path parameters

- `local_session_id: string`

### Headers

- `"anthropic-version": string`

  The version of the Claude API to use. Send an available version on every request. A request that sends any other value, including an empty one, returns a 400 error. This endpoint treats a request that omits this header as version `2023-06-01`; some other Compliance API endpoints return a 400 error instead.

  See [API versions](https://platform.claude.com/docs/en/api/versioning?sdk=http) for the available versions.

- `"x-api-key": optional string`

### Returns

- `type: "compliance_local_session"`

  default: compliance_local_session

- `id: string`

  Local session identifier, prefixed `clls_`. Unique within the parent organization. Treat as an opaque string; the format may change without notice.

- `created_at: string`

  Timestamp of the session's first retained inference call (RFC 3339, UTC). When a session's activity spans the child organization's retention boundary, calls older than the boundary are no longer reflected, so this value is the timestamp of the earliest retained call: always strictly after the boundary, never the boundary itself.

  format: date-time

- `organization_uuid: string`

  UUID of the child organization the session belongs to

- `product_surface: string or null`

  The product the session ran in: `cowork` (Cowork in Claude Desktop on the user's machine); `claude_code` (Claude Code); `claude_science` (Claude Science); `claude_in_chrome` (the Claude in Chrome browser extension's built-in chat); `office_agents/excel`, `office_agents/powerpoint`, `office_agents/word` or `office_agents/outlook` (Claude for Microsoft 365, by app); `office_agents/google_docs`, `office_agents/google_sheets` or `office_agents/google_slides` (the Claude add-ins for Google Docs, Google Sheets, and Google Slides, by app); or `office_agents` alone (Claude for Microsoft 365 or one of the Google add-ins, app not identified). New values appear as coverage expands; treat unrecognized values as opaque. `null` when the surface was not recorded.

- `tags: map[string]`

  The tags that the session's latest retained inference call was sent with, as each tag key's text mapped to its value's text. A tag change shows after the session's next call. Empty when that call had no tags, such as one made in a project, or when the organization's tags aren't served.

- `truncated: boolean`

  True when the session has more inference calls than the service can return for one session (100,000). The messages endpoint then returns only the session's earliest calls, up to that many, and ends before the session does; `updated_at` is a lower bound on the latest call and can differ between the list and retrieve endpoints. False for every session within that bound.

  default: false

- `updated_at: string`

  Timestamp of the session's last retained inference call (RFC 3339, UTC). Always at or after `created_at`. When a session's activity spans the child organization's retention boundary, calls older than the boundary are no longer reflected — but because retention removes only the oldest calls, this value (unlike `created_at`) is unaffected until the entire session has aged out. On the list endpoint this value is a lower bound: for a session still active at a page boundary or the upper end of a `created_at` window it can momentarily lag the session's true last activity. Retrieving the session, or its messages, always reflects the exact latest retained call.

  format: date-time

- `user: object`

  The authenticated user at the time of the session. Always set; `user.id` is always populated. `user.email_address` is null when the user's account has been deleted or the user is no longer a member of an organization the key may read.

  - `id: string`

    User identifier (tagged ID, prefixed `user_`). Always set, so attribution survives after the user's account is deleted or the user leaves the organizations the key may read.

  - `email_address: string or null`

    User's email address. Null when the user's account has been deleted or the user is no longer a member of an organization the key may read. The messages endpoint does not resolve email addresses; this field is always null there.

- `workspace_id: string or null`

  Workspace identifier (tagged ID, prefixed `wrkspc_`). Null for sessions not attributed to a workspace.

### Example

```bash
curl https://api.anthropic.com/v1/compliance/apps/sessions/local/$LOCAL_SESSION_ID \
    -H 'anthropic-version: 2026-10-21' \
    -H "Authorization: Bearer $ANTHROPIC_COMPLIANCE_API_KEY"
```

#### Response (200)

```json
{
  "type": "compliance_local_session",
  "id": "clls_eyJ2IjoxLCJvIjoiOWEx…",
  "organization_uuid": "9a1e0000-0000-0000-0000-000000000000",
  "workspace_id": "wrkspc_01SvYKoWVRVHoEbwESNvzYdR",
  "user": {
    "id": "user_01GpKpLmNoPqRsTuVwXyZaBc",
    "email_address": "engineer@example.com"
  },
  "product_surface": "cowork",
  "created_at": "2026-07-09T14:02:11Z",
  "updated_at": "2026-07-09T15:47:33Z"
}
```

## Domain types

### Local Retrieve Response

- `LocalRetrieveResponse object`

  A session that a user ran on their own computer in a Claude app while
  signed in with their organization account.

  - `type: "compliance_local_session"`

    default: compliance_local_session

  - `id: string`

    Local session identifier, prefixed `clls_`. Unique within the parent organization. Treat as an opaque string; the format may change without notice.

  - `created_at: string`

    Timestamp of the session's first retained inference call (RFC 3339, UTC). When a session's activity spans the child organization's retention boundary, calls older than the boundary are no longer reflected, so this value is the timestamp of the earliest retained call: always strictly after the boundary, never the boundary itself.

    format: date-time

  - `organization_uuid: string`

    UUID of the child organization the session belongs to

  - `product_surface: string or null`

    The product the session ran in: `cowork` (Cowork in Claude Desktop on the user's machine); `claude_code` (Claude Code); `claude_science` (Claude Science); `claude_in_chrome` (the Claude in Chrome browser extension's built-in chat); `office_agents/excel`, `office_agents/powerpoint`, `office_agents/word` or `office_agents/outlook` (Claude for Microsoft 365, by app); `office_agents/google_docs`, `office_agents/google_sheets` or `office_agents/google_slides` (the Claude add-ins for Google Docs, Google Sheets, and Google Slides, by app); or `office_agents` alone (Claude for Microsoft 365 or one of the Google add-ins, app not identified). New values appear as coverage expands; treat unrecognized values as opaque. `null` when the surface was not recorded.

  - `tags: map[string]`

    The tags that the session's latest retained inference call was sent with, as each tag key's text mapped to its value's text. A tag change shows after the session's next call. Empty when that call had no tags, such as one made in a project, or when the organization's tags aren't served.

  - `truncated: boolean`

    True when the session has more inference calls than the service can return for one session (100,000). The messages endpoint then returns only the session's earliest calls, up to that many, and ends before the session does; `updated_at` is a lower bound on the latest call and can differ between the list and retrieve endpoints. False for every session within that bound.

    default: false

  - `updated_at: string`

    Timestamp of the session's last retained inference call (RFC 3339, UTC). Always at or after `created_at`. When a session's activity spans the child organization's retention boundary, calls older than the boundary are no longer reflected — but because retention removes only the oldest calls, this value (unlike `created_at`) is unaffected until the entire session has aged out. On the list endpoint this value is a lower bound: for a session still active at a page boundary or the upper end of a `created_at` window it can momentarily lag the session's true last activity. Retrieving the session, or its messages, always reflects the exact latest retained call.

    format: date-time

  - `user: object`

    The authenticated user at the time of the session. Always set; `user.id` is always populated. `user.email_address` is null when the user's account has been deleted or the user is no longer a member of an organization the key may read.

    - `id: string`

      User identifier (tagged ID, prefixed `user_`). Always set, so attribution survives after the user's account is deleted or the user leaves the organizations the key may read.

    - `email_address: string or null`

      User's email address. Null when the user's account has been deleted or the user is no longer a member of an organization the key may read. The messages endpoint does not resolve email addresses; this field is always null there.

  - `workspace_id: string or null`

    Workspace identifier (tagged ID, prefixed `wrkspc_`). Null for sessions not attributed to a workspace.

### Local List Response

- `LocalListResponse object`

  A session that a user ran on their own computer in a Claude app while
  signed in with their organization account.

  - `type: "compliance_local_session"`

    default: compliance_local_session

  - `id: string`

    Local session identifier, prefixed `clls_`. Unique within the parent organization. Treat as an opaque string; the format may change without notice.

  - `created_at: string`

    Timestamp of the session's first retained inference call (RFC 3339, UTC). When a session's activity spans the child organization's retention boundary, calls older than the boundary are no longer reflected, so this value is the timestamp of the earliest retained call: always strictly after the boundary, never the boundary itself.

    format: date-time

  - `organization_uuid: string`

    UUID of the child organization the session belongs to

  - `product_surface: string or null`

    The product the session ran in: `cowork` (Cowork in Claude Desktop on the user's machine); `claude_code` (Claude Code); `claude_science` (Claude Science); `claude_in_chrome` (the Claude in Chrome browser extension's built-in chat); `office_agents/excel`, `office_agents/powerpoint`, `office_agents/word` or `office_agents/outlook` (Claude for Microsoft 365, by app); `office_agents/google_docs`, `office_agents/google_sheets` or `office_agents/google_slides` (the Claude add-ins for Google Docs, Google Sheets, and Google Slides, by app); or `office_agents` alone (Claude for Microsoft 365 or one of the Google add-ins, app not identified). New values appear as coverage expands; treat unrecognized values as opaque. `null` when the surface was not recorded.

  - `tags: map[string]`

    The tags that the session's latest retained inference call was sent with, as each tag key's text mapped to its value's text. A tag change shows after the session's next call. Empty when that call had no tags, such as one made in a project, or when the organization's tags aren't served.

  - `truncated: boolean`

    True when the session has more inference calls than the service can return for one session (100,000). The messages endpoint then returns only the session's earliest calls, up to that many, and ends before the session does; `updated_at` is a lower bound on the latest call and can differ between the list and retrieve endpoints. False for every session within that bound.

    default: false

  - `updated_at: string`

    Timestamp of the session's last retained inference call (RFC 3339, UTC). Always at or after `created_at`. When a session's activity spans the child organization's retention boundary, calls older than the boundary are no longer reflected — but because retention removes only the oldest calls, this value (unlike `created_at`) is unaffected until the entire session has aged out. On the list endpoint this value is a lower bound: for a session still active at a page boundary or the upper end of a `created_at` window it can momentarily lag the session's true last activity. Retrieving the session, or its messages, always reflects the exact latest retained call.

    format: date-time

  - `user: object`

    The authenticated user at the time of the session. Always set; `user.id` is always populated. `user.email_address` is null when the user's account has been deleted or the user is no longer a member of an organization the key may read.

    - `id: string`

      User identifier (tagged ID, prefixed `user_`). Always set, so attribution survives after the user's account is deleted or the user leaves the organizations the key may read.

    - `email_address: string or null`

      User's email address. Null when the user's account has been deleted or the user is no longer a member of an organization the key may read. The messages endpoint does not resolve email addresses; this field is always null there.

  - `workspace_id: string or null`

    Workspace identifier (tagged ID, prefixed `wrkspc_`). Null for sessions not attributed to a workspace.

## Local › Messages

### Retrieve local session messages

**GET** `/v1/compliance/apps/sessions/local/{local_session_id}/messages`

Read one local session's transcript, oldest-first by default.

Retention is enforced read-side: turns at or before the child
organization's retention boundary are never returned; a session
that straddles the boundary carries one leading
`content_unavailable` placeholder (`reason: "retention_elapsed"`)
in their place. The boundary is pinned on the walk's first page and
honored for 24 hours: a cursor older than that is rejected with an
explicit 400; restart the walk to read under the current boundary.

On a very large session, some pages are too large to read and return a
400; retrying does not help. If the request used `order=desc`, read the
session oldest first from its first page instead (omit `order` and
`page`, then follow `next_page`). Rarely, an oldest-first page returns
this 400 too; contact Anthropic support and quote the `request-id`
response header.

#### Path parameters

- `local_session_id: string`

#### Query parameters

- `limit: optional number`

  Maximum results (default: 100, max: 1000)

  default: 100, minimum: 1, maximum: 1000

- `order: optional "asc" or "desc"`

  Sort direction. `asc` (oldest-first, default) or `desc`. On very large sessions some pages are too large to read and return a 400, far more often with `desc`; read those sessions with `asc`, starting again from the first page.

  default: asc

  - `"asc"`

  - `"desc"`

- `page: optional string`

  Opaque pagination token from a previous response's `next_page` field. Pass this to retrieve the next page of results. Clients should treat this value as an opaque string and not attempt to parse or interpret its contents, as the format may change without notice.

- `tool_result_max_bytes: optional number`

  Truncate each text item inside a tool result to at most this many bytes (cut on a code-point boundary). Pass `-1` to request the server maximum (approximately 1 MiB); larger values are clamped to it. `0` is not a valid value.

  default: 10000, minimum: -1, maximum: 2147483647

- `tool_use_input_max_bytes: optional number`

  Truncate each tool-use input to at most this many bytes (cut on a code-point boundary so the result is valid UTF-8). Pass `-1` to request the server maximum (approximately 1 MiB); larger values are clamped to it. `0` is not a valid value.

  default: 10000, minimum: -1, maximum: 2147483647

#### Headers

- `"anthropic-version": string`

  The version of the Claude API to use. Send an available version on every request. A request that sends any other value, including an empty one, returns a 400 error. This endpoint treats a request that omits this header as version `2023-06-01`; some other Compliance API endpoints return a 400 error instead.

  See [API versions](https://platform.claude.com/docs/en/api/versioning?sdk=http) for the available versions.

- `"x-api-key": optional string`

#### Returns

- `data: array of object`

  Transcript turns for this page, in call order: oldest call first by default, newest call first with `order=desc`. The messages of one call carry the call's timestamp and follow each other in transcript order; a page boundary can fall between them.

  - `type: "compliance_local_session_message"`

    default: compliance_local_session_message

  - `id: string`

    Message identifier, prefixed `clsm_`. Stable for as long as the message's turn is retained: identifiers of retained turns do not change as older turns age out of the organization's retention period. The `retention_elapsed` placeholder's identifier is distinct from every retained turn's and changes only when further turns age out.

  - `content: array of Text or ToolUse or ToolResult`

    Content blocks within the message, discriminated on `type` (`text` / `tool_use` / `tool_result`: the same discriminator values as the claude.ai chat-messages endpoint; the tool variants omit `integration_name` and `mcp_server_url`, and `text` carries `truncated`). Extended-thinking content is never included. The request's `system` field is never included; a presence-only marker message is emitted when it was set. The request's `tools[]` definitions are never included as transcript messages. Project-level instructions (such as CLAUDE.md files) appear in the message stream as a user-role context block and are included. Empty when `provenance.type` is `content_unavailable`.

    - `Text object`

      Text content block.

      - `type: "text"`

        default: text

      - `text: string`

        Text content from the user or the assistant

      - `truncated: boolean`

        True when `text` was shortened by the server's fixed per-string bound (approximately 1 MiB), or when ancillary content the block carried (such as citations) was omitted, or when this block stands in for a non-text block whose content is not shown, or when it is an explanatory marker the server inserted (its text enclosed in square brackets, e.g. prefacing client-asserted history). There is no request parameter that raises the per-string bound.

        default: false

    - `ToolUse object`

      Tool invocation requested by the assistant.

      - `type: "tool_use"`

        default: tool_use

      - `id: string or null`

        Tool-use ID, e.g. 'toolu_01AbC...'

      - `input: string`

        Arguments passed to the tool, as a JSON-encoded string. May be shortened (see the `truncated` field); a truncated value is cut mid-document and is not valid JSON.

      - `name: string`

        Name of the tool invoked

      - `truncated: boolean`

        True when `input` was shortened. Pass `tool_use_input_max_bytes=-1` to request the server maximum.

        default: false

    - `ToolResult object`

      Result returned by a tool invocation.

      - `type: "tool_result"`

        default: tool_result

      - `content: array of object`

        Text content returned by the tool. Non-text item types are omitted and signalled via `truncated` with an in-band item-count marker.

        - `type: "text"`

          default: text

        - `text: string`

          Text returned by the tool

      - `is_error: boolean`

        True when the tool reported an error

      - `name: string`

        Name of the tool that produced this result

      - `tool_use_id: string or null`

        ID of the tool_use block this result responds to

      - `truncated: boolean`

        True when one or more text items in `content` were shortened or non-text items were omitted. Pass `tool_result_max_bytes=-1` to request the server maximum.

        default: false

  - `created_at: string`

    When the message was recorded (RFC 3339, UTC)

    format: date-time

  - `model: string or null`

    The model that served this assistant turn, as reported in the `model` field of the underlying Messages API response. Null on user messages and on any assistant message whose `provenance` is set: client-asserted history and synthetic markers were not produced by a model during this session, and for unavailable content the serving model is not known.

  - `provenance: ContentUnavailable or ClientAsserted or SyntheticMarker or null`

    Where this turn's content came from, discriminated on `type`. Null (the common case) means verified content: on an assistant message, content Claude produced during this session; on a user message, content the client sent in a user turn, not necessarily written by a person. `content_unavailable`: the turn's content cannot be returned and `content` is empty; `reason` says why. `client_asserted`: assistant content the client supplied as conversation history; `content` shows what the model received but its authorship is not verified; never on user-role messages. `synthetic_marker`: a transcript marker the endpoint generated rather than content either party sent during the session. Both `client_asserted` and `synthetic_marker` can result from normal request or client processing, not only client modification. Callers should tolerate unrecognized `type` values.

    - `ContentUnavailable object`

      The turn's content cannot be returned; `content` is empty.

      - `type: "content_unavailable"`

        default: content_unavailable

      - `reason: string`

        Why this turn's content cannot be returned, e.g. `not_captured` (the content was not captured for compliance retrieval), `client_aborted` (the client closed the connection or cancelled the request before the response completed, so the response was not captured for this turn; any partial output already streamed to the client is not included; assistant-role turns only), `cmek_key_revoked` (the content is encrypted under the organization's customer-managed key and that key is unavailable), `retention_elapsed` (the content lies past the organization's retention boundary; on the placeholder standing in for every pre-boundary turn), `oversize` (the message exceeds the server's per-message size bound even after per-block truncation), or `not_yet_available` (the turn was recorded less than about four hours ago and storage did not return its content, for example because it has not arrived yet). Callers should tolerate unrecognized values. The content of a `not_yet_available` turn is not guaranteed to arrive: a later read may return its content or a different reason, and a turn still missing after about four hours reads `not_captured`. To check again, read the session again from its first page; a page cursor you already hold may not return this turn again. When the content arrives, its messages can have different `id`s from this placeholder. `not_captured` is not proof that no record was stored: content that the storage layer's access policies withhold also reads `not_captured`, or `not_yet_available` while the turn is recent.

    - `ClientAsserted object`

      Assistant content the client supplied as conversation history
      rather than produced by Claude during this session. `content` shows
      what the model received but its authorship is not verified; this can
      result from normal request or client processing, not only client
      modification. Never on user-role messages.

      - `type: "client_asserted"`

        default: client_asserted

    - `SyntheticMarker object`

      A transcript marker generated by the endpoint rather than sent by
      either party during the session. Marker messages indicate that the
      prompt history diverged from what was captured, that the request's
      `system` field was present but is not shown, or that earlier turns
      that a request re-sent as history were withheld because they cannot
      be dated against the child organization's data-retention period
      (only for organizations with a finite retention period; the request's
      new user input after its last assistant turn is not affected). The
      marker's text names the cause. Markers that report a mismatch with
      captured history can result from normal request or client processing,
      not only client modification.

      - `type: "synthetic_marker"`

        default: synthetic_marker

  - `role: "assistant" or "user"`

    Message role (`user` or `assistant`)

    - `"assistant"`

    - `"user"`

- `next_page: string or null`

  Opaque pagination cursor (prefixed `page_`) for the next page. Null when there is no further page. Treat as an opaque string; the format may change without notice.

- `session: object`

  The local session the messages belong to. `user.email_address` is always null on this endpoint; the messages endpoint does not resolve email addresses.

  - `type: "compliance_local_session"`

    default: compliance_local_session

  - `id: string`

    Local session identifier, prefixed `clls_`. Unique within the parent organization. Treat as an opaque string; the format may change without notice.

  - `created_at: string`

    Timestamp of the session's first retained inference call (RFC 3339, UTC). When a session's activity spans the child organization's retention boundary, calls older than the boundary are no longer reflected, so this value is the timestamp of the earliest retained call: always strictly after the boundary, never the boundary itself.

    format: date-time

  - `organization_uuid: string`

    UUID of the child organization the session belongs to

  - `product_surface: string or null`

    The product the session ran in: `cowork` (Cowork in Claude Desktop on the user's machine); `claude_code` (Claude Code); `claude_science` (Claude Science); `claude_in_chrome` (the Claude in Chrome browser extension's built-in chat); `office_agents/excel`, `office_agents/powerpoint`, `office_agents/word` or `office_agents/outlook` (Claude for Microsoft 365, by app); `office_agents/google_docs`, `office_agents/google_sheets` or `office_agents/google_slides` (the Claude add-ins for Google Docs, Google Sheets, and Google Slides, by app); or `office_agents` alone (Claude for Microsoft 365 or one of the Google add-ins, app not identified). New values appear as coverage expands; treat unrecognized values as opaque. `null` when the surface was not recorded.

  - `tags: map[string]`

    The tags that the session's latest retained inference call was sent with, as each tag key's text mapped to its value's text. A tag change shows after the session's next call. Empty when that call had no tags, such as one made in a project, or when the organization's tags aren't served.

  - `truncated: boolean`

    True when the session has more inference calls than the service can return for one session (100,000). The messages endpoint then returns only the session's earliest calls, up to that many, and ends before the session does; `updated_at` is a lower bound on the latest call and can differ between the list and retrieve endpoints. False for every session within that bound.

    default: false

  - `updated_at: string`

    Timestamp of the session's last retained inference call (RFC 3339, UTC). Always at or after `created_at`. When a session's activity spans the child organization's retention boundary, calls older than the boundary are no longer reflected — but because retention removes only the oldest calls, this value (unlike `created_at`) is unaffected until the entire session has aged out. On the list endpoint this value is a lower bound: for a session still active at a page boundary or the upper end of a `created_at` window it can momentarily lag the session's true last activity. Retrieving the session, or its messages, always reflects the exact latest retained call.

    format: date-time

  - `user: object`

    The authenticated user at the time of the session. Always set; `user.id` is always populated. `user.email_address` is null when the user's account has been deleted or the user is no longer a member of an organization the key may read.

    - `id: string`

      User identifier (tagged ID, prefixed `user_`). Always set, so attribution survives after the user's account is deleted or the user leaves the organizations the key may read.

    - `email_address: string or null`

      User's email address. Null when the user's account has been deleted or the user is no longer a member of an organization the key may read. The messages endpoint does not resolve email addresses; this field is always null there.

  - `workspace_id: string or null`

    Workspace identifier (tagged ID, prefixed `wrkspc_`). Null for sessions not attributed to a workspace.

#### Example

```bash
curl https://api.anthropic.com/v1/compliance/apps/sessions/local/$LOCAL_SESSION_ID/messages \
    -H 'anthropic-version: 2026-10-21' \
    -H "Authorization: Bearer $ANTHROPIC_COMPLIANCE_API_KEY"
```

##### Response (200)

```json
{
  "data": [
    {
      "id": "clsm_eyJ2IjoxLCJsIjoi…",
      "content": [
        {
          "text": "text",
          "truncated": true,
          "type": "text"
        }
      ],
      "created_at": "2025-03-12T18:22:41.123456Z",
      "model": "claude-opus-5",
      "provenance": null,
      "role": "assistant",
      "type": "compliance_local_session_message"
    }
  ],
  "next_page": "page_eyJ2IjoxLCJmIjoibSIs…",
  "session": {
    "id": "clls_eyJ2IjoxLCJvIjoiOWEx…",
    "created_at": "2025-03-12T18:22:41.123456Z",
    "organization_uuid": "a1b2c3d4-e5f6-4789-a012-3456789abcde",
    "product_surface": "cowork",
    "tags": {
      "foo": "string"
    },
    "truncated": true,
    "type": "compliance_local_session",
    "updated_at": "2025-03-12T18:22:41.123456Z",
    "user": {
      "id": "user_01WxYzAbCdEfGhJkMnPqRsTu",
      "email_address": "jane.doe@example.com"
    },
    "workspace_id": "wrkspc_01SvYKoWVRVHoEbwESNvzYdR"
  }
}
```