---
title: Members
url: https://platform.claude.com/docs/en/api/compliance/groups/members
---

# Members

## List Compliance Group Members

**GET** `/v1/compliance/groups/{group_id}/members`

List Compliance Group Members

### Path parameters

- `group_id: string`

  The group ID (tagged ID, e.g., rbac_group_abc123)

### Query parameters

- `limit: optional number`

  Maximum results (default: 500, max: 1000)

  default: 500, minimum: 1, maximum: 1000

- `page: optional string`

  Opaque pagination token from a previous response's `next_page` field. Pass this to retrieve the next page of results. Clients should treat this value as an opaque string and not attempt to parse or interpret its contents, as the format may change without notice.

### Headers

- `"anthropic-version": string`

  The version of the Claude API to use. Send an available version on every request. A request that sends any other value, including an empty one, returns a 400 error. This endpoint treats a request that omits this header as version `2023-06-01`; some other Compliance API endpoints return a 400 error instead.

  See [API versions](https://platform.claude.com/docs/en/api/versioning?sdk=http) for the available versions.

- `"x-api-key": optional string`

### Returns

- `data: array of object`

  List of group members

  - `created_at: string or null`

    Membership creation timestamp (RFC 3339)

    format: date-time

  - `email: string`

    Member email address

  - `updated_at: string or null`

    Membership last-updated timestamp (RFC 3339)

    format: date-time

  - `user_id: string`

    Member user identifier (tagged ID)

- `has_more: boolean`

  Whether more records exist beyond the current result set

- `next_page: string or null`

  Token to retrieve the next page. Use this as the 'page' parameter in your next request

### Example

```bash
curl https://api.anthropic.com/v1/compliance/groups/$GROUP_ID/members \
    -H 'anthropic-version: 2026-10-21' \
    -H "Authorization: Bearer $ANTHROPIC_COMPLIANCE_API_KEY"
```

#### Response (200)

```json
{
  "data": [
    {
      "created_at": "2025-03-12T18:22:41.123456Z",
      "email": "jane.doe@example.com",
      "updated_at": "2025-03-14T09:05:17.456789Z",
      "user_id": "user_01WxYzAbCdEfGhJkMnPqRsTu"
    }
  ],
  "has_more": true,
  "next_page": "cGFnZV90b2tlbl9leGFtcGxlXzE3MzQ1Njc4OTA="
}
```

## Domain types

### Member List Response

- `MemberListResponse object`

  Group member for compliance responses.

  - `created_at: string or null`

    Membership creation timestamp (RFC 3339)

    format: date-time

  - `email: string`

    Member email address

  - `updated_at: string or null`

    Membership last-updated timestamp (RFC 3339)

    format: date-time

  - `user_id: string`

    Member user identifier (tagged ID)