---
title: Messages
url: https://platform.claude.com/docs/en/api/compliance/apps/chats/messages
---

# Messages

## Get chat messages

**GET** `/v1/compliance/apps/chats/{claude_chat_id}/messages`

Retrieves message history and file metadata for a specific chat.

### Path parameters

- `claude_chat_id: string`

  The chat ID (tagged ID, e.g., claude_chat_abc123)

### Query parameters

- `after_id: optional string`

  Pagination cursor for retrieving the next page of results. To paginate, pass the `last_id` value from the most recent response. Clients should treat this value as an opaque string and not attempt to parse or interpret its contents, as the format may change without notice.

- `before_id: optional string`

  Pagination cursor for retrieving the previous page of results. To paginate, pass the `first_id` value from the most recent response. Clients should treat this value as an opaque string and not attempt to parse or interpret its contents, as the format may change without notice.

- `created_at: optional object`

  - `gt: optional string`

    Filter messages created after this time (RFC 3339 format)

    format: date-time

  - `gte: optional string`

    Filter messages created at or after this time (RFC 3339 format)

    format: date-time

  - `lt: optional string`

    Filter messages created before this time (RFC 3339 format)

    format: date-time

  - `lte: optional string`

    Filter messages created at or before this time (RFC 3339 format)

    format: date-time

- `limit: optional number`

  Maximum results (max: 1000). When omitted, the full result set is returned in one response.

  minimum: 1, maximum: 1000

- `order: optional "asc" or "desc"`

  Sort direction for messages within the response. `asc` (the default) returns oldest-first; `desc` returns newest-first.

  default: asc

  - `"asc"`

  - `"desc"`

- `tool_result_max_chars: optional number`

  Maximum characters returned per tool-result text item. Items longer than this are shortened and the block's `truncated` field is set. Pass -1 to disable the limit.

  default: 10000, minimum: -1

- `tool_use_input_max_chars: optional number`

  Maximum characters of JSON-encoded tool input returned per tool_use block. Inputs longer than this are shortened and the block's `truncated` field is set. Pass -1 to disable the limit.

  default: 10000, minimum: -1

- `updated_at: optional object`

  - `gt: optional string`

    Filter messages updated after this time (RFC 3339 format)

    format: date-time

  - `gte: optional string`

    Filter messages updated at or after this time (RFC 3339 format)

    format: date-time

  - `lt: optional string`

    Filter messages updated before this time (RFC 3339 format)

    format: date-time

  - `lte: optional string`

    Filter messages updated at or before this time (RFC 3339 format)

    format: date-time

### Headers

- `"anthropic-version": string`

  The version of the Claude API to use. Send an available version on every request. A request that sends any other value, including an empty one, returns a 400 error. This endpoint treats a request that omits this header as version `2023-06-01`; some other Compliance API endpoints return a 400 error instead.

  See [API versions](https://platform.claude.com/docs/en/api/versioning?sdk=http) for the available versions.

- `"x-api-key": optional string`

### Returns

- `id: string`

  Chat ID

- `chat_messages: array of object`

  Array of chat messages in order of created_at

  - `id: string`

    Unique identifier for the message e.g. 'claude_chat_msg_abcd1234'

  - `artifacts: array of object or null`

    Versioned documents generated or updated by the assistant in this message. Download via `GET /v1/compliance/apps/artifacts/{artifact_version_id}/content`.

    - `id: string`

      Artifact ID e.g. 'claude_artifact_abc123'

    - `artifact_type: string or null`

      MIME-like artifact type e.g. 'application/vnd.ant.code'

    - `title: string or null`

      Artifact title

    - `version_id: string`

      Artifact version ID e.g. 'claude_artifact_version_abc123'

  - `content: array of Text or ToolUse or ToolResult`

    Content blocks within the message

    - `Text object`

      Text content block.

      - `type: "text"`

        default: text

      - `added_as_context: boolean`

        True when this text block was added to a human message as context for the assistant: the user did not type it in the message box. The wording of the app's own notes for the assistant is not exported: such a block has an empty `text`. Other added text is exported and can include content that the user or their app chose. False does not mean that the user typed the text. Always false on the last text block of a message, on assistant messages, and on messages sent before 2026-10-09, whose notes are exported in full.

        default: false

      - `text: string`

        Text content from human or assistant

      - `thinking_redacted: boolean`

        True when content enclosed in the assistant's internal-reasoning tags (or the tag markup itself) was removed from `text` during export. Removal never occurs with this field false. Always false on human messages.

        default: false

      - `truncated: boolean`

        True when `text` was shortened by the server's fixed per-string bound (1 MiB). Always false on chat text blocks.

        default: false

    - `ToolUse object`

      Tool invocation requested by the assistant.

      - `type: "tool_use"`

        default: tool_use

      - `id: string or null`

        Tool-use ID, e.g. 'toolu_01AbC...'

      - `input: string`

        Arguments passed to the tool, as a JSON-encoded string. May be shortened — see the `truncated` field

      - `integration_name: string or null`

        Name of the integration that provides this tool, when applicable

      - `mcp_server_url: string or null`

        Base URL (scheme, host, and path only) of the MCP server that provides this tool, when applicable

      - `name: string`

        Name of the tool invoked

      - `truncated: boolean`

        True when `input` was shortened. Pass the endpoint's tool-use input max parameter as -1 to request full content, subject to any server-side maximum the endpoint enforces.

        default: false

    - `ToolResult object`

      Result returned by a tool invocation.

      - `type: "tool_result"`

        default: tool_result

      - `content: array of object`

        Text content returned by the tool. Generated files are surfaced via the message's `generated_files` list; other non-text item types (including images and links) are omitted.

        - `type: "text"`

          default: text

        - `text: string`

          Text returned by the tool

      - `integration_name: string or null`

        Name of the integration that provides this tool, when applicable

      - `is_error: boolean`

        True when the tool reported an error

      - `mcp_server_url: string or null`

        Base URL (scheme, host, and path only) of the MCP server that provides this tool, when applicable

      - `name: string`

        Name of the tool that produced this result

      - `tool_use_id: string or null`

        ID of the tool_use block this result responds to

      - `truncated: boolean`

        True when one or more text items in `content` were shortened. Pass the endpoint's tool-result max parameter as -1 to request full content, subject to any server-side maximum the endpoint enforces.

        default: false

  - `created_at: string`

    Message creation timestamp - For human: when they sent the message, For assistant: when it completed the last content block

    format: date-time

  - `files: array of object or null`

    Binary file attachments uploaded by the user. Download via `GET /v1/compliance/apps/chats/files/{claude_file_id}/content`.

    - `id: string`

      File ID

    - `created_at: string`

      File creation timestamp

      format: date-time

    - `filename: string`

      Display name of the file

    - `md5: string or null`

      Lowercase hex MD5 of the file's preferred downloadable variant, as recorded at upload time. Null when no stored hash is available.

    - `mime_type: string or null`

      MIME type of the file's preferred downloadable variant (e.g. 'application/pdf')

    - `purview_sensitivity_labels: Found or NotApplicable or Unreadable or NotChecked or null`

      The Microsoft Purview sensitivity labels that the file had when it was uploaded. Null when no answer is available, for example because Anthropic had not enabled this field for the organization when the file was uploaded, and always for a project file. Only `found` with an empty `labels` means that the file had no label. `found` alone does not mean that the file had one, so a rule that looks for labeled files must test the entries of `labels` and not only `type`. Treat a `type` that you do not recognize as an answer that is not known. The values come from unsigned text inside the file, so they are a signal to alert on and not proof of how the file is classified.

      - `Found object`

        The file's labels were read. If `labels` is empty, every place where a file of this type can store a label was read, and the file has no label other than ones marked disabled or removed.

        - `type: optional "found"`

          default: found

        - `labels: optional array of object`

          The labels that the file applies, in no particular order: at most 16, and no two with the same `label_id` and `entra_tenant_id`. If there is at least one, others may exist, because part of the file could not be read, the file names more than 16, or an ID in it is not a GUID.

          - `label_id: string`

            ID of the label in Microsoft Purview, a lowercase GUID.

          - `entra_tenant_id: optional string or null`

            Directory (tenant) ID of the Microsoft Entra tenant that the label belongs to, a lowercase GUID. Null or absent when the file does not name exactly one tenant for the label, or names something that is not a GUID.

          - `has_protection: optional boolean or null`

            Whether the file says that the label encrypts it. Null or absent when the file does not say.

          - `label_name: optional string or null`

            The name that the file gives the label, at most 256 characters. Returned only in file metadata and on the files of chat messages, not in the Activity Feed. It can differ from the label's display name in Microsoft Purview, so use `label_id` to look that up. Null or absent when no name was recorded, for example because the file stores no usable name or was uploaded before Anthropic began recording names.

          - `set_at: optional string or null`

            When the file says the label was applied, in UTC and whole seconds. Null or absent when it gives no time that can be read.

            format: date-time

      - `NotApplicable object`

        Labels are not read from files of this type, whether or not such a file could hold one.

        - `type: optional "not_applicable"`

          default: not_applicable

      - `Unreadable object`

        No label could be read because of the file itself, for example because it is damaged or in an older Office format such as .doc.

        - `type: optional "unreadable"`

          default: unreadable

      - `NotChecked object`

        The read was not made or not completed for a reason that has nothing to do with the file's content, such as a timeout.

        - `type: optional "not_checked"`

          default: not_checked

    - `size_bytes: number or null`

      Size in bytes of the file's preferred downloadable variant, if known. Null for older files uploaded before size was recorded.

  - `generated_files: array of object or null`

    Downloadable files the assistant created via tool use (e.g. PDF, spreadsheet, slide deck). Distinct from `files`, which are uploads attached to the message. Download via `GET /v1/compliance/apps/chats/generated-files/{claude_gen_file_id}/content`.

    - `id: string`

      Generated-file id, e.g. 'claude_gen_file_abc123'. Treat the whole id as an opaque string; the encoding may change without notice.

    - `filename: string`

      Display name of the generated file

    - `md5: string or null`

      Lowercase hex MD5 of the generated file, when available. Null when no stored hash is available.

    - `mime_type: string or null`

      MIME type of the file, when known

    - `size_bytes: number or null`

      Size in bytes of the generated file, when available. Null when the file has expired or size is not recorded.

  - `role: "assistant" or "user"`

    Message sender (user or assistant)

    - `"assistant"`

    - `"user"`

- `created_at: string`

  Creation timestamp

  format: date-time

- `deleted_at: string or null`

  Deletion timestamp if deleted

  format: date-time

- `first_id: string or null`

  Opaque pagination cursor for the first message in the current result set. Pass as `before_id` on the next request to page backwards. Clients should treat this value as an opaque string and not attempt to parse or interpret its contents, as the format may change without notice.

- `has_more: boolean`

  Whether more chat messages exist beyond the current result set. Use `last_id` as `after_id` in a follow-up request to page forward.

  default: false

- `href: string`

  URL to view this chat in claude.ai

- `last_id: string or null`

  Opaque pagination cursor for the last message in the current result set. Pass as `after_id` on the next request to page forwards. Clients should treat this value as an opaque string and not attempt to parse or interpret its contents, as the format may change without notice.

- `model: string or null`

  Model selected for this chat (e.g. 'claude-opus-5'). May be null for legacy chats that never had a model recorded.

- `name: string`

  Chat name. Empty when `deleted_at` is set.

- `organization_uuid: string`

  Organization UUID this chat belongs to

- `project_id: string or null`

  Project ID this chat belongs to

- `tags: map[string]`

  The tags set on the chat itself, as each tag key's text mapped to its value's text. A project's tags aren't included. Empty when the chat has no tags, when `deleted_at` is set, while the chat is in a project, or when its tags aren't served, so empty doesn't always mean that the chat has none.

- `updated_at: string`

  Last update timestamp. Updated when the chat receives a new message, is moved into or out of a project, or is deleted in claude.ai. Other edits, such as renaming the chat, are not guaranteed to change it.

  format: date-time

- `user: object or null`

  The user who created the chat. Null when the API key is restricted to one organization and the creator is no longer a member of it.

  - `id: string`

    User identifier

  - `email_address: string`

    User's email address

- `organization_id: string`

  **Deprecated**

  Organization ID this chat belongs to

### Example

```bash
curl https://api.anthropic.com/v1/compliance/apps/chats/$CLAUDE_CHAT_ID/messages \
    -H 'anthropic-version: 2026-10-21' \
    -H "Authorization: Bearer $ANTHROPIC_COMPLIANCE_API_KEY"
```

#### Response (200)

```json
{
  "id": "claude_chat_abc123",
  "name": "Product Requirements Discussion",
  "created_at": "2025-06-07T08:09:10Z",
  "updated_at": "2025-06-07T08:10:05Z",
  "organization_id": "org_abc123",
  "organization_uuid": "abcdef01-2345-6789-abcd-ef0123456789",
  "project_id": "claude_proj_xyz789",
  "model": "claude-opus-5",
  "user": {
    "id": "user_xyz456",
    "email_address": "user@example.com"
  },
  "tags": {},
  "href": "https://claude.ai/chat/abcdef01-2345-6789-abcd-ef0123456789",
  "chat_messages": [
    {
      "id": "claude_chat_msg_abc123",
      "role": "user",
      "created_at": "2025-06-07T08:09:10Z",
      "content": [
        {
          "type": "text",
          "text": "Can you help me draft requirements for our new dashboard feature?",
          "truncated": false,
          "thinking_redacted": false,
          "added_as_context": false
        }
      ],
      "files": [
        {
          "id": "claude_file_xyz789",
          "filename": "dashboard_mockup_v1.pdf",
          "mime_type": "application/pdf",
          "size_bytes": 12345,
          "md5": "5d41402abc4b2a76b9719d911017c592",
          "created_at": "2025-06-07T08:09:10Z"
        }
      ]
    },
    {
      "id": "claude_chat_msg_def456",
      "role": "assistant",
      "created_at": "2025-06-07T08:09:11Z",
      "content": [
        {
          "type": "text",
          "text": "I'd be happy to help you draft requirements for your dashboard feature...",
          "truncated": false,
          "thinking_redacted": false,
          "added_as_context": false
        }
      ],
      "artifacts": [
        {
          "id": "claude_artifact_abc123",
          "version_id": "claude_artifact_version_xyz789",
          "title": "Dashboard Requirements Draft",
          "artifact_type": "text/markdown"
        }
      ]
    },
    {
      "id": "claude_chat_msg_ghi789",
      "role": "user",
      "created_at": "2025-06-07T08:10:00Z",
      "content": [
        {
          "type": "text",
          "text": "Are there any open support tickets about the dashboard?",
          "truncated": false,
          "thinking_redacted": false,
          "added_as_context": false
        }
      ]
    },
    {
      "id": "claude_chat_msg_jkl012",
      "role": "assistant",
      "created_at": "2025-06-07T08:10:05Z",
      "content": [
        {
          "type": "tool_use",
          "id": "toolu_01Abc",
          "name": "search_tickets",
          "input": "{\"query\":\"dashboard\",\"status\":\"open\"}",
          "truncated": false,
          "integration_name": "Example Integration",
          "mcp_server_url": "https://mcp.example.com"
        },
        {
          "type": "tool_result",
          "tool_use_id": "toolu_01Abc",
          "name": "search_tickets",
          "is_error": false,
          "integration_name": "Example Integration",
          "mcp_server_url": "https://mcp.example.com",
          "content": [
            {
              "type": "text",
              "text": "2 open tickets: #1042 Dashboard loads slowly; #1057 Export button missing"
            }
          ],
          "truncated": false
        },
        {
          "type": "text",
          "text": "There are two open tickets: one about slow loading and one about a missing export button.",
          "truncated": false,
          "thinking_redacted": false,
          "added_as_context": false
        }
      ]
    }
  ],
  "has_more": false,
  "first_id": "eyJtc2dfdXVpZCI6ICIwZjcwYjA2Ni0uLi4ifQ==",
  "last_id": "eyJtc2dfdXVpZCI6ICI3YzFlOWQ0Yi0uLi4ifQ=="
}
```

## Domain types

### Message List Response

- `MessageListResponse object`

  A single message in a chat conversation.

  When the chat's `deleted_at` is set, `content` is an empty list and `files`,
  `generated_files` and `artifacts` are null.

  - `id: string`

    Unique identifier for the message e.g. 'claude_chat_msg_abcd1234'

  - `artifacts: array of object or null`

    Versioned documents generated or updated by the assistant in this message. Download via `GET /v1/compliance/apps/artifacts/{artifact_version_id}/content`.

    - `id: string`

      Artifact ID e.g. 'claude_artifact_abc123'

    - `artifact_type: string or null`

      MIME-like artifact type e.g. 'application/vnd.ant.code'

    - `title: string or null`

      Artifact title

    - `version_id: string`

      Artifact version ID e.g. 'claude_artifact_version_abc123'

  - `content: array of Text or ToolUse or ToolResult`

    Content blocks within the message

    - `Text object`

      Text content block.

      - `type: "text"`

        default: text

      - `added_as_context: boolean`

        True when this text block was added to a human message as context for the assistant: the user did not type it in the message box. The wording of the app's own notes for the assistant is not exported: such a block has an empty `text`. Other added text is exported and can include content that the user or their app chose. False does not mean that the user typed the text. Always false on the last text block of a message, on assistant messages, and on messages sent before 2026-10-09, whose notes are exported in full.

        default: false

      - `text: string`

        Text content from human or assistant

      - `thinking_redacted: boolean`

        True when content enclosed in the assistant's internal-reasoning tags (or the tag markup itself) was removed from `text` during export. Removal never occurs with this field false. Always false on human messages.

        default: false

      - `truncated: boolean`

        True when `text` was shortened by the server's fixed per-string bound (1 MiB). Always false on chat text blocks.

        default: false

    - `ToolUse object`

      Tool invocation requested by the assistant.

      - `type: "tool_use"`

        default: tool_use

      - `id: string or null`

        Tool-use ID, e.g. 'toolu_01AbC...'

      - `input: string`

        Arguments passed to the tool, as a JSON-encoded string. May be shortened — see the `truncated` field

      - `integration_name: string or null`

        Name of the integration that provides this tool, when applicable

      - `mcp_server_url: string or null`

        Base URL (scheme, host, and path only) of the MCP server that provides this tool, when applicable

      - `name: string`

        Name of the tool invoked

      - `truncated: boolean`

        True when `input` was shortened. Pass the endpoint's tool-use input max parameter as -1 to request full content, subject to any server-side maximum the endpoint enforces.

        default: false

    - `ToolResult object`

      Result returned by a tool invocation.

      - `type: "tool_result"`

        default: tool_result

      - `content: array of object`

        Text content returned by the tool. Generated files are surfaced via the message's `generated_files` list; other non-text item types (including images and links) are omitted.

        - `type: "text"`

          default: text

        - `text: string`

          Text returned by the tool

      - `integration_name: string or null`

        Name of the integration that provides this tool, when applicable

      - `is_error: boolean`

        True when the tool reported an error

      - `mcp_server_url: string or null`

        Base URL (scheme, host, and path only) of the MCP server that provides this tool, when applicable

      - `name: string`

        Name of the tool that produced this result

      - `tool_use_id: string or null`

        ID of the tool_use block this result responds to

      - `truncated: boolean`

        True when one or more text items in `content` were shortened. Pass the endpoint's tool-result max parameter as -1 to request full content, subject to any server-side maximum the endpoint enforces.

        default: false

  - `created_at: string`

    Message creation timestamp - For human: when they sent the message, For assistant: when it completed the last content block

    format: date-time

  - `files: array of object or null`

    Binary file attachments uploaded by the user. Download via `GET /v1/compliance/apps/chats/files/{claude_file_id}/content`.

    - `id: string`

      File ID

    - `created_at: string`

      File creation timestamp

      format: date-time

    - `filename: string`

      Display name of the file

    - `md5: string or null`

      Lowercase hex MD5 of the file's preferred downloadable variant, as recorded at upload time. Null when no stored hash is available.

    - `mime_type: string or null`

      MIME type of the file's preferred downloadable variant (e.g. 'application/pdf')

    - `purview_sensitivity_labels: Found or NotApplicable or Unreadable or NotChecked or null`

      The Microsoft Purview sensitivity labels that the file had when it was uploaded. Null when no answer is available, for example because Anthropic had not enabled this field for the organization when the file was uploaded, and always for a project file. Only `found` with an empty `labels` means that the file had no label. `found` alone does not mean that the file had one, so a rule that looks for labeled files must test the entries of `labels` and not only `type`. Treat a `type` that you do not recognize as an answer that is not known. The values come from unsigned text inside the file, so they are a signal to alert on and not proof of how the file is classified.

      - `Found object`

        The file's labels were read. If `labels` is empty, every place where a file of this type can store a label was read, and the file has no label other than ones marked disabled or removed.

        - `type: optional "found"`

          default: found

        - `labels: optional array of object`

          The labels that the file applies, in no particular order: at most 16, and no two with the same `label_id` and `entra_tenant_id`. If there is at least one, others may exist, because part of the file could not be read, the file names more than 16, or an ID in it is not a GUID.

          - `label_id: string`

            ID of the label in Microsoft Purview, a lowercase GUID.

          - `entra_tenant_id: optional string or null`

            Directory (tenant) ID of the Microsoft Entra tenant that the label belongs to, a lowercase GUID. Null or absent when the file does not name exactly one tenant for the label, or names something that is not a GUID.

          - `has_protection: optional boolean or null`

            Whether the file says that the label encrypts it. Null or absent when the file does not say.

          - `label_name: optional string or null`

            The name that the file gives the label, at most 256 characters. Returned only in file metadata and on the files of chat messages, not in the Activity Feed. It can differ from the label's display name in Microsoft Purview, so use `label_id` to look that up. Null or absent when no name was recorded, for example because the file stores no usable name or was uploaded before Anthropic began recording names.

          - `set_at: optional string or null`

            When the file says the label was applied, in UTC and whole seconds. Null or absent when it gives no time that can be read.

            format: date-time

      - `NotApplicable object`

        Labels are not read from files of this type, whether or not such a file could hold one.

        - `type: optional "not_applicable"`

          default: not_applicable

      - `Unreadable object`

        No label could be read because of the file itself, for example because it is damaged or in an older Office format such as .doc.

        - `type: optional "unreadable"`

          default: unreadable

      - `NotChecked object`

        The read was not made or not completed for a reason that has nothing to do with the file's content, such as a timeout.

        - `type: optional "not_checked"`

          default: not_checked

    - `size_bytes: number or null`

      Size in bytes of the file's preferred downloadable variant, if known. Null for older files uploaded before size was recorded.

  - `generated_files: array of object or null`

    Downloadable files the assistant created via tool use (e.g. PDF, spreadsheet, slide deck). Distinct from `files`, which are uploads attached to the message. Download via `GET /v1/compliance/apps/chats/generated-files/{claude_gen_file_id}/content`.

    - `id: string`

      Generated-file id, e.g. 'claude_gen_file_abc123'. Treat the whole id as an opaque string; the encoding may change without notice.

    - `filename: string`

      Display name of the generated file

    - `md5: string or null`

      Lowercase hex MD5 of the generated file, when available. Null when no stored hash is available.

    - `mime_type: string or null`

      MIME type of the file, when known

    - `size_bytes: number or null`

      Size in bytes of the generated file, when available. Null when the file has expired or size is not recorded.

  - `role: "assistant" or "user"`

    Message sender (user or assistant)

    - `"assistant"`

    - `"user"`