---
title: Messages
url: https://platform.claude.com/docs/en/api/compliance/apps/sessions/local/messages
---

# Messages

## Retrieve local session messages

**GET** `/v1/compliance/apps/sessions/local/{local_session_id}/messages`

Read one local session's transcript, oldest-first by default.

Retention is enforced read-side: turns at or before the child
organization's retention boundary are never returned; a session
that straddles the boundary carries one leading
`content_unavailable` placeholder (`reason: "retention_elapsed"`)
in their place. The boundary is pinned on the walk's first page and
honored for 24 hours: a cursor older than that is rejected with an
explicit 400; restart the walk to read under the current boundary.

On a very large session, some pages are too large to read and return a
400; retrying does not help. If the request used `order=desc`, read the
session oldest first from its first page instead (omit `order` and
`page`, then follow `next_page`). Rarely, an oldest-first page returns
this 400 too; contact Anthropic support and quote the `request-id`
response header.

### Path parameters

- `local_session_id: string`

### Query parameters

- `limit: optional number`

  Maximum results (default: 100, max: 1000)

  default: 100, minimum: 1, maximum: 1000

- `order: optional "asc" or "desc"`

  Sort direction. `asc` (oldest-first, default) or `desc`. On very large sessions some pages are too large to read and return a 400, far more often with `desc`; read those sessions with `asc`, starting again from the first page.

  default: asc

  - `"asc"`

  - `"desc"`

- `page: optional string`

  Opaque pagination token from a previous response's `next_page` field. Pass this to retrieve the next page of results. Clients should treat this value as an opaque string and not attempt to parse or interpret its contents, as the format may change without notice.

- `tool_result_max_bytes: optional number`

  Truncate each text item inside a tool result to at most this many bytes (cut on a code-point boundary). Pass `-1` to request the server maximum (approximately 1 MiB); larger values are clamped to it. `0` is not a valid value.

  default: 10000, minimum: -1, maximum: 2147483647

- `tool_use_input_max_bytes: optional number`

  Truncate each tool-use input to at most this many bytes (cut on a code-point boundary so the result is valid UTF-8). Pass `-1` to request the server maximum (approximately 1 MiB); larger values are clamped to it. `0` is not a valid value.

  default: 10000, minimum: -1, maximum: 2147483647

### Headers

- `"anthropic-version": string`

  The version of the Claude API to use. Send an available version on every request. A request that sends any other value, including an empty one, returns a 400 error. This endpoint treats a request that omits this header as version `2023-06-01`; some other Compliance API endpoints return a 400 error instead.

  See [API versions](https://platform.claude.com/docs/en/api/versioning?sdk=http) for the available versions.

- `"x-api-key": optional string`

### Returns

- `data: array of object`

  Transcript turns for this page, in call order: oldest call first by default, newest call first with `order=desc`. The messages of one call carry the call's timestamp and follow each other in transcript order; a page boundary can fall between them.

  - `type: "compliance_local_session_message"`

    default: compliance_local_session_message

  - `id: string`

    Message identifier, prefixed `clsm_`. Stable for as long as the message's turn is retained: identifiers of retained turns do not change as older turns age out of the organization's retention period. The `retention_elapsed` placeholder's identifier is distinct from every retained turn's and changes only when further turns age out.

  - `content: array of Text or ToolUse or ToolResult`

    Content blocks within the message, discriminated on `type` (`text` / `tool_use` / `tool_result`: the same discriminator values as the claude.ai chat-messages endpoint; the tool variants omit `integration_name` and `mcp_server_url`, and `text` carries `truncated`). Extended-thinking content is never included. The request's `system` field is never included; a presence-only marker message is emitted when it was set. The request's `tools[]` definitions are never included as transcript messages. Project-level instructions (such as CLAUDE.md files) appear in the message stream as a user-role context block and are included. Empty when `provenance.type` is `content_unavailable`.

    - `Text object`

      Text content block.

      - `type: "text"`

        default: text

      - `text: string`

        Text content from the user or the assistant

      - `truncated: boolean`

        True when `text` was shortened by the server's fixed per-string bound (approximately 1 MiB), or when ancillary content the block carried (such as citations) was omitted, or when this block stands in for a non-text block whose content is not shown, or when it is an explanatory marker the server inserted (its text enclosed in square brackets, e.g. prefacing client-asserted history). There is no request parameter that raises the per-string bound.

        default: false

    - `ToolUse object`

      Tool invocation requested by the assistant.

      - `type: "tool_use"`

        default: tool_use

      - `id: string or null`

        Tool-use ID, e.g. 'toolu_01AbC...'

      - `input: string`

        Arguments passed to the tool, as a JSON-encoded string. May be shortened (see the `truncated` field); a truncated value is cut mid-document and is not valid JSON.

      - `name: string`

        Name of the tool invoked

      - `truncated: boolean`

        True when `input` was shortened. Pass `tool_use_input_max_bytes=-1` to request the server maximum.

        default: false

    - `ToolResult object`

      Result returned by a tool invocation.

      - `type: "tool_result"`

        default: tool_result

      - `content: array of object`

        Text content returned by the tool. Non-text item types are omitted and signalled via `truncated` with an in-band item-count marker.

        - `type: "text"`

          default: text

        - `text: string`

          Text returned by the tool

      - `is_error: boolean`

        True when the tool reported an error

      - `name: string`

        Name of the tool that produced this result

      - `tool_use_id: string or null`

        ID of the tool_use block this result responds to

      - `truncated: boolean`

        True when one or more text items in `content` were shortened or non-text items were omitted. Pass `tool_result_max_bytes=-1` to request the server maximum.

        default: false

  - `created_at: string`

    When the message was recorded (RFC 3339, UTC)

    format: date-time

  - `model: string or null`

    The model that served this assistant turn, as reported in the `model` field of the underlying Messages API response. Null on user messages and on any assistant message whose `provenance` is set: client-asserted history and synthetic markers were not produced by a model during this session, and for unavailable content the serving model is not known.

  - `provenance: ContentUnavailable or ClientAsserted or SyntheticMarker or null`

    Where this turn's content came from, discriminated on `type`. Null (the common case) means verified content: on an assistant message, content Claude produced during this session; on a user message, content the client sent in a user turn, not necessarily written by a person. `content_unavailable`: the turn's content cannot be returned and `content` is empty; `reason` says why. `client_asserted`: assistant content the client supplied as conversation history; `content` shows what the model received but its authorship is not verified; never on user-role messages. `synthetic_marker`: a transcript marker the endpoint generated rather than content either party sent during the session. Both `client_asserted` and `synthetic_marker` can result from normal request or client processing, not only client modification. Callers should tolerate unrecognized `type` values.

    - `ContentUnavailable object`

      The turn's content cannot be returned; `content` is empty.

      - `type: "content_unavailable"`

        default: content_unavailable

      - `reason: string`

        Why this turn's content cannot be returned, e.g. `not_captured` (the content was not captured for compliance retrieval), `client_aborted` (the client closed the connection or cancelled the request before the response completed, so the response was not captured for this turn; any partial output already streamed to the client is not included; assistant-role turns only), `cmek_key_revoked` (the content is encrypted under the organization's customer-managed key and that key is unavailable), `retention_elapsed` (the content lies past the organization's retention boundary; on the placeholder standing in for every pre-boundary turn), `oversize` (the message exceeds the server's per-message size bound even after per-block truncation), or `not_yet_available` (the turn was recorded less than about four hours ago and storage did not return its content, for example because it has not arrived yet). Callers should tolerate unrecognized values. The content of a `not_yet_available` turn is not guaranteed to arrive: a later read may return its content or a different reason, and a turn still missing after about four hours reads `not_captured`. To check again, read the session again from its first page; a page cursor you already hold may not return this turn again. When the content arrives, its messages can have different `id`s from this placeholder. `not_captured` is not proof that no record was stored: content that the storage layer's access policies withhold also reads `not_captured`, or `not_yet_available` while the turn is recent.

    - `ClientAsserted object`

      Assistant content the client supplied as conversation history
      rather than produced by Claude during this session. `content` shows
      what the model received but its authorship is not verified; this can
      result from normal request or client processing, not only client
      modification. Never on user-role messages.

      - `type: "client_asserted"`

        default: client_asserted

    - `SyntheticMarker object`

      A transcript marker generated by the endpoint rather than sent by
      either party during the session. Marker messages indicate that the
      prompt history diverged from what was captured, that the request's
      `system` field was present but is not shown, or that earlier turns
      that a request re-sent as history were withheld because they cannot
      be dated against the child organization's data-retention period
      (only for organizations with a finite retention period; the request's
      new user input after its last assistant turn is not affected). The
      marker's text names the cause. Markers that report a mismatch with
      captured history can result from normal request or client processing,
      not only client modification.

      - `type: "synthetic_marker"`

        default: synthetic_marker

  - `role: "assistant" or "user"`

    Message role (`user` or `assistant`)

    - `"assistant"`

    - `"user"`

- `next_page: string or null`

  Opaque pagination cursor (prefixed `page_`) for the next page. Null when there is no further page. Treat as an opaque string; the format may change without notice.

- `session: object`

  The local session the messages belong to. `user.email_address` is always null on this endpoint; the messages endpoint does not resolve email addresses.

  - `type: "compliance_local_session"`

    default: compliance_local_session

  - `id: string`

    Local session identifier, prefixed `clls_`. Unique within the parent organization. Treat as an opaque string; the format may change without notice.

  - `created_at: string`

    Timestamp of the session's first retained inference call (RFC 3339, UTC). When a session's activity spans the child organization's retention boundary, calls older than the boundary are no longer reflected, so this value is the timestamp of the earliest retained call: always strictly after the boundary, never the boundary itself.

    format: date-time

  - `organization_uuid: string`

    UUID of the child organization the session belongs to

  - `product_surface: string or null`

    The product the session ran in: `cowork` (Cowork in Claude Desktop on the user's machine); `claude_code` (Claude Code); `claude_science` (Claude Science); `claude_in_chrome` (the Claude in Chrome browser extension's built-in chat); `office_agents/excel`, `office_agents/powerpoint`, `office_agents/word` or `office_agents/outlook` (Claude for Microsoft 365, by app); `office_agents/google_docs`, `office_agents/google_sheets` or `office_agents/google_slides` (the Claude add-ins for Google Docs, Google Sheets, and Google Slides, by app); or `office_agents` alone (Claude for Microsoft 365 or one of the Google add-ins, app not identified). New values appear as coverage expands; treat unrecognized values as opaque. `null` when the surface was not recorded.

  - `tags: map[string]`

    The tags that the session's latest retained inference call was sent with, as each tag key's text mapped to its value's text. A tag change shows after the session's next call. Empty when that call had no tags, such as one made in a project, or when the organization's tags aren't served.

  - `truncated: boolean`

    True when the session has more inference calls than the service can return for one session (100,000). The messages endpoint then returns only the session's earliest calls, up to that many, and ends before the session does; `updated_at` is a lower bound on the latest call and can differ between the list and retrieve endpoints. False for every session within that bound.

    default: false

  - `updated_at: string`

    Timestamp of the session's last retained inference call (RFC 3339, UTC). Always at or after `created_at`. When a session's activity spans the child organization's retention boundary, calls older than the boundary are no longer reflected — but because retention removes only the oldest calls, this value (unlike `created_at`) is unaffected until the entire session has aged out. On the list endpoint this value is a lower bound: for a session still active at a page boundary or the upper end of a `created_at` window it can momentarily lag the session's true last activity. Retrieving the session, or its messages, always reflects the exact latest retained call.

    format: date-time

  - `user: object`

    The authenticated user at the time of the session. Always set; `user.id` is always populated. `user.email_address` is null when the user's account has been deleted or the user is no longer a member of an organization the key may read.

    - `id: string`

      User identifier (tagged ID, prefixed `user_`). Always set, so attribution survives after the user's account is deleted or the user leaves the organizations the key may read.

    - `email_address: string or null`

      User's email address. Null when the user's account has been deleted or the user is no longer a member of an organization the key may read. The messages endpoint does not resolve email addresses; this field is always null there.

  - `workspace_id: string or null`

    Workspace identifier (tagged ID, prefixed `wrkspc_`). Null for sessions not attributed to a workspace.

### Example

```bash
curl https://api.anthropic.com/v1/compliance/apps/sessions/local/$LOCAL_SESSION_ID/messages \
    -H 'anthropic-version: 2026-10-21' \
    -H "Authorization: Bearer $ANTHROPIC_COMPLIANCE_API_KEY"
```

#### Response (200)

```json
{
  "data": [
    {
      "id": "clsm_eyJ2IjoxLCJsIjoi…",
      "content": [
        {
          "text": "text",
          "truncated": true,
          "type": "text"
        }
      ],
      "created_at": "2025-03-12T18:22:41.123456Z",
      "model": "claude-opus-5",
      "provenance": null,
      "role": "assistant",
      "type": "compliance_local_session_message"
    }
  ],
  "next_page": "page_eyJ2IjoxLCJmIjoibSIs…",
  "session": {
    "id": "clls_eyJ2IjoxLCJvIjoiOWEx…",
    "created_at": "2025-03-12T18:22:41.123456Z",
    "organization_uuid": "a1b2c3d4-e5f6-4789-a012-3456789abcde",
    "product_surface": "cowork",
    "tags": {
      "foo": "string"
    },
    "truncated": true,
    "type": "compliance_local_session",
    "updated_at": "2025-03-12T18:22:41.123456Z",
    "user": {
      "id": "user_01WxYzAbCdEfGhJkMnPqRsTu",
      "email_address": "jane.doe@example.com"
    },
    "workspace_id": "wrkspc_01SvYKoWVRVHoEbwESNvzYdR"
  }
}
```

## Domain types

### Message List Response

- `MessageListResponse object`

  A single user or assistant turn in a local session transcript.

  - `type: "compliance_local_session_message"`

    default: compliance_local_session_message

  - `id: string`

    Message identifier, prefixed `clsm_`. Stable for as long as the message's turn is retained: identifiers of retained turns do not change as older turns age out of the organization's retention period. The `retention_elapsed` placeholder's identifier is distinct from every retained turn's and changes only when further turns age out.

  - `content: array of Text or ToolUse or ToolResult`

    Content blocks within the message, discriminated on `type` (`text` / `tool_use` / `tool_result`: the same discriminator values as the claude.ai chat-messages endpoint; the tool variants omit `integration_name` and `mcp_server_url`, and `text` carries `truncated`). Extended-thinking content is never included. The request's `system` field is never included; a presence-only marker message is emitted when it was set. The request's `tools[]` definitions are never included as transcript messages. Project-level instructions (such as CLAUDE.md files) appear in the message stream as a user-role context block and are included. Empty when `provenance.type` is `content_unavailable`.

    - `Text object`

      Text content block.

      - `type: "text"`

        default: text

      - `text: string`

        Text content from the user or the assistant

      - `truncated: boolean`

        True when `text` was shortened by the server's fixed per-string bound (approximately 1 MiB), or when ancillary content the block carried (such as citations) was omitted, or when this block stands in for a non-text block whose content is not shown, or when it is an explanatory marker the server inserted (its text enclosed in square brackets, e.g. prefacing client-asserted history). There is no request parameter that raises the per-string bound.

        default: false

    - `ToolUse object`

      Tool invocation requested by the assistant.

      - `type: "tool_use"`

        default: tool_use

      - `id: string or null`

        Tool-use ID, e.g. 'toolu_01AbC...'

      - `input: string`

        Arguments passed to the tool, as a JSON-encoded string. May be shortened (see the `truncated` field); a truncated value is cut mid-document and is not valid JSON.

      - `name: string`

        Name of the tool invoked

      - `truncated: boolean`

        True when `input` was shortened. Pass `tool_use_input_max_bytes=-1` to request the server maximum.

        default: false

    - `ToolResult object`

      Result returned by a tool invocation.

      - `type: "tool_result"`

        default: tool_result

      - `content: array of object`

        Text content returned by the tool. Non-text item types are omitted and signalled via `truncated` with an in-band item-count marker.

        - `type: "text"`

          default: text

        - `text: string`

          Text returned by the tool

      - `is_error: boolean`

        True when the tool reported an error

      - `name: string`

        Name of the tool that produced this result

      - `tool_use_id: string or null`

        ID of the tool_use block this result responds to

      - `truncated: boolean`

        True when one or more text items in `content` were shortened or non-text items were omitted. Pass `tool_result_max_bytes=-1` to request the server maximum.

        default: false

  - `created_at: string`

    When the message was recorded (RFC 3339, UTC)

    format: date-time

  - `model: string or null`

    The model that served this assistant turn, as reported in the `model` field of the underlying Messages API response. Null on user messages and on any assistant message whose `provenance` is set: client-asserted history and synthetic markers were not produced by a model during this session, and for unavailable content the serving model is not known.

  - `provenance: ContentUnavailable or ClientAsserted or SyntheticMarker or null`

    Where this turn's content came from, discriminated on `type`. Null (the common case) means verified content: on an assistant message, content Claude produced during this session; on a user message, content the client sent in a user turn, not necessarily written by a person. `content_unavailable`: the turn's content cannot be returned and `content` is empty; `reason` says why. `client_asserted`: assistant content the client supplied as conversation history; `content` shows what the model received but its authorship is not verified; never on user-role messages. `synthetic_marker`: a transcript marker the endpoint generated rather than content either party sent during the session. Both `client_asserted` and `synthetic_marker` can result from normal request or client processing, not only client modification. Callers should tolerate unrecognized `type` values.

    - `ContentUnavailable object`

      The turn's content cannot be returned; `content` is empty.

      - `type: "content_unavailable"`

        default: content_unavailable

      - `reason: string`

        Why this turn's content cannot be returned, e.g. `not_captured` (the content was not captured for compliance retrieval), `client_aborted` (the client closed the connection or cancelled the request before the response completed, so the response was not captured for this turn; any partial output already streamed to the client is not included; assistant-role turns only), `cmek_key_revoked` (the content is encrypted under the organization's customer-managed key and that key is unavailable), `retention_elapsed` (the content lies past the organization's retention boundary; on the placeholder standing in for every pre-boundary turn), `oversize` (the message exceeds the server's per-message size bound even after per-block truncation), or `not_yet_available` (the turn was recorded less than about four hours ago and storage did not return its content, for example because it has not arrived yet). Callers should tolerate unrecognized values. The content of a `not_yet_available` turn is not guaranteed to arrive: a later read may return its content or a different reason, and a turn still missing after about four hours reads `not_captured`. To check again, read the session again from its first page; a page cursor you already hold may not return this turn again. When the content arrives, its messages can have different `id`s from this placeholder. `not_captured` is not proof that no record was stored: content that the storage layer's access policies withhold also reads `not_captured`, or `not_yet_available` while the turn is recent.

    - `ClientAsserted object`

      Assistant content the client supplied as conversation history
      rather than produced by Claude during this session. `content` shows
      what the model received but its authorship is not verified; this can
      result from normal request or client processing, not only client
      modification. Never on user-role messages.

      - `type: "client_asserted"`

        default: client_asserted

    - `SyntheticMarker object`

      A transcript marker generated by the endpoint rather than sent by
      either party during the session. Marker messages indicate that the
      prompt history diverged from what was captured, that the request's
      `system` field was present but is not shown, or that earlier turns
      that a request re-sent as history were withheld because they cannot
      be dated against the child organization's data-retention period
      (only for organizations with a finite retention period; the request's
      new user input after its last assistant turn is not affected). The
      marker's text names the cause. Markers that report a mismatch with
      captured history can result from normal request or client processing,
      not only client modification.

      - `type: "synthetic_marker"`

        default: synthetic_marker

  - `role: "assistant" or "user"`

    Message role (`user` or `assistant`)

    - `"assistant"`

    - `"user"`