---
title: Messages
url: https://platform.claude.com/docs/en/api/compliance/apps/sessions/remote/messages
---

# Messages

## Retrieve remote session messages

**GET** `/v1/compliance/apps/sessions/remote/{claude_remote_session_id}/messages`

Retrieve one remote session's transcript: user prompts, assistant
responses, and tool calls and results. Thinking blocks and images are
not included. Some notes for the assistant that Claude's apps add to a user's
message, without showing them to the user, are withheld: such a `text` block
is returned empty with `added_as_context: true`. Other added text is returned
in full.

For some products, a session is returned as the messages of the user's chat
instead. Message text that the product did not show the user is left out. See
`truncated` and `content_unavailable`. An entry can also stand for input
outside the chat, such as a task or a reaction. Of a voice call, only what was
saved to the chat is returned. Such a session can gain messages without its
`updated_at` changing, so read it again periodically.

Such a session can also hold the assistant's tool calls, whether or not the
user saw them. A call is an `assistant` entry with `tool_use` blocks, and has
the arguments that the assistant asked for, before any change by the user. Its
result is a `user` entry with `tool_result` blocks and `sent_by_user_id` null,
and can include sensitive data and other people's messages. A block whose
arguments or result are withheld has `truncated` true, and an `assistant`
entry with `content_unavailable` true can stand for withheld calls. Entries
with `role` `control` hold permission requests and answers. Calls and
approvals can be incomplete, and neither an `allow` nor a result proves that a
call ran.

Messages are returned oldest first by default; pass `order=desc` to
reverse. Pagination uses the same `page`/`next_page` scheme as the
list endpoint, with at most `limit` messages per page (default 100,
maximum 1000); keep paginating until `next_page` is null.
`tool_use_input_max_bytes` and `tool_result_max_bytes` cap how many
bytes of each tool-use input and each tool-result text item are
returned; a block shortened by either cap carries `truncated: true`.

The response embeds the session's metadata under `session` alongside
the paginated `data` array. On this endpoint `session.user.email_address`
and `session.started_by_user` are always null; read them from the list
endpoint instead.

Returns 404 while the session is still `pending`, for deleted sessions,
and for sessions outside the organizations the key may read. A
malformed session identifier returns 400.

Returns 403 with the `error_code` `organization_compliance_restricted` in
`error.details` when the session's organization, or the key's own
organization, has compliance settings that do not allow its remote
sessions to be read through the Compliance API. A retry does not help
until those settings change.

### Path parameters

- `claude_remote_session_id: string`

  The remote session identifier (`cse_...`) to retrieve

### Query parameters

- `limit: optional number`

  Maximum results (default: 100, max: 1000)

  default: 100, minimum: 1, maximum: 1000

- `order: optional "asc" or "desc"`

  Sort direction. `asc` (oldest-first) or `desc`.

  default: asc

  - `"asc"`

  - `"desc"`

- `page: optional string`

  Opaque pagination token from a previous response's `next_page` field. Pass this to retrieve the next page of results. Clients should treat this value as an opaque string and not attempt to parse or interpret its contents, as the format may change without notice.

- `tool_result_max_bytes: optional number`

  Truncate each text item inside a tool result to at most this many bytes (cut on a code-point boundary). Pass `-1` to request the server maximum. `0` is not a valid value.

  default: 10000, minimum: -1, maximum: 2147483647

- `tool_use_input_max_bytes: optional number`

  Truncate each tool-use input to at most this many bytes (cut on a code-point boundary so the result is valid UTF-8). Pass `-1` to request the server maximum. `0` is not a valid value.

  default: 10000, minimum: -1, maximum: 2147483647

### Headers

- `"anthropic-version": string`

  The version of the Claude API to use. Send an available version on every request. A request that sends any other value, including an empty one, returns a 400 error. This endpoint treats a request that omits this header as version `2023-06-01`; some other Compliance API endpoints return a 400 error instead.

  See [API versions](https://platform.claude.com/docs/en/api/versioning?sdk=http) for the available versions.

- `"x-api-key": optional string`

### Returns

- `data: array of object`

  Transcript turns for this page, ordered by transcript position. `created_at` is a commit timestamp and may tie or invert under concurrent writes; do not re-sort by it.

  - `id: string`

    Unique identifier for the message, e.g. `csev_abc123`

  - `content: array of Text or ToolUse or ToolResult or Control`

    Content blocks within the message

    - `Text object`

      Text content block.

      - `type: "text"`

        default: text

      - `added_as_context: boolean`

        True when the server recognized this text block, by its exact wording, as a note that a Claude app adds to a user's message for the assistant, and withheld it: `text` is then empty. The match is on the text alone, so it does not prove that an app wrote the block. False does not mean that the user typed the text: other added text, including some of the apps' notes, is exported in full. Always false on assistant messages.

        default: false

      - `text: string`

        Text content from the user or the assistant. Empty when the text is withheld: see `added_as_context`.

      - `truncated: boolean`

        True when `text` exceeded the server-defined maximum (approximately 1 MiB) and was shortened, or is Claude Code's placeholder for content too large to store. On a session that is returned as the messages of the user's chat, also true when part of the message is left out: for example its files, the words before an edit, or wording that an app added for the assistant. In such a `user` message, a paragraph that is exactly `[…]` can stand for words left out. Not every omission has one, and a user can type one, so read this field, not the mark. False does not show that the text is all that the assistant received.

        default: false

    - `ToolUse object`

      Tool invocation requested by the assistant.

      - `type: "tool_use"`

        default: tool_use

      - `id: string or null`

        Tool-use ID, e.g. 'toolu_01AbC...'

      - `input: string`

        Arguments passed to the tool, as a JSON-encoded string. May be shortened — see the `truncated` field

      - `name: string`

        Name of the tool invoked

      - `truncated: boolean`

        True when `input` was shortened. Pass `tool_use_input_max_bytes=-1` to request full content, subject to the server-side maximum. Also true when the arguments are withheld, whatever limit the request sets.

        default: false

    - `ToolResult object`

      Result returned by a tool invocation.

      - `type: "tool_result"`

        default: tool_result

      - `content: array of object`

        Text content returned by the tool. Non-text item types are omitted.

        - `type: "text"`

          default: text

        - `text: string`

          Text returned by the tool

      - `is_error: boolean`

        True when the tool reported an error

      - `name: string`

        Name of the tool that produced this result

      - `tool_use_id: string or null`

        ID of the tool_use block this result responds to

      - `truncated: boolean`

        True when one or more text items in `content` were shortened, or `content` is Claude Code's placeholder for content too large to store. Pass `tool_result_max_bytes=-1` to request the full content of shortened items, subject to the server-side maximum. Also true when the result is withheld, whatever limit the request sets.

        default: false

    - `Control object`

      A control event in a remote session, such as a permission request for a tool
      call, an answer to one, or a request about a tool call on the user's own computer.
      Carries identifiers and decisions only, not the tool's input or output. More
      values may be added to `subtype`, `decided_by`, `scope`, `reason`,
      `approval_basis`, `caller_permission_mode` and `code`.

      - `type: "control"`

        default: control

      - `approval_basis: string or null`

        For `remote_tool_call`: how the request was allowed. `attested` (the server matched the call to an approval from the user's Claude app), `carried` (it was sent as allowed on another basis, which does not show whether a person approved the call) or `ask` (it was not sent as allowed, which includes a request to decline a call or to say what became of it). Null when the server sent the request as the session wrote it; `decision` and `caller_permission_mode` are then null too.

      - `caller_permission_mode: string or null`

        For `remote_tool_call`: the permission mode that the server sent with the request, e.g. `default`, `plan` or `acceptEdits`. It can differ from the session's own. A session that bypasses permissions shows `auto` or a stricter mode.

      - `code: string or null`

        For `remote_tool_result`: why the server refused the request. `no_approval` (it found no approval that matches), `policy_refused` (a policy, setting or limit does not allow it), `trusted_device_required` (it did not confirm that the session is on a trusted device), `unbound` (it did not confirm that the session has a linked computer), `tool_host_no_live_grant`, `bind_surface` or `not_served` (it could not send the request by this route, and the session can have another), `serving_disabled` (it was not sending requests at the time, or the request was canceled), or `invalid_request` or `unsupported_protocol` (it could not read the request).

      - `decided_by: "none" or "service" or "user" or null`

        For `permission_response`: who answered. `user` (sent from the session owner's signed-in Claude app, which does not show that a person was present), `service` (Anthropic decided) or `none` (nobody answered). Null when not known.

        - `"none"`

        - `"service"`

        - `"user"`

      - `decision: "allow" or "deny" or null`

        For `permission_response`: `allow` or `deny`, or null when the server cannot tell what the answer decided. For `remote_tool_call`: `allow` when the request was sent as allowed, `deny` when the session reported that the call was declined, and otherwise null. Null on other events.

        - `"allow"`

        - `"deny"`

      - `host: string or null`

        For `remote_tool_call` and `remote_tool_result`: the name of the computer that the call was for, as the session reported it, or `unknown` on a `remote_tool_result` whose request named none.

      - `input_sha256: string or null`

        For `remote_tool_call`: a SHA-256 hash of the arguments sent with the request, in hexadecimal. Equal arguments have equal hashes. A request to say what became of a call may not have that call's arguments.

      - `reason: "error" or "expired" or "no_user_present" or 3 more or null`

        For `permission_response`: why the call was denied. `expired` (nobody answered in time), `no_user_present` (nobody was there to ask), `error` (the request could not be shown or answered), `policy` (a rule or setting refused the call), `stopped` (the turn was stopped) or `other`. Null on an allow, and when not known.

        - `"error"`

        - `"expired"`

        - `"no_user_present"`

        - `"other"`

        - `"policy"`

        - `"stopped"`

      - `replay: boolean or null`

        True on a copy of an earlier event. Null otherwise, or when not known.

      - `request_id: string or null`

        Identifier shared by a request and its answers. Null when not known or withheld.

      - `scope: "always" or "once" or "other" or 2 more or null`

        For `permission_response`: how far an allow reaches. `once` (this call), `session` (later calls of the tool in this session), `site` (later calls for one website), `always` (the user's other sessions too) or `other` (more than this call, in another way). Null on a deny, and when not known.

        - `"always"`

        - `"once"`

        - `"other"`

        - `"session"`

        - `"site"`

      - `subtype: string`

        `permission_request` (a request for permission to call a tool), `permission_response` (an answer to one), `remote_tool_call` (the server sent the user's computer a request to make a tool call, to decline it, or to say what became of it) or `remote_tool_result` (the server refused such a request). A call can have several of the last two, and none shows whether the computer ran it. A block with another value can have further fields. Keep it rather than treating it as an error.

      - `tool_name: string or null`

        Name of the tool the event concerns. On a `remote_tool_call`, it is the name on the computer, which can differ from the `tool_use` block's `name`. Null when not known or withheld.

      - `tool_use_id: string or null`

        ID of the `tool_use` block this event concerns, e.g. 'toolu_01AbC...'. That block may not be returned. Null when not known or withheld.

      - `truncated: boolean`

        Always false. Every content block has this field.

        default: false

  - `content_unavailable: boolean`

    True when the stored content could not be returned — it could not be decrypted, or it exceeded the server's per-event size bound. `content` is empty in that case; this distinguishes 'no content' from 'content withheld'. Also true on an entry that is not a message and stands in for stored records this endpoint does not return, and, on a session that is returned as the messages of the user's chat, on a message whose text is withheld and on an entry that stands for withheld tool calls.

    default: false

  - `created_at: string`

    When the message was recorded (RFC 3339, UTC)

    format: date-time

  - `delivery: PollEvent or SessionNotice or QueuedNotification or Unknown or null`

    Set on a message the session received outside its own turns, except as noted below; null on every other entry. This is the attribution for a delivered message: key on these fields, not on the message's first text line, which is written for people reading the transcript. An entry that holds several events has one text block per event; `delivery` describes the first event that names a sender. A delivered message whose content is withheld for size keeps its `delivery`. If its content could not be read, a `poll_event` has `delivery` null; other types carry only `type`, with every other field null, or, if stored before 2026-08-17 UTC, may have `delivery` null. Every value was recorded by the server when it delivered the message, never taken from the message text. More types may be added; treat a `type` you do not recognize as `unknown`.

    - `PollEvent object`

      An event delivered to the session, with or without a Poll tool call: another
      person's Slack message, another bot's post, a wake-up, or an event from a
      source the session subscribed to.

      - `type: "poll_event"`

        default: poll_event

      - `authority: "human_other" or "human_principal" or "peer_agent" or "world_event" or null`

        How the session treats the event, as the server classed it. It does not say who sent the event: a Claude session's Slack post is `world_event`. The values are `human_principal` (a person the server trusts to direct the session on its user's behalf), `human_other` (a person not treated as directing the session for this event), `peer_agent` (treated as another agent) and `world_event` (treated as something the session observed rather than was sent). Null when the server recorded none, or a class this version of the API does not list.

        - `"human_other"`

        - `"human_principal"`

        - `"peer_agent"`

        - `"world_event"`

      - `event_kind: string or null`

        What kind of event was delivered, for example `slack_message`.

      - `sender: SlackUser or SlackBot or SubscribedSource or 2 more or null`

        Who sent the event. Null when the server recorded no single sender: for example a wake-up, reactions from several people, or some bot posts.

        - `SlackUser object`

          A Slack user account: usually a person, though an app's bot user has one too.
          On an edit or deletion, it is the message's author.

          - `type: "slack_user"`

            default: slack_user

          - `user_id: string`

            The account's Slack user ID.

        - `SlackBot object`

          A bot on Slack.

          - `type: "slack_bot"`

            default: slack_bot

          - `bot_id: string`

            Its Slack ID.

        - `SubscribedSource object`

          A source the session subscribed to.

          - `type: "subscribed_source"`

            default: subscribed_source

          - `name: string`

            The source's name.

        - `Server object`

          The server itself sent the event.

          - `type: "server"`

            default: server

        - `Unknown object`

          A sender this version of the API does not describe yet.

          - `type: "unknown"`

            default: unknown

      - `sent_at: string or null`

        When the event was sent (RFC 3339, as the server recorded it): when the Slack message was posted, or when an event from a subscribed source was delivered. Null when the server recorded no time.

    - `SessionNotice object`

      A notice from another remote session or from the server.

      - `type: "session_notice"`

        default: session_notice

      - `notice_class: string or null`

        What kind of notice it is, for example `session_message`.

      - `sender_session_id: string or null`

        The sending remote session's identifier, prefixed `cse_`. Null when the server recorded no sender or the recorded sender is not a session identifier.

    - `QueuedNotification object`

      A notification placed in the session's notification queue, such as a
      pull-request comment, whether or not the session has read it.

      - `type: "queued_notification"`

        default: queued_notification

      - `origin: string or null`

        Where the notification came from, for example `github_webhook`.

      - `queued_at: string or null`

        When the notification was queued (RFC 3339, as the server recorded it). Null when the server recorded no time.

    - `Unknown object`

      A message delivered in a way this version of the API does not describe yet.

      - `type: "unknown"`

        default: unknown

  - `role: "assistant" or "control" or "user"`

    Entry role: `user`, `assistant`, or `control` for a control event, such as a permission request, an answer to one, or a request about a tool call on the user's own computer. A `control` entry can hold other blocks too.

    - `"assistant"`

    - `"control"`

    - `"user"`

  - `sent_by_user_id: string or null`

    Identifier of the human account that sent this turn on an agent-owned session. Often null on user-owned sessions, and null there does not mean that the session's `user` sent the turn. Can also be null on an agent-owned session, where several people may take part, when the turn cannot be attributed to one human account (for example, no sender was recorded). On an entry for a permission request or answer, set only where `decided_by` is `user`.

- `next_page: string or null`

  Opaque page token; pass as `page` to retrieve the next page. Null when no rows exist after this page. Treat this value as opaque; do not parse or store it long-term, as the format may change without notice.

- `session: object`

  Session metadata. `started_by_user`, `user.email_address`, `claude_project_id`, and `slack` are always null on this endpoint.

  - `id: string`

    Remote session identifier

  - `agent_id: string or null`

    Identifier of the automated agent that owns the session. Null for user-owned sessions. At most one of `user` and `agent_id` is set.

  - `claude_project_id: string or null`

    ID of the project the session is bound to, as the projects endpoints return it. Null when the session has no project binding.

  - `created_at: string`

    When the session was created (RFC 3339, UTC)

    format: date-time

  - `organization_uuid: string`

    UUID of the organization the session belongs to

  - `product_surface: string or null`

    The Claude product the session was created from. Currently `cowork_remote`, for Cowork sessions started on claude.ai web or mobile, `claude_tag`, for Claude Tag sessions started in Slack, `claude_in_slack_legacy`, for sessions of the earlier Claude in Slack app, and `claude_projects`, for the sessions of a project whose `is_coordinated` is true. More values will appear as other surfaces launch, so treat any unrecognized value as an unclassified surface rather than an error. Null for sessions created before this field was recorded, for surfaces that do not stamp it, and for unrecognized tag values.

  - `scheduled_task_id: string or null`

    ID of the scheduled task whose run started the session, prefixed `trig_`. The task may no longer exist. Null when no task is recorded, even if a task started or ran in the session.

  - `scheduled_task_trigger: "api" or "github_event" or "on_demand" or "scheduled" or null`

    What started the scheduled task's run that created the session: its schedule (`scheduled`), a GitHub event (`github_event`), a call to the task's endpoint (`api`) or a request to run it now (`on_demand`). More values may be added. Set only on sessions returned as the user's chat. Null when not known, and always on the list endpoint.

    - `"api"`

    - `"github_event"`

    - `"on_demand"`

    - `"scheduled"`

  - `slack: object or null`

    A Claude Tag session's Slack conversation: the thread, channel or direct message that the session serves now, or null while that is a thread with no first message yet; otherwise the most recent thread that it served; otherwise the whole channel that it was created for. A whole direct message is not named once its session stops serving it. Null for a session whose `product_surface` is not `claude_tag`, for every session while the list is not narrowed to the products that it serves, and where no conversation is recorded, so null does not show that the session served none. It can change, or become null, while the session exists, and that alone does not move `updated_at`. Always null on the messages endpoint.

    - `channel_id: string`

      Slack's identifier of the channel, e.g. `C0456EFGH`, or of the direct message, e.g. `D0789JKLM`.

    - `thread_id: string or null`

      Slack's identifier of the thread: the `ts` of its first message, e.g. `1700000000.000100`, which Slack and the Activity Feed name `thread_ts`. It is unique only within `channel_id`. Null when the conversation is a whole channel or direct message.

    - `workspace_id: string or null`

      Slack's identifier of the workspace, e.g. `T0123ABCD`, or of the Slack Enterprise Grid, e.g. `E0123ABCD`, where the conversation is recorded under the Grid and not one of its workspaces. Some older workspace identifiers also begin with `E`. Null when neither is recorded.

  - `started_by_user: object or null`

    The user who initiated an agent-owned session (for example, by mentioning Claude in Slack or via a scheduled trigger). Null for user-owned sessions — where the session's `user` started it — and for agent sessions with no human initiator. For initiators no longer a member of an organization the key may read, the object is populated with `email_address` null.

    - `id: string`

      User identifier

    - `email_address: string or null`

      User's email address. Null when the user is no longer a member of an organization the key may read — `id` remains set so attribution is preserved. The messages endpoint does not resolve email addresses; this field is always null there.

  - `status: string`

    Session lifecycle state. One of `active`, `paused`, `archived`, or `failed` — the lifecycle states the owning product surface exposes — plus `pending`, a brief transient state that resolves before any transcript content exists. The list endpoint includes `pending`; the messages endpoint returns 404 for it. Deleted sessions are not returned on either endpoint. Treat unrecognized values as an unknown state rather than an error.

  - `tags: map[string]`

    The tags set on the session itself, as each tag key's text mapped to its value's text. Empty when the session has no tags, while it is in a project, or when its tags aren't served. It can also be empty for a session stored under a customer-managed key, or if the organization's data is kept for a limited time, so empty doesn't always mean that the session has no tags.

  - `updated_at: string`

    When the session was last modified (RFC 3339, UTC)

    format: date-time

  - `user: object or null`

    The user who owns the session. Null for sessions owned by an automated agent rather than a user. At most one of `user` and `agent_id` is set. For users no longer a member of an organization the key may read, the object is populated with `email_address` null.

    - `id: string`

      User identifier

    - `email_address: string or null`

      User's email address. Null when the user is no longer a member of an organization the key may read — `id` remains set so attribution is preserved. The messages endpoint does not resolve email addresses; this field is always null there.

### Example

```bash
curl https://api.anthropic.com/v1/compliance/apps/sessions/remote/$CLAUDE_REMOTE_SESSION_ID/messages \
    -H 'anthropic-version: 2026-10-21' \
    -H "Authorization: Bearer $ANTHROPIC_COMPLIANCE_API_KEY"
```

#### Response (200)

```json
{
  "data": [
    {
      "id": "id",
      "content": [
        {
          "added_as_context": true,
          "text": "text",
          "truncated": true,
          "type": "text"
        }
      ],
      "content_unavailable": true,
      "created_at": "2019-12-27T18:11:19.117Z",
      "delivery": {
        "authority": "human_other",
        "event_kind": "event_kind",
        "sender": {
          "type": "slack_user",
          "user_id": "user_id"
        },
        "sent_at": "sent_at",
        "type": "poll_event"
      },
      "role": "assistant",
      "sent_by_user_id": "sent_by_user_id"
    }
  ],
  "next_page": "next_page",
  "session": {
    "id": "id",
    "agent_id": "agent_id",
    "claude_project_id": "claude_project_id",
    "created_at": "2019-12-27T18:11:19.117Z",
    "organization_uuid": "organization_uuid",
    "product_surface": "product_surface",
    "scheduled_task_id": "scheduled_task_id",
    "scheduled_task_trigger": "api",
    "slack": {
      "channel_id": "channel_id",
      "thread_id": "thread_id",
      "workspace_id": "workspace_id"
    },
    "started_by_user": {
      "id": "id",
      "email_address": "email_address"
    },
    "status": "status",
    "tags": {
      "foo": "string"
    },
    "updated_at": "2019-12-27T18:11:19.117Z",
    "user": {
      "id": "id",
      "email_address": "email_address"
    }
  }
}
```

## Domain types

### Message List Response

- `MessageListResponse object`

  A single entry in a remote session transcript.

  `content` is a discriminated union of `text`, `tool_use`, `tool_result`
  and `control` blocks.

  - `id: string`

    Unique identifier for the message, e.g. `csev_abc123`

  - `content: array of Text or ToolUse or ToolResult or Control`

    Content blocks within the message

    - `Text object`

      Text content block.

      - `type: "text"`

        default: text

      - `added_as_context: boolean`

        True when the server recognized this text block, by its exact wording, as a note that a Claude app adds to a user's message for the assistant, and withheld it: `text` is then empty. The match is on the text alone, so it does not prove that an app wrote the block. False does not mean that the user typed the text: other added text, including some of the apps' notes, is exported in full. Always false on assistant messages.

        default: false

      - `text: string`

        Text content from the user or the assistant. Empty when the text is withheld: see `added_as_context`.

      - `truncated: boolean`

        True when `text` exceeded the server-defined maximum (approximately 1 MiB) and was shortened, or is Claude Code's placeholder for content too large to store. On a session that is returned as the messages of the user's chat, also true when part of the message is left out: for example its files, the words before an edit, or wording that an app added for the assistant. In such a `user` message, a paragraph that is exactly `[…]` can stand for words left out. Not every omission has one, and a user can type one, so read this field, not the mark. False does not show that the text is all that the assistant received.

        default: false

    - `ToolUse object`

      Tool invocation requested by the assistant.

      - `type: "tool_use"`

        default: tool_use

      - `id: string or null`

        Tool-use ID, e.g. 'toolu_01AbC...'

      - `input: string`

        Arguments passed to the tool, as a JSON-encoded string. May be shortened — see the `truncated` field

      - `name: string`

        Name of the tool invoked

      - `truncated: boolean`

        True when `input` was shortened. Pass `tool_use_input_max_bytes=-1` to request full content, subject to the server-side maximum. Also true when the arguments are withheld, whatever limit the request sets.

        default: false

    - `ToolResult object`

      Result returned by a tool invocation.

      - `type: "tool_result"`

        default: tool_result

      - `content: array of object`

        Text content returned by the tool. Non-text item types are omitted.

        - `type: "text"`

          default: text

        - `text: string`

          Text returned by the tool

      - `is_error: boolean`

        True when the tool reported an error

      - `name: string`

        Name of the tool that produced this result

      - `tool_use_id: string or null`

        ID of the tool_use block this result responds to

      - `truncated: boolean`

        True when one or more text items in `content` were shortened, or `content` is Claude Code's placeholder for content too large to store. Pass `tool_result_max_bytes=-1` to request the full content of shortened items, subject to the server-side maximum. Also true when the result is withheld, whatever limit the request sets.

        default: false

    - `Control object`

      A control event in a remote session, such as a permission request for a tool
      call, an answer to one, or a request about a tool call on the user's own computer.
      Carries identifiers and decisions only, not the tool's input or output. More
      values may be added to `subtype`, `decided_by`, `scope`, `reason`,
      `approval_basis`, `caller_permission_mode` and `code`.

      - `type: "control"`

        default: control

      - `approval_basis: string or null`

        For `remote_tool_call`: how the request was allowed. `attested` (the server matched the call to an approval from the user's Claude app), `carried` (it was sent as allowed on another basis, which does not show whether a person approved the call) or `ask` (it was not sent as allowed, which includes a request to decline a call or to say what became of it). Null when the server sent the request as the session wrote it; `decision` and `caller_permission_mode` are then null too.

      - `caller_permission_mode: string or null`

        For `remote_tool_call`: the permission mode that the server sent with the request, e.g. `default`, `plan` or `acceptEdits`. It can differ from the session's own. A session that bypasses permissions shows `auto` or a stricter mode.

      - `code: string or null`

        For `remote_tool_result`: why the server refused the request. `no_approval` (it found no approval that matches), `policy_refused` (a policy, setting or limit does not allow it), `trusted_device_required` (it did not confirm that the session is on a trusted device), `unbound` (it did not confirm that the session has a linked computer), `tool_host_no_live_grant`, `bind_surface` or `not_served` (it could not send the request by this route, and the session can have another), `serving_disabled` (it was not sending requests at the time, or the request was canceled), or `invalid_request` or `unsupported_protocol` (it could not read the request).

      - `decided_by: "none" or "service" or "user" or null`

        For `permission_response`: who answered. `user` (sent from the session owner's signed-in Claude app, which does not show that a person was present), `service` (Anthropic decided) or `none` (nobody answered). Null when not known.

        - `"none"`

        - `"service"`

        - `"user"`

      - `decision: "allow" or "deny" or null`

        For `permission_response`: `allow` or `deny`, or null when the server cannot tell what the answer decided. For `remote_tool_call`: `allow` when the request was sent as allowed, `deny` when the session reported that the call was declined, and otherwise null. Null on other events.

        - `"allow"`

        - `"deny"`

      - `host: string or null`

        For `remote_tool_call` and `remote_tool_result`: the name of the computer that the call was for, as the session reported it, or `unknown` on a `remote_tool_result` whose request named none.

      - `input_sha256: string or null`

        For `remote_tool_call`: a SHA-256 hash of the arguments sent with the request, in hexadecimal. Equal arguments have equal hashes. A request to say what became of a call may not have that call's arguments.

      - `reason: "error" or "expired" or "no_user_present" or 3 more or null`

        For `permission_response`: why the call was denied. `expired` (nobody answered in time), `no_user_present` (nobody was there to ask), `error` (the request could not be shown or answered), `policy` (a rule or setting refused the call), `stopped` (the turn was stopped) or `other`. Null on an allow, and when not known.

        - `"error"`

        - `"expired"`

        - `"no_user_present"`

        - `"other"`

        - `"policy"`

        - `"stopped"`

      - `replay: boolean or null`

        True on a copy of an earlier event. Null otherwise, or when not known.

      - `request_id: string or null`

        Identifier shared by a request and its answers. Null when not known or withheld.

      - `scope: "always" or "once" or "other" or 2 more or null`

        For `permission_response`: how far an allow reaches. `once` (this call), `session` (later calls of the tool in this session), `site` (later calls for one website), `always` (the user's other sessions too) or `other` (more than this call, in another way). Null on a deny, and when not known.

        - `"always"`

        - `"once"`

        - `"other"`

        - `"session"`

        - `"site"`

      - `subtype: string`

        `permission_request` (a request for permission to call a tool), `permission_response` (an answer to one), `remote_tool_call` (the server sent the user's computer a request to make a tool call, to decline it, or to say what became of it) or `remote_tool_result` (the server refused such a request). A call can have several of the last two, and none shows whether the computer ran it. A block with another value can have further fields. Keep it rather than treating it as an error.

      - `tool_name: string or null`

        Name of the tool the event concerns. On a `remote_tool_call`, it is the name on the computer, which can differ from the `tool_use` block's `name`. Null when not known or withheld.

      - `tool_use_id: string or null`

        ID of the `tool_use` block this event concerns, e.g. 'toolu_01AbC...'. That block may not be returned. Null when not known or withheld.

      - `truncated: boolean`

        Always false. Every content block has this field.

        default: false

  - `content_unavailable: boolean`

    True when the stored content could not be returned — it could not be decrypted, or it exceeded the server's per-event size bound. `content` is empty in that case; this distinguishes 'no content' from 'content withheld'. Also true on an entry that is not a message and stands in for stored records this endpoint does not return, and, on a session that is returned as the messages of the user's chat, on a message whose text is withheld and on an entry that stands for withheld tool calls.

    default: false

  - `created_at: string`

    When the message was recorded (RFC 3339, UTC)

    format: date-time

  - `delivery: PollEvent or SessionNotice or QueuedNotification or Unknown or null`

    Set on a message the session received outside its own turns, except as noted below; null on every other entry. This is the attribution for a delivered message: key on these fields, not on the message's first text line, which is written for people reading the transcript. An entry that holds several events has one text block per event; `delivery` describes the first event that names a sender. A delivered message whose content is withheld for size keeps its `delivery`. If its content could not be read, a `poll_event` has `delivery` null; other types carry only `type`, with every other field null, or, if stored before 2026-08-17 UTC, may have `delivery` null. Every value was recorded by the server when it delivered the message, never taken from the message text. More types may be added; treat a `type` you do not recognize as `unknown`.

    - `PollEvent object`

      An event delivered to the session, with or without a Poll tool call: another
      person's Slack message, another bot's post, a wake-up, or an event from a
      source the session subscribed to.

      - `type: "poll_event"`

        default: poll_event

      - `authority: "human_other" or "human_principal" or "peer_agent" or "world_event" or null`

        How the session treats the event, as the server classed it. It does not say who sent the event: a Claude session's Slack post is `world_event`. The values are `human_principal` (a person the server trusts to direct the session on its user's behalf), `human_other` (a person not treated as directing the session for this event), `peer_agent` (treated as another agent) and `world_event` (treated as something the session observed rather than was sent). Null when the server recorded none, or a class this version of the API does not list.

        - `"human_other"`

        - `"human_principal"`

        - `"peer_agent"`

        - `"world_event"`

      - `event_kind: string or null`

        What kind of event was delivered, for example `slack_message`.

      - `sender: SlackUser or SlackBot or SubscribedSource or 2 more or null`

        Who sent the event. Null when the server recorded no single sender: for example a wake-up, reactions from several people, or some bot posts.

        - `SlackUser object`

          A Slack user account: usually a person, though an app's bot user has one too.
          On an edit or deletion, it is the message's author.

          - `type: "slack_user"`

            default: slack_user

          - `user_id: string`

            The account's Slack user ID.

        - `SlackBot object`

          A bot on Slack.

          - `type: "slack_bot"`

            default: slack_bot

          - `bot_id: string`

            Its Slack ID.

        - `SubscribedSource object`

          A source the session subscribed to.

          - `type: "subscribed_source"`

            default: subscribed_source

          - `name: string`

            The source's name.

        - `Server object`

          The server itself sent the event.

          - `type: "server"`

            default: server

        - `Unknown object`

          A sender this version of the API does not describe yet.

          - `type: "unknown"`

            default: unknown

      - `sent_at: string or null`

        When the event was sent (RFC 3339, as the server recorded it): when the Slack message was posted, or when an event from a subscribed source was delivered. Null when the server recorded no time.

    - `SessionNotice object`

      A notice from another remote session or from the server.

      - `type: "session_notice"`

        default: session_notice

      - `notice_class: string or null`

        What kind of notice it is, for example `session_message`.

      - `sender_session_id: string or null`

        The sending remote session's identifier, prefixed `cse_`. Null when the server recorded no sender or the recorded sender is not a session identifier.

    - `QueuedNotification object`

      A notification placed in the session's notification queue, such as a
      pull-request comment, whether or not the session has read it.

      - `type: "queued_notification"`

        default: queued_notification

      - `origin: string or null`

        Where the notification came from, for example `github_webhook`.

      - `queued_at: string or null`

        When the notification was queued (RFC 3339, as the server recorded it). Null when the server recorded no time.

    - `Unknown object`

      A message delivered in a way this version of the API does not describe yet.

      - `type: "unknown"`

        default: unknown

  - `role: "assistant" or "control" or "user"`

    Entry role: `user`, `assistant`, or `control` for a control event, such as a permission request, an answer to one, or a request about a tool call on the user's own computer. A `control` entry can hold other blocks too.

    - `"assistant"`

    - `"control"`

    - `"user"`

  - `sent_by_user_id: string or null`

    Identifier of the human account that sent this turn on an agent-owned session. Often null on user-owned sessions, and null there does not mean that the session's `user` sent the turn. Can also be null on an agent-owned session, where several people may take part, when the turn cannot be attributed to one human account (for example, no sender was recorded). On an entry for a permission request or answer, set only where `decided_by` is `user`.