---
title: Organizations
url: https://platform.claude.com/docs/en/api/compliance/organizations
---

# Organizations

## List organizations

**GET** `/v1/compliance/organizations`

List organizations under the parent organization.

Returns organizations sorted by creation date in ascending order. Use
`limit` and `page` to paginate: each response includes `has_more` and a
`next_page` token to pass on the next request.

### Query parameters

- `limit: optional number`

  Maximum results (default: 1000, max: 1000)

  default: 1000, minimum: 1, maximum: 1000

- `page: optional string`

  Opaque pagination token from a previous response's `next_page` field. Pass this to retrieve the next page of results. Clients should treat this value as an opaque string and not attempt to parse or interpret its contents, as the format may change without notice.

### Headers

- `"anthropic-version": string`

  The version of the Claude API to use. Send an available version on every request. A request that sends any other value, including an empty one, returns a 400 error. This endpoint treats a request that omits this header as version `2023-06-01`; some other Compliance API endpoints return a 400 error instead.

  See [API versions](https://platform.claude.com/docs/en/api/versioning?sdk=http) for the available versions.

- `"x-api-key": optional string`

### Returns

- `data: array of object`

  List of organizations sorted by creation date, ascending

  - `created_at: string`

    Organization creation time (RFC 3339 format)

  - `name: string`

    Organization name

  - `uuid: string`

    Unique identifier for the organization (UUID format)

  - `organization_type: optional "claude_enterprise" or "claude_platform" or "claude_team" or null`

    The kind of organization: `claude_enterprise` for a claude.ai organization on the Enterprise plan, `claude_team` for a claude.ai organization on the Team plan, or `claude_platform` for a Claude Console organization. Null for an organization of any other kind. More values can be added; treat a value you don't recognize as you would null.

    - `"claude_enterprise"`

    - `"claude_platform"`

    - `"claude_team"`

- `has_more: boolean`

  Whether more records exist beyond the current result set

- `next_page: optional string or null`

  Token to retrieve the next page. Use this as the 'page' parameter in your next request

### Example

```bash
curl https://api.anthropic.com/v1/compliance/organizations \
    -H 'anthropic-version: 2026-10-21' \
    -H "Authorization: Bearer $ANTHROPIC_COMPLIANCE_API_KEY"
```

#### Response (200)

```json
{
  "data": [
    {
      "created_at": "2025-03-12T18:22:41.123456+00:00",
      "name": "Acme Corp",
      "uuid": "a1b2c3d4-e5f6-4789-a012-3456789abcde",
      "organization_type": "claude_enterprise"
    }
  ],
  "has_more": true,
  "next_page": "cGFnZV90b2tlbl9leGFtcGxlXzE3MzQ1Njc4OTA="
}
```

## Domain types

### Organization List Response

- `OrganizationListResponse object`

  Information about an organization.

  - `created_at: string`

    Organization creation time (RFC 3339 format)

  - `name: string`

    Organization name

  - `uuid: string`

    Unique identifier for the organization (UUID format)

  - `organization_type: optional "claude_enterprise" or "claude_platform" or "claude_team" or null`

    The kind of organization: `claude_enterprise` for a claude.ai organization on the Enterprise plan, `claude_team` for a claude.ai organization on the Team plan, or `claude_platform` for a Claude Console organization. Null for an organization of any other kind. More values can be added; treat a value you don't recognize as you would null.

    - `"claude_enterprise"`

    - `"claude_platform"`

    - `"claude_team"`

## Organizations › Users

### List organization users

**GET** `/v1/compliance/organizations/{org_uuid}/users`

List current user members of an organization.

#### Path parameters

- `org_uuid: string`

  The organization UUID

#### Query parameters

- `limit: optional number`

  Maximum results (default: 500, max: 1000)

  default: 500, minimum: 1, maximum: 1000

- `page: optional string`

  Opaque pagination token from a previous response's `next_page` field. Pass this to retrieve the next page of results. Clients should treat this value as an opaque string and not attempt to parse or interpret its contents, as the format may change without notice.

#### Headers

- `"anthropic-version": string`

  The version of the Claude API to use. Send an available version on every request. A request that sends any other value, including an empty one, returns a 400 error. This endpoint treats a request that omits this header as version `2023-06-01`; some other Compliance API endpoints return a 400 error instead.

  See [API versions](https://platform.claude.com/docs/en/api/versioning?sdk=http) for the available versions.

- `"x-api-key": optional string`

#### Returns

- `data: array of object`

  List of current organization members sorted by organization join date ascending

  - `id: string`

    User identifier (tagged ID)

  - `created_at: string`

    User account creation timestamp

    format: date-time

  - `email: string`

    User's current email address

  - `full_name: string`

    User's current full name

  - `organization_role: "admin" or "billing" or "claude_code_user" or 8 more`

    User's built-in role within the organization. This is distinct from any custom RBAC roles that may also be assigned.

    - `"admin"`

    - `"billing"`

    - `"claude_code_user"`

    - `"developer"`

    - `"managed"`

    - `"membership_admin"`

    - `"owner"`

    - `"parent_org_admin"`

    - `"parent_org_owner"`

    - `"primary_owner"`

    - `"user"`

- `has_more: boolean`

  Whether more records exist beyond the current result set

- `next_page: string or null`

  Token to retrieve the next page. Use this as the 'page' parameter in your next request

#### Example

```bash
curl https://api.anthropic.com/v1/compliance/organizations/$ORG_UUID/users \
    -H 'anthropic-version: 2026-10-21' \
    -H "Authorization: Bearer $ANTHROPIC_COMPLIANCE_API_KEY"
```

##### Response (200)

```json
{
  "data": [
    {
      "id": "user_01WxYzAbCdEfGhJkMnPqRsTu",
      "created_at": "2025-03-12T18:22:41.123456Z",
      "email": "jane.doe@example.com",
      "full_name": "Jane Doe",
      "organization_role": "admin"
    }
  ],
  "has_more": true,
  "next_page": "cGFnZV90b2tlbl9leGFtcGxlXzE3MzQ1Njc4OTA="
}
```

## Organizations › User Preferences

### List organization members' personal preferences

**GET** `/v1/compliance/organizations/{org_uuid}/user_preferences`

This endpoint is in beta.

List the personal preferences of an organization's current members.

Returns each member's "Instructions for Claude" and Cowork "Global
instructions" text. Both are account-level settings: the same text is
returned under every Enterprise organization the member belongs to.
Any other organization, such as a Console organization or one on the
Team plan, returns a 404. Members are
listed in the order they joined the organization, oldest first; use
`limit` and `page` to paginate. A page may hold fewer than `limit`
rows, or none at all, without being the last page: the server bounds
the work it does per request. Follow `next_page` until it is `null`.

Both values are withheld for a member whose personal account was subject
to a domain claim and who chose to start fresh or did not respond to the
claim by its deadline. This includes text they saved later. The member is
treated as having set neither value. The same applies to a member who
started moving their account's data into an organization before
September 1, 2026 (UTC), even if the move didn't finish.

#### Path parameters

- `org_uuid: string`

  The organization's UUID

#### Query parameters

- `include_unset: optional boolean`

  When true, list every current member, with `null` for each value they have not set. By default only members with at least one value set are listed.

  default: false

- `limit: optional number`

  Maximum results (default: 20, max: 100)

  default: 20, minimum: 1, maximum: 100

- `page: optional string`

  Opaque pagination token from a previous response's `next_page` field. Pass this to retrieve the next page of results. Clients should treat this value as an opaque string and not attempt to parse or interpret its contents, as the format may change without notice.

- `"user_ids[]": optional array of string`

  Restrict the list to these users (max 10 per request). An entry that does not name a current member of the organization matches nothing. Omit to list every eligible member. Enumerate IDs via `GET /v1/compliance/organizations/{org_uuid}/users`.

  maxItems: 10

#### Headers

- `"anthropic-version": string`

  The version of the Claude API to use. Send an available version on every request. A request that sends any other value, including an empty one, returns a 400 error. This endpoint treats a request that omits this header as version `2023-06-01`; some other Compliance API endpoints return a 400 error instead.

  See [API versions](https://platform.claude.com/docs/en/api/versioning?sdk=http) for the available versions.

- `"x-api-key": optional string`

#### Returns

- `data: array of object`

  Current organization members in the order they joined the organization, oldest first. By default only members with at least one value set are listed; with `include_unset=true` every member is.

  - `conversation_preferences: string or null`

    The member's "Instructions for Claude" text from their personal settings, with leading and trailing whitespace removed. This field is `null` if the member hasn't set the text or has cleared it. The field is also `null` if the API withholds the text after a domain claim or an account move.

  - `cowork_global_instructions: string or null`

    The member's "Global instructions" text for Cowork, Claude's desktop agent, with leading and trailing whitespace removed. This field is `null` if the member hasn't set the text or has cleared it. The field is also `null` if the API withholds the text after a domain claim or an account move.

  - `user: object`

    The organization member.

    - `id: string`

      User identifier

    - `email_address: string`

      User's current email address

- `has_more: boolean`

  Whether there is a further page to request. A page can hold fewer records than `limit`, or none, and still have more: the server bounds the work it does per request.

- `next_page: string or null`

  Token to retrieve the next page. Use this as the 'page' parameter in your next request; `null` on the last page.

#### Example

```bash
curl https://api.anthropic.com/v1/compliance/organizations/$ORG_UUID/user_preferences \
    -H 'anthropic-version: 2026-10-21' \
    -H "Authorization: Bearer $ANTHROPIC_COMPLIANCE_API_KEY"
```

##### Response (200)

```json
{
  "data": [
    {
      "conversation_preferences": "Always answer in British English.",
      "cowork_global_instructions": "Prefer short status updates.",
      "user": {
        "id": "user_01WxYzAbCdEfGhJkMnPqRsTu",
        "email_address": "jane.doe@example.com"
      }
    }
  ],
  "has_more": true,
  "next_page": "cGFnZV90b2tlbl9leGFtcGxlXzE3MzQ1Njc4OTA="
}
```

## Organizations › Roles

### List Compliance Roles

**GET** `/v1/compliance/organizations/{org_uuid}/roles`

List Compliance Roles

#### Path parameters

- `org_uuid: string`

  The organization UUID

#### Query parameters

- `limit: optional number`

  Maximum results (default: 500, max: 1000)

  default: 500, minimum: 1, maximum: 1000

- `page: optional string`

  Opaque pagination token from a previous response's `next_page` field. Pass this to retrieve the next page of results. Clients should treat this value as an opaque string and not attempt to parse or interpret its contents, as the format may change without notice.

#### Headers

- `"anthropic-version": string`

  The version of the Claude API to use. Send an available version on every request. A request that sends any other value, including an empty one, returns a 400 error. This endpoint treats a request that omits this header as version `2023-06-01`; some other Compliance API endpoints return a 400 error instead.

  See [API versions](https://platform.claude.com/docs/en/api/versioning?sdk=http) for the available versions.

- `"x-api-key": optional string`

#### Returns

- `data: array of object`

  List of roles

  - `id: string`

    Role identifier (tagged ID)

  - `created_at: string or null`

    Role creation timestamp (RFC 3339)

    format: date-time

  - `description: string`

    Role description

  - `name: string`

    Role name

  - `updated_at: string or null`

    Role last-updated timestamp (RFC 3339)

    format: date-time

- `has_more: boolean`

  Whether more records exist beyond the current result set

- `next_page: string or null`

  Token to retrieve the next page. Use this as the 'page' parameter in your next request

#### Example

```bash
curl https://api.anthropic.com/v1/compliance/organizations/$ORG_UUID/roles \
    -H 'anthropic-version: 2026-10-21' \
    -H "Authorization: Bearer $ANTHROPIC_COMPLIANCE_API_KEY"
```

##### Response (200)

```json
{
  "data": [
    {
      "id": "rbac_role_01SGBg3kEnZrdsVR2QmyJbvD",
      "created_at": "2025-03-12T18:22:41.123456Z",
      "description": "Full administrative access to organization settings and members",
      "name": "Organization Admin",
      "updated_at": "2025-03-14T09:05:17.456789Z"
    }
  ],
  "has_more": true,
  "next_page": "cGFnZV90b2tlbl9leGFtcGxlXzE3MzQ1Njc4OTA="
}
```

### Get Compliance Role

**GET** `/v1/compliance/organizations/{org_uuid}/roles/{role_id}`

Get Compliance Role

#### Path parameters

- `org_uuid: string`

  The organization UUID

- `role_id: string`

  The role ID (tagged ID, e.g., rbac_role_abc123)

#### Headers

- `"anthropic-version": string`

  The version of the Claude API to use. Send an available version on every request. A request that sends any other value, including an empty one, returns a 400 error. This endpoint treats a request that omits this header as version `2023-06-01`; some other Compliance API endpoints return a 400 error instead.

  See [API versions](https://platform.claude.com/docs/en/api/versioning?sdk=http) for the available versions.

- `"x-api-key": optional string`

#### Returns

- `id: string`

  Role identifier (tagged ID)

- `created_at: string or null`

  Role creation timestamp (RFC 3339)

  format: date-time

- `description: string`

  Role description

- `name: string`

  Role name

- `updated_at: string or null`

  Role last-updated timestamp (RFC 3339)

  format: date-time

#### Example

```bash
curl https://api.anthropic.com/v1/compliance/organizations/$ORG_UUID/roles/$ROLE_ID \
    -H 'anthropic-version: 2026-10-21' \
    -H "Authorization: Bearer $ANTHROPIC_COMPLIANCE_API_KEY"
```

##### Response (200)

```json
{
  "id": "rbac_role_01SGBg3kEnZrdsVR2QmyJbvD",
  "created_at": "2025-03-12T18:22:41.123456Z",
  "description": "Full administrative access to organization settings and members",
  "name": "Organization Admin",
  "updated_at": "2025-03-14T09:05:17.456789Z"
}
```

## Organizations › Roles › Permissions

### List Compliance Role Permissions

**GET** `/v1/compliance/organizations/{org_uuid}/roles/{role_id}/permissions`

List Compliance Role Permissions

#### Path parameters

- `org_uuid: string`

  The organization UUID

- `role_id: string`

  The role ID (tagged ID, e.g., rbac_role_abc123)

#### Query parameters

- `limit: optional number`

  Maximum results (default: 500, max: 1000)

  default: 500, minimum: 1, maximum: 1000

- `page: optional string`

  Opaque pagination token from a previous response's `next_page` field. Pass this to retrieve the next page of results. Clients should treat this value as an opaque string and not attempt to parse or interpret its contents, as the format may change without notice.

#### Headers

- `"anthropic-version": string`

  The version of the Claude API to use. Send an available version on every request. A request that sends any other value, including an empty one, returns a 400 error. This endpoint treats a request that omits this header as version `2023-06-01`; some other Compliance API endpoints return a 400 error instead.

  See [API versions](https://platform.claude.com/docs/en/api/versioning?sdk=http) for the available versions.

- `"x-api-key": optional string`

#### Returns

- `data: array of object`

  List of permissions

  - `action: string`

    Action permitted on the resource

  - `resource_id: string`

    Identifier of the resource the permission applies to

  - `resource_type: string`

    Type of resource the permission applies to

- `has_more: boolean`

  Whether more records exist beyond the current result set

- `next_page: string or null`

  Token to retrieve the next page. Use this as the 'page' parameter in your next request

#### Example

```bash
curl https://api.anthropic.com/v1/compliance/organizations/$ORG_UUID/roles/$ROLE_ID/permissions \
    -H 'anthropic-version: 2026-10-21' \
    -H "Authorization: Bearer $ANTHROPIC_COMPLIANCE_API_KEY"
```

##### Response (200)

```json
{
  "data": [
    {
      "action": "claude_code",
      "resource_id": "a1b2c3d4-e5f6-4789-a012-3456789abcde",
      "resource_type": "organization"
    }
  ],
  "has_more": true,
  "next_page": "cGFnZV90b2tlbl9leGFtcGxlXzE3MzQ1Njc4OTA="
}
```

## Organizations › Settings

### Get effective organization settings

**GET** `/v1/compliance/organizations/{organization_id}/settings`

Retrieve the effective settings for an organization.

Returns the settings currently in force for the given organization — the
enforced state after all policies are applied, which may differ from what
is configured in the admin console. Limits from a member's role are not
reflected. Settings an organization's
administrators cannot change (for example, ones controlled by Anthropic
policy or not available to the organization) are omitted from the list.
Settings that report a compliance arrangement with Anthropic are the
exception. The HIPAA compliance and Access Transparency settings are always
included. The API zero data retention setting is reported for Claude Console
organizations. The Claude Code zero data retention, customer-managed
encryption keys (CMEK) and US-only inference settings are reported for
Claude Enterprise organizations, as are the HIPAA configuration for Claude
Code and Cowork and the unified HIPAA configuration
(hipaa_full_configuration_enabled).
Each reports whether the arrangement is in place at the
organization level; a retention setting on an individual workspace is not
reflected.

The organization must belong to the API key's organization hierarchy;
unknown organizations and organizations outside the hierarchy return 404.
The verified_domains, identity_providers, organization_creation_blocked,
connector_domain_guard_enabled and centralized_management_enabled settings
describe the whole parent organization and are returned only to API keys
that are not restricted to a single organization. The
organization_creation_blocked and connector_domain_guard_enabled settings are
true only while the parent organization has a verified domain. The
compliance_api_logging_enabled setting reports whether compliance logging is
on for this organization, and is omitted on plans without the Compliance API.
The smart_reports_attribution_enabled setting can be omitted when the API key
was not created in the requested organization; its absence does not mean it is off.

#### Path parameters

- `organization_id: string`

  The organization's UUID

#### Headers

- `"anthropic-version": string`

  The version of the Claude API to use. Send an available version on every request. A request that sends any other value, including an empty one, returns a 400 error. This endpoint treats a request that omits this header as version `2023-06-01`; some other Compliance API endpoints return a 400 error instead.

  See [API versions](https://platform.claude.com/docs/en/api/versioning?sdk=http) for the available versions.

- `"x-api-key": optional string`

#### Returns

- `type: optional "effective_organization_settings"`

  default: effective_organization_settings

- `api_keys: array of object`

  Compliance API keys configured for the organization hierarchy, ordered by creation time ascending. Key secret values are never included.

  - `type: optional "compliance_api_key"`

    default: compliance_api_key

  - `id: string`

    Unique identifier for the API key.

  - `created_at: string`

    When the key was created.

    format: date-time

  - `created_by_id: string or null`

    Identifier of the user who created the key, or null when the key was created by automation or its creator's account no longer exists.

  - `is_active: boolean`

    Whether the key is currently active. A deactivated key is listed for audit visibility but cannot authenticate requests.

  - `name: string`

    The name given to the API key when it was created.

  - `scopes: array of string`

    The permission scopes granted to the key.

  - `expires_at: optional string or null`

    When the key will stop authenticating, or null when the key does not expire.

    format: date-time

- `organization_id: string`

- `settings: array of Boolean or Integer or String or 11 more`

  - `Boolean object`

    A setting whose enforced value is a single true/false flag.

    The words in quotes after "Admin setting" are the setting's label in organization
    settings. Labels can change, and can differ between organizations.

    - `type: optional "boolean"`

      default: boolean

    - `name: "access_transparency_enabled" or "ai_powered_artifacts_enabled" or "analytics_api_enabled" or 134 more`

      - `"access_transparency_enabled"`

        Whether Access Transparency is on for the whole organization. When false, it can still be on for individual workspaces.

      - `"ai_powered_artifacts_enabled"`

        Whether artifacts can use Claude. Admin setting: "AI-powered artifacts".

      - `"analytics_api_enabled"`

        Whether the Analytics API is on. Admin setting: "Analytics API".

      - `"api_workbench_feedback_collection_enabled"`

        Whether members of a Claude Console organization can rate responses in the Workbench and share that feedback with Anthropic.

      - `"api_zero_data_retention_enabled"`

        Whether Anthropic has turned on zero data retention for the Claude Console organization. This value might not apply to workspaces that have their own retention setting.

      - `"artifact_app_full_access_enabled"`

        Whether artifacts installed as apps can ask members for full access to their computer.

      - `"artifact_app_permissions_enabled"`

        Whether artifacts installed as apps can ask members for permission to use desktop features, such as notifications and keyboard shortcuts.

      - `"artifact_connectors_enabled"`

        Whether artifacts can use connectors. Admin setting: "Enable artifact connectors".

      - `"artifact_external_sharing_enabled"`

        Whether members can share artifacts by public link. When false, an admin can still allow a public link for a single artifact. Admin setting: "External sharing".

      - `"artifact_install_as_app_enabled"`

        Whether members can install artifacts as apps in Claude Desktop.

      - `"artifact_motion_record_enabled"`

        Whether members can record their screen, camera, and microphone and add the recording to a Motion artifact. Admin setting: "Record in Motion".

      - `"artifact_organization_wide_sharing_enabled"`

        Whether members can share artifacts with the whole organization. Admin setting: "Organization-wide sharing".

      - `"artifact_outside_organization_invites_enabled"`

        Whether members can invite people outside the organization to an artifact by email. A separate setting controls invitations within the parent organization. Admin setting: "Email invitations outside your organization".

      - `"artifact_presence_enabled"`

        Whether people can see who is viewing an artifact. Admin setting: "Viewer activity".

      - `"artifact_publishing_enabled"`

        Whether members can create, edit, and share artifacts. When false, some existing artifacts and links still work. Admin setting: "Artifacts".

      - `"artifact_type_dashboards_enabled"`

        Whether members can create artifacts of Anthropic's built-in Data type, such as dashboards. Admin setting: "Data", under "Artifact types".

      - `"artifact_type_design_enabled"`

        Whether members can create artifacts of Anthropic's built-in Design type. For standalone Claude Design, see `claude_design_enabled`. Admin setting: "Design", under "Artifact types".

      - `"artifact_type_docs_enabled"`

        Whether members can create artifacts of Anthropic's built-in Docs type. Admin setting: "Docs", under "Artifact types".

      - `"artifact_type_motion_enabled"`

        Whether members can create artifacts of Anthropic's built-in Motion type. Admin setting: "Motion", under "Artifact types".

      - `"artifact_type_sheets_enabled"`

        Whether members can create artifacts of Anthropic's built-in Sheets type. Admin setting: "Sheets", under "Artifact types".

      - `"artifact_type_slides_enabled"`

        Whether members can create artifacts of Anthropic's built-in Slides type. Admin setting: "Slides", under "Artifact types".

      - `"artifact_type_whiteboard_enabled"`

        Whether members can create artifacts of Anthropic's built-in Whiteboard type. Admin setting: "Whiteboard", under "Artifact types".

      - `"ask_your_org_enabled"`

        Whether members can search across the organization's connected sources. Admin setting: "Ask your org", or the organization's own name for it.

      - `"browser_captcha_attempts_enabled"`

        Whether members can have Claude try to solve CAPTCHAs and other human verification challenges when it works in a browser.

      - `"browser_sign_in_code_lookup_enabled"`

        Whether members can have Claude find and use one-time sign-in codes when it works in a browser.

      - `"built_in_browser_data_import_enabled"`

        Whether members can import cookies and site data from other browsers into the built-in browser. Admin setting: "Import cookies from other browsers".

      - `"built_in_browser_enabled"`

        Whether Claude can use the built-in browser of the Claude desktop app to open websites. Admin setting: "Built-in browser".

      - `"centralized_management_enabled"`

        Whether the parent organization is enrolled in Centralized Management.

      - `"chat_cowork_unified_enabled"`

        Whether unified Chat and Cowork is on. Admin setting: "Chat and Cowork unified".

      - `"chat_enabled"`

        Whether members can use chat. This setting also controls whether they can use projects outside Cowork. Admin setting: "Chat".

      - `"claude_academy_inference_enabled"`

        Whether members can use Claude in Claude Academy. Admin setting: "Claude in Academy".

      - `"claude_ai_ccr_support_sharing_enabled"`

        Whether the Anthropic support access setting for Claude Code sessions is on.

      - `"claude_ai_chat_external_sharing_enabled"`

        Whether members can share chats with people outside the organization.

      - `"claude_ai_chat_org_sharing_enabled"`

        Whether members can share a chat with everyone in the organization, unless another restriction prevents it. Admin setting: "Share chats with everyone in your organization".

      - `"claude_ai_chat_sharing_enabled"`

        Whether members can share chats. Admin setting: "Share chats".

      - `"claude_ai_feedback_collection_enabled"`

        Whether members can rate Claude's responses and share that feedback with Anthropic. Admin setting: "Rate chats".

      - `"claude_ai_integration_sharing_enabled"`

        Whether members can share chats that use connectors. Admin setting: "Share chats that use connectors".

      - `"claude_ai_skill_plugins_scanning_enabled"`

        Whether skills and plugins are scanned for security concerns when they are uploaded. A member's own uploads are not scanned if their custom role does not include scanning.

      - `"claude_code_desktop_bypass_permissions_enabled"`

        A former admin setting for Claude Code's bypass permissions mode. False does not mean that the mode is blocked. To block it, set `permissions.disableBypassPermissionsMode` to `disable` in Claude Code's managed settings.

      - `"claude_code_desktop_enabled"`

        Whether members can use Claude Code in the Claude desktop app. Admin setting: "Desktop", for Claude Code.

      - `"claude_code_fast_mode_enabled"`

        Whether members can use fast mode in Claude Code. Admin setting: "Fast mode".

      - `"claude_code_managed_settings_group_based"`

        Whether groups of members have their own Claude Code managed settings, in place of one configuration for the organization.

      - `"claude_code_metrics_logging_enabled"`

        Whether Claude Code sends usage metrics for the organization's analytics. Admin setting: "Claude Code analytics".

      - `"claude_code_personal_environments_disabled"`

        Whether members are blocked from creating personal Anthropic-hosted environments for Claude Code and from starting cloud sessions or scheduled tasks in them. Admin setting: "Allow members to create personal environments". The value is true when that setting is off.

      - `"claude_code_remote_control_enabled"`

        Whether members can use claude.ai or the Claude mobile app to continue Claude Code sessions that run on their computer. Admin setting: "Remote Control".

      - `"claude_code_review_enabled"`

        Whether Claude can review the organization's pull requests through Code Review. When false, members can still start reviews from Claude Code. Admin setting: "Allow code review".

      - `"claude_code_review_tips_enabled"`

        Whether Claude adds tips about Code Review to pull requests. Admin setting: "Show tips on pull requests".

      - `"claude_code_routines_enabled"`

        Whether members can create scheduled and webhook-triggered tasks that run Claude Code in the cloud. Turning this setting off also turns off Cowork's scheduled tasks in the cloud. Claude Tag's scheduled tasks can still run. Admin setting: "Scheduled tasks".

      - `"claude_code_security_enabled"`

        Whether Claude Security is on. Admin setting: "Turn on for your organization", for Claude Security.

      - `"claude_code_trusted_devices_required"`

        Whether members must verify each new device before it can connect remotely to Claude on their computer. Admin setting: "Require trusted devices".

      - `"claude_code_web_enabled"`

        Whether members can use Claude Code in cloud sessions. Admin setting: "Cloud sessions".

      - `"claude_code_workflows_enabled"`

        Whether members can run dynamic workflows in Claude Code. Admin setting: "Dynamic workflows".

      - `"claude_data_certified_queries_enabled"`

        Whether the organization can certify Claude Data queries and artifacts as trusted. Before queries can be certified, an admin must also choose a plugin to store them. Claude can read the stored queries wherever that plugin is installed, even when this setting is false. Admin setting: "Certified queries", under "Data".

      - `"claude_data_live_sharing_enabled"`

        Whether an editor can let viewers in the organization run a Data artifact's queries with the editor's connector access. Those viewers can see the results without their own access to the data source. Access Transparency or organization-wide zero data retention might block this feature even when the setting is true. Admin setting: "Live sharing", under "Data".

      - `"claude_design_enabled"`

        Whether members can access the projects that they have in standalone Claude Design. For designs that are artifacts, see `artifact_type_design_enabled`. Admin setting: "Enable for your organization", for Claude Design.

      - `"claude_desktop_organization_required"`

        Whether members who also belong to another organization must switch to this one when they sign in to Claude Desktop. Device management or another organization's settings can prevent the switch. This setting does not stop people from signing in with another account. Admin setting: "Require this organization in Claude Desktop".

      - `"claude_enterprise_claude_code_zero_data_retention_enabled"`

        Whether zero data retention applies to Claude Code.

      - `"claude_for_apple_watch_enabled"`

        Whether members can use Claude for Apple Watch. Admin setting: "Claude for Apple Watch".

      - `"claude_in_chrome_enabled"`

        Whether members can use Claude in Chrome. Admin setting: "Claude in Chrome".

      - `"claude_in_slack_direct_messages_enabled"`

        Whether members can send direct messages to Claude Tag. Admin setting: "Allow direct messages", for Claude Tag.

      - `"claude_in_slack_enabled"`

        Whether members can use Claude Tag. Admin setting: "Claude Tag".

      - `"claude_in_slack_verified_domain_required"`

        Whether a member's Slack email address must be on a verified domain before they can connect Slack to their Claude account in this organization. Admin setting: "Restrict to your verified domains", for Claude Tag.

      - `"claude_science_auto_mode_enabled"`

        Whether members can use auto mode in the standalone Claude Science desktop app. In auto mode, Claude approves its own actions.

      - `"claude_science_custom_connectors_enabled"`

        Whether members can add custom connectors in the standalone Claude Science desktop app.

      - `"claude_science_custom_skills_enabled"`

        Whether members can add custom skills in the standalone Claude Science desktop app.

      - `"claude_science_enabled"`

        Whether the standalone Claude Science desktop app is on. Even when false, members might be able to use Claude Science in Claude.

      - `"claude_science_local_work_import_enabled"`

        Whether members can import Claude Science work into their account in the organization. This setting applies to work saved on their computer under another sign-in.

      - `"claude_science_managed_network_allowlist_enabled"`

        Whether the organization manages the network allowlist for the standalone Claude Science desktop app. If false, each member manages their own allowlist.

      - `"claude_science_memory_enabled"`

        Whether memory is on in the standalone Claude Science desktop app.

      - `"claude_science_modal_enabled"`

        Whether members can connect Modal cloud compute in the standalone Claude Science desktop app.

      - `"claude_science_scientific_model_endpoints_enabled"`

        Whether members can use scientific model endpoints in the standalone Claude Science desktop app.

      - `"claude_science_ssh_hosts_enabled"`

        Whether members can use SSH hosts with Claude Science.

      - `"cmek_enabled"`

        Whether the organization uses a customer-managed encryption key (CMEK). Admin setting: "Encryption keys".

      - `"code_execution_enabled"`

        Whether Claude can run code in the cloud and create files in chats. Cowork and Claude Code have their own settings. Admin setting: "Cloud code execution and file creation".

      - `"code_execution_network_egress_enabled"`

        Whether code that Claude runs in chats has network access. The value is false when code execution is off for chats, even if Cowork has network access. Admin setting: "Network access".

      - `"compliance_api_logging_enabled"`

        Whether the organization's activities are recorded for the Compliance API. Admin setting: "Compliance API".

      - `"computer_access_enabled"`

        Whether members can let Claude access their computer's files, apps, and browser from scheduled tasks, Claude on the web, or the Claude mobile apps. For Claude Code Remote Control, see `claude_code_remote_control_enabled`. Admin setting: "Computer access".

      - `"connector_domain_guard_enabled"`

        Whether only the enterprise's Claude accounts can connect a service by signing in to it with an email address on a verified domain. This restriction applies to supported connectors. Admin setting: "Restrict verified-domain connectors to your enterprise".

      - `"connector_file_downloads_enabled"`

        Whether members can get files from connectors.

      - `"connector_file_uploads_enabled"`

        Whether members can send files to connectors.

      - `"connector_requests_enabled"`

        Whether members can ask for connectors that the organization does not have. Admin setting: "Let members request connectors".

      - `"connector_tools_default_always_allow"`

        Whether members can choose "Always allow" for a connector tool. Even when false, connector tools can run without approval in some places, such as scheduled tasks. Some organizations do not have an admin switch for this setting. For Cowork and cloud sessions, see also `cowork_mcp_always_allow_enabled`.

      - `"content_redaction_enabled"`

        Whether content redaction applies to the organization. This does not mean that Claude removes sensitive data from conversations. Admins cannot change this setting directly. It depends on arrangements with Anthropic, such as the HIPAA configuration or organization-wide zero data retention.

      - `"cowork_act_without_asking_mode_enabled"`

        Whether members can let Claude act without asking for approval in Cowork. In unified Chat and Cowork, this setting applies to scheduled tasks and the built-in browser. Admin setting: "Allow 'Skip all approvals' mode".

      - `"cowork_auto_mode_enabled"`

        Whether members can let Claude approve its own actions after a safety check. This setting applies to Cowork and to unified Chat and Cowork. Admin setting: "Allow Auto mode".

      - `"cowork_enabled"`

        Whether members can use Cowork as a separate product. For unified Chat and Cowork, see `chat_cowork_unified_enabled`. Admin setting: "Enable for your organization", for Cowork.

      - `"cowork_live_artifacts_enabled"`

        Whether members can use and share Live Artifacts, which are pages that Cowork saves on a member's computer. Admin setting: "Live Artifacts in Cowork".

      - `"cowork_mcp_always_allow_enabled"`

        Whether members can choose "Always allow" for connector tools that can make changes. This setting applies to Cowork, cloud sessions, and unified Chat and Cowork. Even when false, scheduled tasks can run these tools without approval. Admin setting: "Allow 'Always allow' for connector tools".

      - `"cowork_otlp_export_configured"`

        Whether an OpenTelemetry endpoint is set for Cowork monitoring.

      - `"desktop_extension_allowlist_enabled"`

        Whether members can install only the desktop extensions on the organization's allowlist. Admin setting: "Desktop extension allowlist".

      - `"directory_sync_enabled"`

        Whether directory sync (SCIM) is on.

      - `"discoverability_enabled"`

        Whether people can find the organization by their email domain and either join or ask to join. `discoverable_domains` lists the eligible domains. Admin setting: "Discoverable", in the list of domains.

      - `"efficient_mode_enabled"`

        Whether efficient mode is on for unified Chat and Cowork.

      - `"email_updates_from_anthropic_enabled"`

        Whether the organization allows Anthropic to email its members about new features, tips, and offers. This setting does not apply to Owners and Primary Owners, or to other email, such as account notices and event invitations. The value does not reflect a member's own choice to unsubscribe. Admin setting: "Email updates from Anthropic".

      - `"frontier_data_use_enabled"`

        Whether the frontier services data use setting is on.

      - `"group_skill_sharing_enabled"`

        Whether members can share skills and plugins with groups.

      - `"hipaa_claude_code_cowork_restrictions_enabled"`

        Whether the HIPAA configuration also applies to Claude Code and Cowork in local mode.

      - `"hipaa_compliance_enabled"`

        Whether the organization has the HIPAA configuration. Admin setting: "HIPAA configuration".

      - `"hipaa_full_configuration_enabled"`

        Whether the HIPAA configuration also applies to unified Claude, Claude Code cloud sessions, and other cloud features. The value is false while zero data retention applies to Claude Code. Admin setting: "Unified HIPAA configuration".

      - `"inference_hooks_enabled"`

        Whether Inference hooks are allowed for the organization. To see whether prompts are inspected, check `inference_hooks_configuration`. Admin setting: "Allow for your organization", under "Inference hooks".

      - `"inline_visualizations_enabled"`

        Whether Claude can show interactive charts and diagrams in a conversation. Admin setting: "Inline visualizations".

      - `"invite_link_enabled"`

        Whether people can join with an invite link. Admin setting: "Invite link".

      - `"ip_allowlist_enabled"`

        Whether access is limited to the addresses in `ip_allowlist_ip_ranges`. Admin setting: "IP allowlist".

      - `"join_request_auto_approval_enabled"`

        Whether people can join without an admin's approval when a member invites them or when they find the organization. Admin setting: "New member approval".

      - `"location_metadata_enabled"`

        Whether Claude can use members' approximate location (city or region). Admin setting: "Location metadata".

      - `"managed_mobile_apps_enabled"`

        Whether the organization allows Claude for Intune. True does not mean that the app is set up. Admin setting: "Mobile app restriction".

      - `"member_invites_enabled"`

        Whether members can invite people by email. Admin setting: "Member invites".

      - `"member_usage_dashboard_visible"`

        Whether members can see their own spend by product, model, and skill. Admin setting: "Member analytics".

      - `"member_usage_ring_enabled"`

        Whether members see a ring in the chat and Cowork message box when they're close to their own usage or spend limit. The ring shows how much of that limit they've used. This setting doesn't apply to the mobile apps. Admin setting: "Usage ring in the message box".

      - `"memory_enabled"`

        Whether Claude remembers context from each member's own past chats. This setting does not apply to searching past chats. Admin setting: "Enable memory for your team".

      - `"office_agents_otlp_export_configured"`

        Whether an OpenTelemetry endpoint is set for Office agents monitoring.

      - `"org_wide_skill_sharing_enabled"`

        Whether members can share skills with the whole organization. If the response has `claude_ai_skill_publish_policy`, use that setting instead.

      - `"organization_creation_blocked"`

        Whether people with an email address on a verified domain are blocked from creating organizations, including personal accounts. Admin setting: "Restrict organization creation".

      - `"organization_instructions_configured"`

        Whether the organization has saved instructions for Claude that apply to every member. The response does not include the instructions. Admin setting: "Organization instructions".

      - `"product_feedback_enabled"`

        Whether the organization allows members to share product feedback with Anthropic and receive user research invitations. Even when true, feedback can be blocked for other reasons, such as a customer-managed encryption key. Admin setting: "Product feedback and research" in Claude Team and Enterprise, and "Product feedback" in the Claude Console. To see whether members can rate Claude's responses, check `claude_ai_feedback_collection_enabled`.

      - `"project_sharing_enabled"`

        Whether members can share projects. Admin setting: "Share projects".

      - `"public_mobile_apps_enabled"`

        Whether the organization allows Claude's mobile apps, such as Claude for iOS and Claude for Android. This value does not apply to Claude for Intune. Admin setting: "Mobile app restriction".

      - `"public_projects_enabled"`

        Whether members can share projects with everyone in the organization. Admin setting: "Public projects".

      - `"scim_welcome_email_enabled"`

        Whether members get a welcome email when directory sync adds them. Admin setting: "Send a welcome email to new members".

      - `"security_posture_page_enabled"`

        Whether the Security Center page in organization settings is on.

      - `"skill_sharing_enabled"`

        Whether members can share skills and plugins with specific people.

      - `"skills_enabled"`

        Whether members can use skills in Claude, and whether Claude Code can sync skills and plugins from Claude. When false, Claude Code can still use skills and plugins on a member's computer, and plugins can still work in some organizations.

      - `"skills_over_mcp_enabled"`

        Whether members can use the skills that connectors serve.

      - `"smart_reports_attribution_enabled"`

        Whether Smart Reports can show which member ran a session. Even when false, a name can appear in a report. The value can be true while Smart Reports are off, because it also applies to earlier reports. Admin setting: "Allow attribution to individual org members".

      - `"smart_reports_enabled"`

        Whether Smart Reports are on. These reports show how the organization uses Claude.

      - `"sso_claude_ai_enforced"`

        Whether single sign-on is required for Claude on every verified domain. Admin setting: "Require SSO for Claude".

      - `"sso_console_enforced"`

        Whether single sign-on is required for the Claude Console on every verified domain. Admin setting: "Require SSO for Console".

      - `"sso_enabled"`

        Whether single sign-on (SSO) is on. Admin setting: "Single sign-on (SSO)".

      - `"sso_seat_tier_assignment_enabled"`

        Whether members get their seat tier from their identity provider groups. Admin setting: "Assign seat tiers to IdP groups".

      - `"support_contact_always_include_admins_owners"`

        Whether admins and owners are automatically included among the members who can contact Anthropic's support team. Admin setting: "Always include admins and owners".

      - `"support_contacts_enabled"`

        Whether designated members can contact Anthropic's support team when the AI support agent cannot help. Admin setting: "Message the Anthropic team".

      - `"third_party_interactive_content_enabled"`

        Whether Claude can show maps, images, and other visual content from third-party services. Admin setting: "Interactive content".

      - `"us_only_inference_enabled"`

        Whether inference runs only in the United States. Admin setting: "US-only inference".

      - `"user_skill_creation_enabled"`

        Whether members can upload or create their own skills and plugins in Claude. This setting does not apply to Claude Code skills and plugins stored on a member's computer. Admin setting: "User-created skills".

      - `"voice_mode_enabled"`

        Whether the organization's setting for voice mode is on.

      - `"web_search_enabled"`

        Whether Claude can search the web in chat and Cowork. This setting does not apply to Claude Code. Admin setting: "Web search".

      - `"work_across_apps_enabled"`

        Whether Claude can share context between apps such as Excel and PowerPoint. Admin setting: "Let Claude work across apps".

    - `value: boolean`

  - `Integer object`

    A setting whose enforced value is a whole number; null means no limit
    or value is in force.

    - `type: optional "integer"`

      default: integer

    - `name: "account_session_duration_seconds" or "claude_code_managed_settings_version" or "claude_in_slack_session_retention_days" or "security_posture_comparison_window_days"`

      - `"account_session_duration_seconds"`

        The number of seconds after which members must sign in again. Admin setting: "Shortened session length".

      - `"claude_code_managed_settings_version"`

        The version number of the organization's Claude Code managed settings. The response does not include the managed settings themselves. Admin setting: "Managed settings".

      - `"claude_in_slack_session_retention_days"`

        The number of days without activity after which Claude Tag sessions can be deleted, even while Claude Tag is off. Some sessions are kept longer. The value is null while this setting is off. Admin setting: "Retention policy", for Claude Tag.

      - `"security_posture_comparison_window_days"`

        How many days of changes Security Center is set to show (7 or 30).

    - `value: number or null`

  - `String object`

    A setting whose enforced value is a single string; null means no value
    is configured.

    - `type: optional "string"`

      default: string

    - `name: "claude_code_default_worker_environment_id" or "claude_code_default_worker_pool_id" or "claude_code_review_level" or 4 more`

      - `"claude_code_default_worker_environment_id"`

        The ID of the default environment for Claude Code cloud sessions. Admin setting: "Default environment".

      - `"claude_code_default_worker_pool_id"`

        The ID of the default pool of self-hosted runners for Claude Code cloud sessions. Admin setting: "Default environment".

      - `"claude_code_review_level"`

        The default level for Claude's code reviews (`low`, `medium`, or `high`). It applies to repositories that do not have their own review level.

      - `"claude_data_certified_queries_plugin_id"`

        The ID of the plugin chosen to store the organization's Claude Data certified queries. The ID is returned even when certified queries are turned off or the plugin has been deleted. The value is null if no plugin is chosen or its ID was not recorded.

      - `"claude_in_chrome_default_site_policy"`

        Whether sites are allowed or blocked by default when Claude uses a browser. With `allow`, Claude can use all sites except those in `claude_in_chrome_blocked_sites`. With `block`, Claude can use only the sites in `claude_in_chrome_allowed_sites`. Admin setting: "Default for all sites".

      - `"claude_in_slack_access_mode"`

        Who can use Claude Tag: anyone in a connected workspace, such as Slack (`open`), members who linked their Claude account (`require_linked`), or members whose role allows it (`require_permission`).

      - `"code_execution_domain_allowlist_template"`

        Which domains code execution can reach in chats and Cowork. `custom` allows the domains in `code_execution_domain_allowlist`. `package_managers` allows those domains and package managers. `full_egress` allows all domains. The value is null while network access is off. Admin setting: "Domain allowlist".

    - `value: string or null`

  - `StringList object`

    A setting whose enforced value is a list of strings.

    - `type: optional "string_list"`

      default: string_list

    - `name: "allowed_invite_domains" or "claude_in_chrome_allowed_sites" or "claude_in_chrome_blocked_sites" or 5 more`

      - `"allowed_invite_domains"`

        The email domains allowed for invitations. Some Claude Console organizations can also invite people from other domains. Admin setting in Claude Team and Enterprise: "Allowed email domains".

      - `"claude_in_chrome_allowed_sites"`

        The sites that Claude's browsers can use while `claude_in_chrome_default_site_policy` is `block`. Admin setting: "Allowed sites".

      - `"claude_in_chrome_blocked_sites"`

        The sites that Claude's browsers cannot use. `claude_in_chrome_default_site_policy` can block other sites too. Admin setting: "Blocked sites".

      - `"code_execution_domain_allowlist"`

        The domains that admins added to the allowlist for code execution in chats and Cowork. This list is empty while network access is off. Admin setting: "Additional allowed domains".

      - `"disabled_admin_request_types"`

        The kinds of request that members cannot send to their admins, such as `enable_connector`.

      - `"discoverable_domains"`

        The email domains whose users can find the organization. These users can join or ask to join. Admin setting: "Discoverable", in the list of domains.

      - `"ip_allowlist_ip_ranges"`

        The IP addresses and ranges that can access the organization. Empty while the allowlist is off. Admin setting: "IP allowlist".

      - `"support_contact_designated_groups"`

        The IDs of the groups whose members can contact Anthropic's support team. Admin setting: "Message the Anthropic team".

    - `value: array of string`

  - `ProvisioningMode object`

    How organization members are provisioned, resolved to the enforced mode.

    A configured mode is reported only while the mechanism that enforces it is
    active: just-in-time modes require single sign-on to be enabled, and SCIM
    modes require directory sync to be enabled. Otherwise `login_only` is
    reported, regardless of any stored configuration.

    - `type: optional "provisioning_mode"`

      default: provisioning_mode

    - `value: "jit_advanced" or "jit_permissive" or "login_only" or 2 more`

      How organization members are provisioned under SSO.

      - `"jit_advanced"`

      - `"jit_permissive"`

      - `"login_only"`

      - `"scim_advanced"`

      - `"scim_permissive"`

    - `name: optional "sso_provisioning_mode"`

      default: sso_provisioning_mode

  - `SkillPublishPolicy object`

    What happens when a member publishes a skill or plugin to the organization:
    `open` publishes it without review, `review` holds it for an administrator's
    approval, and `off` refuses it. A member's role can limit this further. Admin
    setting: "Publishing".

    - `type: optional "skill_publish_policy"`

      default: skill_publish_policy

    - `value: "off" or "open" or "review"`

      - `"off"`

      - `"open"`

      - `"review"`

    - `name: optional "claude_ai_skill_publish_policy"`

      default: claude_ai_skill_publish_policy

  - `CoworkOtlpContentCapture object`

    The kinds of content that Cowork's OpenTelemetry export may include. An empty
    list means none. Null means the organization has not saved a list, so each device's
    own configuration decides, or Cowork's default where a device has none.
    `assistantResponses` is always listed when `userPrompts` is.

    - `type: optional "cowork_otlp_content_capture"`

      default: cowork_otlp_content_capture

    - `value: array of "assistantResponses" or "rawApiBodies" or "toolContent" or 2 more or null`

      - `"assistantResponses"`

      - `"rawApiBodies"`

      - `"toolContent"`

      - `"toolDetails"`

      - `"userPrompts"`

    - `name: optional "cowork_otlp_content_capture"`

      default: cowork_otlp_content_capture

  - `DataRetention object`

    The data retention periods in force, keyed by the type of data they
    apply to.

    A key of `all` covers every data type and is exclusive: when present it
    is the only key. A missing key means no organization-level
    administrator-configured retention period is in force for that data type;
    Anthropic's service defaults may still apply.

    - `type: optional "data_retention"`

      default: data_retention

    - `value: map[Fixed or Indefinite]`

      - `Fixed object`

        A fixed retention window measured from each item's last activity.

        - `type: optional "fixed"`

          default: fixed

        - `duration: number`

        - `timescale: "day" or "month"`

          - `"day"`

          - `"month"`

      - `Indefinite object`

        An indefinite retention period: data is kept with no time limit.

        - `type: optional "indefinite"`

          default: indefinite

    - `name: optional "data_retention_periods"`

      default: data_retention_periods

  - `InferenceHooksConfiguration object`

    The organization's Inference hooks configuration. Present only while
    `inference_hooks_enabled` is true and an endpoint has been saved. When it is
    absent, no prompt is inspected.

    - `type: optional "inference_hooks_configuration"`

      default: inference_hooks_configuration

    - `value: object`

      How Inference hooks inspect the organization's prompts. Roles excluded from
      inspection are not reflected here. The endpoint address, request headers,
      signing secret and blocked prompt message are never included.

      - `circuit_breaker_tripped: boolean`

        Whether repeated endpoint failures have paused calls to the endpoint. While true, each prompt that would be inspected is handled as one that got no verdict.

      - `deny_message_enabled: boolean`

        Whether the blocked prompt message is turned on. When on, the administrator's message, or a default when none is configured, is added to the error shown for a denied request.

      - `enabled: boolean`

        Whether the organization's endpoint is asked for verdicts. Prompts are inspected only while `validate_prompts` is also true. False while the circuit breaker is tripped.

      - `fail_mode: "fail_closed" or "fail_open"`

        Whether a request that gets no verdict is allowed (`fail_open`) or blocked (`fail_closed`).

        - `"fail_closed"`

        - `"fail_open"`

      - `prompt_verdict_timeout_ms: number`

        The longest wait for a verdict on a prompt, in milliseconds.

      - `rbac_inclusion_enabled: boolean`

        Whether only members of selected custom roles are inspected. While true, requests not tied to a member, such as those made with an API key, are not inspected.

      - `rollout_percentage: number`

        The percentage of requests that are inspected, from 0 to 100.

      - `shadow_mode: boolean`

        Whether verdicts are only recorded. While true, requests are never blocked, whatever `fail_mode` says.

      - `validate_prompts: boolean`

        Whether prompts are inspected while `enabled` is true.

      - `validate_tool_calls: boolean`

        Whether the tool calls of an inspected request also wait for a verdict before they run. False while `validate_prompts` is false.

    - `name: optional "inference_hooks_configuration"`

      default: inference_hooks_configuration

  - `PurviewBlockedSensitivityLabels object`

    The organization's own list of blocked Microsoft Purview sensitivity labels.
    Labels blocked for the same tenant in another way, such as by another organization,
    are not included. Where label blocking is not available, listed labels may not be
    blocked.

    - `type: optional "purview_blocked_sensitivity_labels"`

      default: purview_blocked_sensitivity_labels

    - `value: array of object`

      - `entra_tenant_id: string`

        The ID of the Microsoft Entra tenant that the label belongs to.

      - `label_id: string`

        The label's ID in Microsoft Purview.

    - `name: optional "purview_blocked_sensitivity_labels"`

      default: purview_blocked_sensitivity_labels

  - `VerifiedDomains object`

    The domains verified for the organization's parent organization. The
    same for every organization under that parent, and returned only to API
    keys that are not restricted to a single organization.

    - `type: optional "verified_domains"`

      default: verified_domains

    - `value: array of object`

      - `domain: string`

        The verified domain name.

      - `idp_connection_ids: array of string`

        IDs of the IdP connections this domain routes single sign-on to, in the order they were added to the domain. Each matches an `id` in the identity_providers setting, and can be used only while its single sign-on is enabled. Empty if the domain routes to none.

      - `sso_claude_ai_enforced: boolean`

        Whether single sign-on is required to sign in to Claude.ai with an email address on this domain.

      - `sso_console_enforced: boolean`

        Whether single sign-on is required to sign in to the Claude Console with an email address on this domain.

    - `name: optional "verified_domains"`

      default: verified_domains

  - `IdentityProviders object`

    The IdP connections of the organization's parent organization, oldest
    first. The same for every organization under that parent, and returned
    only to API keys that are not restricted to a single organization.

    - `type: optional "identity_providers"`

      default: identity_providers

    - `value: array of object`

      - `id: string`

        Unique identifier for the IdP connection.

      - `directory_sync_enabled: boolean`

        Whether directory sync through this IdP connection is enabled.

      - `shown_at_sign_in: boolean`

        Whether the sign-in page lists this IdP connection while its single sign-on is enabled. When false, people can still sign in by starting from the identity provider.

      - `sso_enabled: boolean`

        Whether single sign-on through this IdP connection is enabled.

      - `sso_restricted_to_scim_directory_members: boolean`

        Whether sign-in with this IdP connection is limited to the people its SCIM directory lists as active, apart from primary owners and parent organization owners.

    - `name: optional "identity_providers"`

      default: identity_providers

  - `DefaultModel object`

    The organization-wide default model. A custom role's own default replaces it for
    that role's members, and efficient mode or the model router replaces it in unified
    Chat and Cowork. Even when the default is enforced, the model and effort level that
    a member starts with can also depend on the product and on other settings. Omitted
    when there is no single organization-wide default or it is not a publicly available
    model.

    - `type: optional "default_model"`

      default: default_model

    - `value: object`

      The model and effort level that new conversations start with.

      - `api_name: string or null`

        The default model, or null when the organization uses the model Anthropic recommends.

      - `effort_level: "high" or "low" or "max" or 2 more or null`

        The effort level set for the default model, or null when the model's own default applies.

        - `"high"`

        - `"low"`

        - `"max"`

        - `"medium"`

        - `"xhigh"`

      - `effort_level_enforced: boolean`

        Whether `effort_level` applies to new conversations that use the default model, even if the member previously chose a different level.

      - `enforced: boolean`

        Whether the default model applies to new conversations even for members who chose another model before.

    - `name: optional "default_model"`

      default: default_model

  - `ModelAccess object`

    The organization-wide access setting for each model that is publicly available
    without separate approval. What a member can use also depends on their custom
    roles, on offers the organization redeemed, and on efficient mode and the model
    router in unified Chat and Cowork. Members who have the model router turned on can
    use some models in Chat and Cowork at any effort level, even if this setting turns
    those models off or limits their effort. Other products and features can have
    similar exceptions.

    - `type: optional "model_access"`

      default: model_access

    - `value: array of object`

      - `api_name: string`

        The model.

      - `enabled: boolean`

        Whether the model is turned on for the organization.

      - `max_effort_level: "high" or "low" or "max" or 2 more or null`

        The organization-wide limit on the effort level for the model, or null when none is set.

        - `"high"`

        - `"low"`

        - `"max"`

        - `"medium"`

        - `"xhigh"`

    - `name: optional "model_access"`

      default: model_access

#### Example

```bash
curl https://api.anthropic.com/v1/compliance/organizations/$ORGANIZATION_ID/settings \
    -H 'anthropic-version: 2026-10-21' \
    -H "Authorization: Bearer $ANTHROPIC_COMPLIANCE_API_KEY"
```

##### Response (200)

```json
{
  "api_keys": [
    {
      "id": "id",
      "created_at": "2019-12-27T18:11:19.117Z",
      "created_by_id": "created_by_id",
      "is_active": true,
      "name": "name",
      "scopes": [
        "string"
      ],
      "expires_at": "2019-12-27T18:11:19.117Z",
      "type": "compliance_api_key"
    }
  ],
  "organization_id": "organization_id",
  "settings": [
    {
      "name": "access_transparency_enabled",
      "value": true,
      "type": "boolean"
    }
  ],
  "type": "effective_organization_settings"
}
```

## Organizations › Security Posture

### Get an organization's security posture

**GET** `/v1/compliance/organizations/{organization_id}/security_posture`

Get an organization's security controls and their current results.

Returns the organization's security controls, evaluated at the time of the
request, each with its attestation when this endpoint returns one. The controls come
in one `controls` list, which is not paginated. A control can have no entry, for
example when it is about a feature that the organization cannot have, so a missing
control is not a pass.

The `anthropic-version` header is required: a request without it, or with a value
that is not an available version, returns 400.
The endpoint takes no query parameters, so there is no filter, and a request with
any query parameter also returns 400. A request also returns 400 when the Compliance
API is not enabled for the API key's parent organization.
The request returns 404 when `organization_id` names no organization, names one
that the API key cannot read, or names one whose security controls are not
available. A request over a rate limit returns 429.

One error has an `error_code` in `error.details`. A 503 with
`posture_evaluation_failed` means that the evaluation could not be completed.
Wait for the time in the `Retry-After` header before trying again. A 504 means
that the evaluation did not finish in time, and the request can be tried again.

#### Path parameters

- `organization_id: string`

  The organization's UUID

#### Headers

- `"anthropic-version": string`

  The version of the Claude API to use. A request that omits this header, or sends a value that is not an available version, returns a 400 error.

  See [API versions](https://platform.claude.com/docs/en/api/versioning?sdk=http) for the available versions.

- `"x-api-key": optional string`

#### Returns

- `type: "security_posture"`

  Always `security_posture`.

- `comments_status: "available" or "not_enabled" or "not_permitted" or 2 more`

  Whether attestation comments were read. More values can be added; read an unknown one as `unavailable`.

  - `"available"`

    Comments were read, so a null `comment` means that there is none, or that the attestation was saved moments ago.

  - `"not_enabled"`

    This endpoint does not return comments for the organization, so every `comment` is null.

  - `"not_permitted"`

    The API key holds neither `read:compliance_user_data` nor `read:org_audit`, so every `comment` and every `attested_by` is null.

  - `"requires_organization_key"`

    The API key was not created in the organization, for example because it was created for the parent organization, so no comment is read and every `comment` is null. `attested_by` is returned as it is to a key created in the organization. This value does not say whether this endpoint returns comments for the organization. Retrying does not help: only a key created in the organization can read its comments.

  - `"unavailable"`

    Comments could not be read for this response. A later request may succeed, but some causes persist, for example when the organization's customer-managed encryption key cannot be used.

- `controls: array of object`

  The organization's controls, never empty. A control can have no entry, for example when it is about a feature that the organization cannot have, so a missing control is not a pass.

  - `id: string`

    The control's identifier, which is the same for every organization and never changes.

  - `attestation: object or null`

    The attestation of this control. It is still returned after it stops being in effect; see its `state`. Null when nobody has attested, when attestations of this kind are not enabled for the organization, and while the status is `descriptive`, `not_applicable` or `not_evaluated`. It is also null when the attestation stored for the control is of a kind that this endpoint does not return, so null does not prove that nobody has attested.

    - `attested_at: string`

      When the attestation was made.

      format: date-time

    - `attested_by: object or null`

      Who made the attestation. Null when the response's `comments_status` is `not_permitted`, when showing who attested is not enabled for the organization, when the person's account has been deleted, or while Anthropic holds back who attested for every organization.

      - `type: "user_actor"`

        Always `user_actor`.

      - `user_id: string`

        User identifier (tagged ID, prefixed `user_`).

    - `comment: string or null`

      The comment saved with the attestation, of at most 2,000 characters. It is the text of the last save, which can keep words that an earlier administrator wrote. Null if there is none, or if the response's `comments_status` is not `available`.

    - `state: "check_passing" or "in_force" or "review_due" or "setting_changed" or null`

      Whether the attestation is still in effect. The API does not send null. More values can be added; read an unknown one as not in effect.

      - `"check_passing"`

        Not in effect: the automatic check passes.

      - `"in_force"`

        The attestation is in effect.

      - `"review_due"`

        Not in effect: the attestation's end date, also called its review date, has come, so it is due for review.

      - `"setting_changed"`

        Not in effect: the automatic check fails, either on a different value from the one whose risk was accepted, or after the accepted risk was recorded as ended.

  - `current_value: string or null`

    The value read for the control, as display text whose wording can change. It is in English, apart from values taken from the organization's settings, such as its allowed email domains. A list names only the entries that this endpoint recognizes, followed by the number of other entries, if any. Null on a manual control, while the status is `not_evaluated`, and while the status is `not_applicable` because the control applies only when another setting has a certain value.

  - `desired_state: string or null`

    The recommended value, as display text whose wording can change. It is in English, apart from values such as the organization's ID. Null when there is none for this organization.

  - `display_name: string`

    The control's display name, in English.

  - `rating: "descriptive" or "failed" or "not_attested" or "passed"`

    The control's overall result, which follows from `status`. More values can be added; read an unknown one as not passed.

    - `"descriptive"`

      Descriptive: not rated, which includes controls that do not apply or could not be read.

    - `"failed"`

      Failed. Because of an attestation that this endpoint does not return, a control can have this rating while the Security posture page shows it as Passed.

    - `"not_attested"`

      Not attested: a manual control with no attestation in effect.

    - `"passed"`

      Passed. This includes a control with an accepted risk in effect, whether automatic or manual.

  - `section: "capabilities" or "chats_desktop_mdm" or "claude_code_admin_console" or 7 more`

    The section that this control belongs to. More values can be added; treat an unknown one as a section of its own.

    - `"capabilities"`

      Capabilities

    - `"chats_desktop_mdm"`

      Chats: desktop device management

    - `"claude_code_admin_console"`

      Claude Code: admin console

    - `"claude_code_managed_settings"`

      Claude Code: managed settings

    - `"connectors_integrations"`

      Connectors and integrations

    - `"cowork_admin_console"`

      Cowork: admin console

    - `"cowork_desktop_mdm"`

      Cowork: desktop device management

    - `"data_privacy"`

      Data and privacy

    - `"healthy_adoption"`

      Healthy adoption

    - `"identity_access"`

      Identity and access

  - `setting_name: string or null`

    The `name` of the entry in the organization's effective settings that this control reads. Null when it reads no such entry.

  - `status: "attestation_not_enabled" or "attested_accepted_risk" or "attested_completed" or 10 more`

    Why the control has its rating. A manual control is one that only a person can check. An automatic control reads a value from the organization, usually one of its settings, and some are checked against a recommended value. The recommended values are those of the standard profile, which every organization is rated under. More values can be added; count a control with an unknown one by its `rating`.

    - `"attestation_not_enabled"`

      A manual control that nobody in the organization can attest to.

    - `"attested_accepted_risk"`

      A manual control attested as Accepted risk, with the attestation in effect.

    - `"attested_completed"`

      A manual control attested as Completed, with the attestation in effect.

    - `"descriptive"`

      The control is reported for information only.

    - `"exceeds_baseline"`

      The current value is stricter than the recommended value.

    - `"failed"`

      The current value does not meet the recommended value. An attestation that this endpoint does not return can also give a control this status.

    - `"failed_check_accepted_risk"`

      The automatic check fails, and an accepted risk is in effect.

    - `"matches_profile"`

      The current value equals the recommended value.

    - `"not_applicable"`

      The control does not apply to the organization.

    - `"not_attested"`

      A manual control that can be attested to, with no attestation in effect.

    - `"not_evaluated"`

      The setting behind the control, or another setting that decides whether the control applies, could not be read.

    - `"passed"`

      The current value meets the recommended value.

    - `"review"`

      The current value is looser than the recommended value.

- `evaluated_at: string`

  The time at which every control was evaluated.

  format: date-time

- `organization_id: string`

  The organization's UUID.

#### Example

```bash
curl https://api.anthropic.com/v1/compliance/organizations/$ORGANIZATION_ID/security_posture \
    -H 'anthropic-version: 2026-10-21' \
    -H "Authorization: Bearer $ANTHROPIC_COMPLIANCE_API_KEY"
```

##### Response (200)

```json
{
  "comments_status": "not_enabled",
  "controls": [
    {
      "id": "sso_enabled",
      "attestation": {
        "attested_at": "2025-03-12T18:22:41.123456Z",
        "attested_by": {
          "type": "user_actor",
          "user_id": "user_01WxYzAbCdEfGhJkMnPqRsTu"
        },
        "comment": null,
        "state": "in_force"
      },
      "current_value": "On",
      "desired_state": "On",
      "display_name": "Single sign-on (SSO)",
      "rating": "passed",
      "section": "identity_access",
      "setting_name": "sso_enabled",
      "status": "passed"
    }
  ],
  "evaluated_at": "2025-03-12T18:22:41.123456Z",
  "organization_id": "a1b2c3d4-e5f6-4789-a012-3456789abcde",
  "type": "security_posture"
}
```