---
title: Permissions
url: https://platform.claude.com/docs/en/api/compliance/organizations/roles/permissions
---

# Permissions

## List Compliance Role Permissions

**GET** `/v1/compliance/organizations/{org_uuid}/roles/{role_id}/permissions`

List Compliance Role Permissions

### Path parameters

- `org_uuid: string`

  The organization UUID

- `role_id: string`

  The role ID (tagged ID, e.g., rbac_role_abc123)

### Query parameters

- `limit: optional number`

  Maximum results (default: 500, max: 1000)

  default: 500, minimum: 1, maximum: 1000

- `page: optional string`

  Opaque pagination token from a previous response's `next_page` field. Pass this to retrieve the next page of results. Clients should treat this value as an opaque string and not attempt to parse or interpret its contents, as the format may change without notice.

### Headers

- `"anthropic-version": string`

  The version of the Claude API to use. Send an available version on every request. A request that sends any other value, including an empty one, returns a 400 error. This endpoint treats a request that omits this header as version `2023-06-01`; some other Compliance API endpoints return a 400 error instead.

  See [API versions](https://platform.claude.com/docs/en/api/versioning?sdk=http) for the available versions.

- `"x-api-key": optional string`

### Returns

- `data: array of object`

  List of permissions

  - `action: string`

    Action permitted on the resource

  - `resource_id: string`

    Identifier of the resource the permission applies to

  - `resource_type: string`

    Type of resource the permission applies to

- `has_more: boolean`

  Whether more records exist beyond the current result set

- `next_page: string or null`

  Token to retrieve the next page. Use this as the 'page' parameter in your next request

### Example

```bash
curl https://api.anthropic.com/v1/compliance/organizations/$ORG_UUID/roles/$ROLE_ID/permissions \
    -H 'anthropic-version: 2026-10-21' \
    -H "Authorization: Bearer $ANTHROPIC_COMPLIANCE_API_KEY"
```

#### Response (200)

```json
{
  "data": [
    {
      "action": "claude_code",
      "resource_id": "a1b2c3d4-e5f6-4789-a012-3456789abcde",
      "resource_type": "organization"
    }
  ],
  "has_more": true,
  "next_page": "cGFnZV90b2tlbl9leGFtcGxlXzE3MzQ1Njc4OTA="
}
```

## Domain types

### Permission List Response

- `PermissionListResponse object`

  Permission granted by a role.

  - `action: string`

    Action permitted on the resource

  - `resource_id: string`

    Identifier of the resource the permission applies to

  - `resource_type: string`

    Type of resource the permission applies to