---
title: Projects
url: https://platform.claude.com/docs/en/api/compliance/apps/projects
---

# Projects

## List projects

**GET** `/v1/compliance/apps/projects`

Lists project metadata with filtering capabilities. Results
are sorted chronologically (time ascending) by created_at.

### Query parameters

- `created_at: optional object`

  - `gt: optional string`

    Filter projects created after this time (RFC 3339 format). See `created_at.gte` for polling advice.

    format: date-time

  - `gte: optional string`

    Filter projects created at or after this time (RFC 3339 format). A newly created project can appear behind projects already returned, so when polling, start each window well before the previous poll began and deduplicate by `id`. A project can also join the list with earlier timestamps; omit the time filters to list those too.

    format: date-time

  - `lt: optional string`

    Filter projects created before this time (RFC 3339 format)

    format: date-time

  - `lte: optional string`

    Filter projects created at or before this time (RFC 3339 format)

    format: date-time

- `limit: optional number`

  Maximum results (default: 20, max: 100)

  default: 20, minimum: 1, maximum: 100

- `"organization_ids[]": optional array of string`

  Filter by organization IDs (accepts `org_...` or organization UUID). Enumerate IDs via `GET /v1/compliance/organizations`.

- `page: optional string`

  Opaque pagination token from a previous response's `next_page` field. Pass this to retrieve the next page of results. Clients should treat this value as an opaque string and not attempt to parse or interpret its contents, as the format may change without notice.

- `updated_at: optional object`

  - `gt: optional string`

    Filter projects updated after this time (RFC 3339 format)

    format: date-time

  - `gte: optional string`

    Filter projects updated at or after this time (RFC 3339 format)

    format: date-time

  - `lt: optional string`

    Filter projects updated before this time (RFC 3339 format)

    format: date-time

  - `lte: optional string`

    Filter projects updated at or before this time (RFC 3339 format)

    format: date-time

- `"user_ids[]": optional array of string`

  Filter by user IDs. Enumerate IDs via `GET /v1/compliance/organizations/{org_uuid}/users`.

### Headers

- `"anthropic-version": string`

  The version of the Claude API to use. Send an available version on every request. A request that sends any other value, including an empty one, returns a 400 error. This endpoint treats a request that omits this header as version `2023-06-01`; some other Compliance API endpoints return a 400 error instead.

  See [API versions](https://platform.claude.com/docs/en/api/versioning?sdk=http) for the available versions.

- `"x-api-key": optional string`

### Returns

- `data: array of object`

  List of projects sorted by creation date ascending. A page can hold fewer than `limit` projects, even none, while `has_more` is true.

  - `id: string`

    Project identifier. Opaque: more than one prefix is in use (`claude_proj_`, `chan_`), so compare identifiers as whole strings and read a project's kind from `is_coordinated`.

  - `created_at: string`

    Project creation timestamp

    format: date-time

  - `deleted_at: string or null`

    Timestamp when the project was deleted by an end user, or null otherwise. Always null when `is_coordinated` is true.

    format: date-time

  - `href: string or null`

    URL to view this project in claude.ai

  - `is_coordinated: boolean`

    If true, the project's conversations are remote sessions; if false, they are chats

  - `is_private: boolean`

    If false, the project is visible to all organization members; if true the project is accessible only to the creator and specified collaborators. Always true when `is_coordinated` is true.

  - `name: string`

    Project name

  - `organization_uuid: string`

    Organization UUID this project belongs to

  - `updated_at: string`

    Project last update timestamp. When `is_coordinated` is true, it moves only when the project's own record changes: a message in one of its sessions does not move it.

    format: date-time

  - `user: object or null`

    Project creator information, or null if the creator's account has been deleted or the creator is no longer a member of an organization the key may read

    - `id: string`

      User identifier (tagged ID)

    - `email_address: string`

      User's email address

  - `organization_id: string`

    **Deprecated**

    Organization identifier (tagged ID)

- `has_more: boolean`

  Whether more records exist beyond the current result set

- `next_page: string or null`

  Token to retrieve the next page. Use this as the 'page' parameter in your next request

### Example

```bash
curl https://api.anthropic.com/v1/compliance/apps/projects \
    -H 'anthropic-version: 2026-10-21' \
    -H "Authorization: Bearer $ANTHROPIC_COMPLIANCE_API_KEY"
```

#### Response (200)

```json
{
  "data": [
    {
      "id": "claude_proj_abc123",
      "name": "Q4 Product Planning",
      "created_at": "2025-06-01T10:00:00Z",
      "updated_at": "2025-06-15T14:30:00Z",
      "is_private": true,
      "organization_id": "org_abc123",
      "organization_uuid": "abc12345-6789-0abc-def0-123456789abc",
      "user": {
        "id": "user_xyz456",
        "email_address": "user@example.com"
      },
      "href": "https://claude.ai/project/abcdef01-2345-6789-abcd-ef0123456789"
    }
  ],
  "has_more": true,
  "next_page": "page_eyJjcmVhdGVkX2F0IjoiMjAyNS0wNi0wMVQxMDowMDowMFoiLCJ1dWlkIjoiYWJjMTIzIn0="
}
```

## Get project details

**GET** `/v1/compliance/apps/projects/{project_id}`

Get detailed information for a specific project.

### Path parameters

- `project_id: string`

  The project ID, as the list endpoint returns it (e.g., claude_proj_abc123)

### Headers

- `"anthropic-version": string`

  The version of the Claude API to use. Send an available version on every request. A request that sends any other value, including an empty one, returns a 400 error. This endpoint treats a request that omits this header as version `2023-06-01`; some other Compliance API endpoints return a 400 error instead.

  See [API versions](https://platform.claude.com/docs/en/api/versioning?sdk=http) for the available versions.

- `"x-api-key": optional string`

### Returns

- `id: string`

  Project identifier. Opaque: more than one prefix is in use (`claude_proj_`, `chan_`), so compare identifiers as whole strings and read a project's kind from `is_coordinated`.

- `attachments_count: number`

  Number of attachments contained within this project

- `chats_count: number`

  Number of conversations contained within this project: its chats or, when `is_coordinated` is true, its remote sessions, counted up to 5,000

- `created_at: string`

  Project creation timestamp

  format: date-time

- `deleted_at: string or null`

  Timestamp when the project was deleted by an end user, or null otherwise. Always null when `is_coordinated` is true.

  format: date-time

- `description: string`

  Project description

- `href: string or null`

  URL to view this project in claude.ai

- `instructions: string`

  Project's custom instructions / prompt

- `is_coordinated: boolean`

  If true, the project's conversations are remote sessions; if false, they are chats

- `is_private: boolean`

  If false, the project is visible to all organization members; if true the project is accessible only to the creator and specified collaborators. Always true when `is_coordinated` is true.

- `name: string`

  Project name

- `organization_uuid: string`

  Organization UUID this project belongs to

- `tags: map[string]`

  The project's tags, as each tag key's text mapped to its value's text. Empty when tags aren't served for the project, so empty doesn't always mean that it has none.

- `updated_at: string`

  Project last update timestamp. When `is_coordinated` is true, it moves only when the project's own record changes: a message in one of its sessions does not move it.

  format: date-time

- `user: object or null`

  Project creator information, or null if the creator's account has been deleted or the creator is no longer a member of an organization the key may read

  - `id: string`

    User identifier (tagged ID)

  - `email_address: string`

    User's email address

- `organization_id: string`

  **Deprecated**

  Organization identifier (tagged ID)

### Example

```bash
curl https://api.anthropic.com/v1/compliance/apps/projects/$PROJECT_ID \
    -H 'anthropic-version: 2026-10-21' \
    -H "Authorization: Bearer $ANTHROPIC_COMPLIANCE_API_KEY"
```

#### Response (200)

```json
{
  "id": "claude_proj_01Nm7PqRsTuVwXyZaBcDeFgH",
  "attachments_count": 3,
  "chats_count": 14,
  "created_at": "2025-03-12T18:22:41.123456Z",
  "deleted_at": "2019-12-27T18:11:19.117Z",
  "description": "Planning and research for the Q3 launch",
  "href": "https://claude.ai/project/3c9d2e1f-7a6b-4c58-9d3e-2f1a7b6c5d48",
  "instructions": "Focus on concise, actionable answers.",
  "is_coordinated": true,
  "is_private": true,
  "name": "Q3 Product Launch",
  "organization_id": "org_015eofRkKpogX7uDKUyvBTph",
  "organization_uuid": "a1b2c3d4-e5f6-4789-a012-3456789abcde",
  "tags": {
    "cost_code": "CC-100"
  },
  "updated_at": "2025-03-14T09:05:17.456789Z",
  "user": {
    "id": "user_01WxYzAbCdEfGhJkMnPqRsTu",
    "email_address": "jane.doe@example.com"
  }
}
```

## Delete project

**DELETE** `/v1/compliance/apps/projects/{project_id}`

Delete a project for compliance purposes.

Hard-deletes the project and all its associated data including:

- All project documents and files
- All role assignments
- Knowledge base (if RAG is enabled)
- Sync sources

Project must have no attached chats - returns 409 if chats exist.

### Path parameters

- `project_id: string`

  The project ID, as the list endpoint returns it (e.g., claude_proj_abc123)

### Headers

- `"anthropic-version": string`

  The version of the Claude API to use. Send an available version on every request. A request that sends any other value, including an empty one, returns a 400 error. This endpoint treats a request that omits this header as version `2023-06-01`; some other Compliance API endpoints return a 400 error instead.

  See [API versions](https://platform.claude.com/docs/en/api/versioning?sdk=http) for the available versions.

- `"x-api-key": optional string`

### Returns

- `type: optional "claude_project_deleted"`

  Constant string confirming deletion.

  default: claude_project_deleted

- `claude_project_id: string`

  The ID of the Claude project that was deleted

- `id: string`

  **Deprecated**: Use `claude_project_id` instead; `id` always has the same value.

  Use `claude_project_id` instead; it has the same value.

### Example

```bash
curl https://api.anthropic.com/v1/compliance/apps/projects/$PROJECT_ID \
    -X DELETE \
    -H 'anthropic-version: 2026-10-21' \
    -H "Authorization: Bearer $ANTHROPIC_COMPLIANCE_API_KEY"
```

#### Response (200)

```json
{
  "id": "id",
  "claude_project_id": "claude_project_id",
  "type": "claude_project_deleted"
}
```

## Domain types

### Project Retrieve Response

- `ProjectRetrieveResponse object`

  Detailed project information for compliance responses.

  - `id: string`

    Project identifier. Opaque: more than one prefix is in use (`claude_proj_`, `chan_`), so compare identifiers as whole strings and read a project's kind from `is_coordinated`.

  - `attachments_count: number`

    Number of attachments contained within this project

  - `chats_count: number`

    Number of conversations contained within this project: its chats or, when `is_coordinated` is true, its remote sessions, counted up to 5,000

  - `created_at: string`

    Project creation timestamp

    format: date-time

  - `deleted_at: string or null`

    Timestamp when the project was deleted by an end user, or null otherwise. Always null when `is_coordinated` is true.

    format: date-time

  - `description: string`

    Project description

  - `href: string or null`

    URL to view this project in claude.ai

  - `instructions: string`

    Project's custom instructions / prompt

  - `is_coordinated: boolean`

    If true, the project's conversations are remote sessions; if false, they are chats

  - `is_private: boolean`

    If false, the project is visible to all organization members; if true the project is accessible only to the creator and specified collaborators. Always true when `is_coordinated` is true.

  - `name: string`

    Project name

  - `organization_uuid: string`

    Organization UUID this project belongs to

  - `tags: map[string]`

    The project's tags, as each tag key's text mapped to its value's text. Empty when tags aren't served for the project, so empty doesn't always mean that it has none.

  - `updated_at: string`

    Project last update timestamp. When `is_coordinated` is true, it moves only when the project's own record changes: a message in one of its sessions does not move it.

    format: date-time

  - `user: object or null`

    Project creator information, or null if the creator's account has been deleted or the creator is no longer a member of an organization the key may read

    - `id: string`

      User identifier (tagged ID)

    - `email_address: string`

      User's email address

  - `organization_id: string`

    **Deprecated**

    Organization identifier (tagged ID)

### Project List Response

- `ProjectListResponse object`

  Project information for compliance responses.

  - `id: string`

    Project identifier. Opaque: more than one prefix is in use (`claude_proj_`, `chan_`), so compare identifiers as whole strings and read a project's kind from `is_coordinated`.

  - `created_at: string`

    Project creation timestamp

    format: date-time

  - `deleted_at: string or null`

    Timestamp when the project was deleted by an end user, or null otherwise. Always null when `is_coordinated` is true.

    format: date-time

  - `href: string or null`

    URL to view this project in claude.ai

  - `is_coordinated: boolean`

    If true, the project's conversations are remote sessions; if false, they are chats

  - `is_private: boolean`

    If false, the project is visible to all organization members; if true the project is accessible only to the creator and specified collaborators. Always true when `is_coordinated` is true.

  - `name: string`

    Project name

  - `organization_uuid: string`

    Organization UUID this project belongs to

  - `updated_at: string`

    Project last update timestamp. When `is_coordinated` is true, it moves only when the project's own record changes: a message in one of its sessions does not move it.

    format: date-time

  - `user: object or null`

    Project creator information, or null if the creator's account has been deleted or the creator is no longer a member of an organization the key may read

    - `id: string`

      User identifier (tagged ID)

    - `email_address: string`

      User's email address

  - `organization_id: string`

    **Deprecated**

    Organization identifier (tagged ID)

### Project Delete Response

- `ProjectDeleteResponse object`

  Response for deleting a Claude project.

  - `type: optional "claude_project_deleted"`

    Constant string confirming deletion.

    default: claude_project_deleted

  - `claude_project_id: string`

    The ID of the Claude project that was deleted

  - `id: string`

    **Deprecated**: Use `claude_project_id` instead; `id` always has the same value.

    Use `claude_project_id` instead; it has the same value.

## Projects › Attachments

### List project attachments

**GET** `/v1/compliance/apps/projects/{project_id}/attachments`

List files and documents attached to a project.

List files and project documents attached to the project referenced by project_id.
This includes the IDs of attached files, and attached project documents.

The raw binary content of attached files can be downloaded using the
GET /v1/compliance/apps/chats/files/{claude_file_id}/content endpoint.

The text content of attached project documents can be fetched using the
GET /v1/compliance/apps/projects/documents/{claude_proj_doc_id} endpoint.

#### Path parameters

- `project_id: string`

  The project ID, as the list endpoint returns it (e.g., claude_proj_abc123)

#### Query parameters

- `limit: optional number`

  Maximum results (default: 20, max: 100)

  default: 20, minimum: 1, maximum: 100

- `page: optional string`

  Opaque pagination token from a previous response's `next_page` field. Pass this to retrieve the next page of results. Clients should treat this value as an opaque string and not attempt to parse or interpret its contents, as the format may change without notice.

#### Headers

- `"anthropic-version": string`

  The version of the Claude API to use. Send an available version on every request. A request that sends any other value, including an empty one, returns a 400 error. This endpoint treats a request that omits this header as version `2023-06-01`; some other Compliance API endpoints return a 400 error instead.

  See [API versions](https://platform.claude.com/docs/en/api/versioning?sdk=http) for the available versions.

- `"x-api-key": optional string`

#### Returns

- `data: array of ProjectFile or ProjectDoc`

  List of attachments sorted chronologically by created_at, tie break by id

  - `ProjectFile object`

    File attachment reference for compliance responses.

    - `type: "project_file"`

      Discriminator marking this as a binary file

      default: project_file

    - `id: string`

      File identifier (e.g., 'claude_file_abcd'). Opaque: in a project whose `is_coordinated` is true it starts with `claude_proj_file_`, and each save of the file gives it a new `id` and `created_at`, after which the old `id` is not found.

    - `created_at: string`

      Creation timestamp (RFC 3339 format)

      format: date-time

    - `filename: string`

      Display name of the file (e.g., 'document.pdf'). In a project whose `is_coordinated` is true, its path from the project's root.

    - `md5: string or null`

      Lowercase hex MD5 of the file's preferred downloadable variant, when recorded. Null otherwise. Use the per-file `/metadata` endpoint for the authoritative value.

    - `mime_type: string`

      MIME type of the file's preferred downloadable variant when one is recorded, else 'application/octet-stream'. Use the per-file `/metadata` endpoint for the authoritative value.

    - `size_bytes: number or null`

      Size in bytes of the file's preferred downloadable variant, when recorded. Null otherwise. Use the per-file `/metadata` endpoint for the authoritative value.

  - `ProjectDoc object`

    Project document attachment reference for compliance responses.

    - `type: "project_doc"`

      Discriminator marking this as a plain text document

      default: project_doc

    - `id: string`

      Project document identifier (e.g., 'claude_proj_doc_abcd')

    - `created_at: string`

      Creation timestamp (RFC 3339 format)

      format: date-time

    - `filename: string`

      Display name of the document (e.g., 'document.txt')

    - `mime_type: "text/plain"`

      MIME type of the project document, always set to plain text

      default: text/plain

    - `updated_at: string or null`

      Last-modified timestamp of the document. Reserved for future use — currently always null.

      format: date-time

- `has_more: boolean`

  Whether more records exist beyond the current result set

- `next_page: string or null`

  To get the next page, use the 'next_page' from the current response as the 'page' in your next request

#### Example

```bash
curl https://api.anthropic.com/v1/compliance/apps/projects/$PROJECT_ID/attachments \
    -H 'anthropic-version: 2026-10-21' \
    -H "Authorization: Bearer $ANTHROPIC_COMPLIANCE_API_KEY"
```

##### Response (200)

```json
{
  "data": [
    {
      "id": "id",
      "created_at": "2019-12-27T18:11:19.117Z",
      "filename": "filename",
      "md5": "md5",
      "mime_type": "mime_type",
      "size_bytes": 0,
      "type": "project_file"
    }
  ],
  "has_more": true,
  "next_page": "next_page"
}
```

## Projects › Collaborators

### List project collaborators

**GET** `/v1/compliance/apps/projects/{project_id}/collaborators`

List the users, groups, and organization-wide grants on a project.

Each entry represents one active role assignment on the project. Principals
are returned as a discriminated union on `type` — an individual user, an
RBAC group, the whole organization, or all holders of an organization-level
role.

#### Path parameters

- `project_id: string`

  The project ID, as the list endpoint returns it (e.g., claude_proj_abc123)

#### Query parameters

- `limit: optional number`

  Maximum results (default: 20, max: 100)

  default: 20, minimum: 1, maximum: 100

- `page: optional string`

  Opaque pagination token from a previous response's `next_page` field. Pass this to retrieve the next page of results. Clients should treat this value as an opaque string and not attempt to parse or interpret its contents, as the format may change without notice.

#### Headers

- `"anthropic-version": string`

  The version of the Claude API to use. Send an available version on every request. A request that sends any other value, including an empty one, returns a 400 error. This endpoint treats a request that omits this header as version `2023-06-01`; some other Compliance API endpoints return a 400 error instead.

  See [API versions](https://platform.claude.com/docs/en/api/versioning?sdk=http) for the available versions.

- `"x-api-key": optional string`

#### Returns

- `data: array of User or Group or Organization or OrganizationRole`

  List of collaborators sorted chronologically by granted_at, tie break by the underlying role-assignment UUID

  - `User object`

    An individual user granted a role on a project.

    - `type: "user"`

      Discriminator marking this as an individual user collaborator

      default: user

    - `granted_at: string`

      When this collaborator was granted access (RFC 3339 format)

      format: date-time

    - `role: "admin" or "editor" or "owner" or "viewer"`

      Role granted on the project

      - `"admin"`

      - `"editor"`

      - `"owner"`

      - `"viewer"`

    - `user_id: string or null`

      Identifier of the user granted access (tagged ID), or null if their account has since been deleted

  - `Group object`

    An RBAC group granted a role on a project.

    - `type: "group"`

      Discriminator marking this as a group collaborator

      default: group

    - `granted_at: string`

      When this collaborator was granted access (RFC 3339 format)

      format: date-time

    - `group_id: string`

      Identifier of the group granted access (tagged ID)

    - `role: "admin" or "editor" or "owner" or "viewer"`

      Role granted on the project

      - `"admin"`

      - `"editor"`

      - `"owner"`

      - `"viewer"`

  - `Organization object`

    An entire organization granted a role on a project.

    - `type: "organization"`

      Discriminator marking this as an organization-wide grant

      default: organization

    - `granted_at: string`

      When this collaborator was granted access (RFC 3339 format)

      format: date-time

    - `organization_uuid: string`

      UUID of the organization granted access

    - `role: "admin" or "editor" or "owner" or "viewer"`

      Role granted on the project

      - `"admin"`

      - `"editor"`

      - `"owner"`

      - `"viewer"`

  - `OrganizationRole object`

    All holders of an organization-level role granted a role on a project.

    - `type: "organization_role"`

      Discriminator marking this as a grant to all organization members holding a specific org-level role

      default: organization_role

    - `granted_at: string`

      When this collaborator was granted access (RFC 3339 format)

      format: date-time

    - `organization_role: string`

      The organization-level role whose holders are granted access

    - `role: "admin" or "editor" or "owner" or "viewer"`

      Role granted on the project

      - `"admin"`

      - `"editor"`

      - `"owner"`

      - `"viewer"`

- `has_more: boolean`

  Whether more records exist beyond the current result set

- `next_page: string or null`

  To get the next page, use the 'next_page' from the current response as the 'page' in your next request

#### Example

```bash
curl https://api.anthropic.com/v1/compliance/apps/projects/$PROJECT_ID/collaborators \
    -H 'anthropic-version: 2026-10-21' \
    -H "Authorization: Bearer $ANTHROPIC_COMPLIANCE_API_KEY"
```

##### Response (200)

```json
{
  "data": [
    {
      "granted_at": "2019-12-27T18:11:19.117Z",
      "role": "admin",
      "type": "user",
      "user_id": "user_id"
    }
  ],
  "has_more": true,
  "next_page": "next_page"
}
```

## Projects › Documents

### Get project document content

**GET** `/v1/compliance/apps/projects/documents/{document_id}`

Get detailed information for a specific project document.

#### Path parameters

- `document_id: string`

  The document ID (tagged ID, e.g., claude_proj_doc_abc123)

#### Headers

- `"anthropic-version": string`

  The version of the Claude API to use. Send an available version on every request. A request that sends any other value, including an empty one, returns a 400 error. This endpoint treats a request that omits this header as version `2023-06-01`; some other Compliance API endpoints return a 400 error instead.

  See [API versions](https://platform.claude.com/docs/en/api/versioning?sdk=http) for the available versions.

- `"x-api-key": optional string`

#### Returns

- `id: string`

  Project document identifier (tagged ID)

- `content: string`

  Document text content

- `created_at: string`

  Document creation timestamp

  format: date-time

- `filename: string`

  Document filename

- `user: object or null`

  Document creator information, or null if the creator's account has been deleted or the creator is no longer a member of an organization the key may read

  - `id: string`

    User identifier (tagged ID)

  - `email_address: string`

    User's email address

#### Example

```bash
curl https://api.anthropic.com/v1/compliance/apps/projects/documents/$DOCUMENT_ID \
    -H 'anthropic-version: 2026-10-21' \
    -H "Authorization: Bearer $ANTHROPIC_COMPLIANCE_API_KEY"
```

##### Response (200)

```json
{
  "id": "claude_proj_doc_01Qr8StUvWxYzAbCdEfGhJjK",
  "content": "# Design notes\n\n- Item one\n- Item two\n",
  "created_at": "2025-03-12T18:22:41.123456Z",
  "filename": "design-notes.txt",
  "user": {
    "id": "user_01WxYzAbCdEfGhJkMnPqRsTu",
    "email_address": "jane.doe@example.com"
  }
}
```

### Get project document metadata

**GET** `/v1/compliance/apps/projects/documents/{document_id}/metadata`

Returns metadata for a project document, without the content body.

Use the sibling `GET /v1/compliance/apps/projects/documents/{document_id}`
endpoint to fetch the document text. The `md5` and `size_bytes`
fields here are computed over the UTF-8 encoding of that text, so a DLP
consumer can dedupe or match hashes without downloading every document.

#### Path parameters

- `document_id: string`

  The document ID (tagged ID, e.g., claude_proj_doc_abc123)

#### Headers

- `"anthropic-version": string`

  The version of the Claude API to use. Send an available version on every request. A request that sends any other value, including an empty one, returns a 400 error. This endpoint treats a request that omits this header as version `2023-06-01`; some other Compliance API endpoints return a 400 error instead.

  See [API versions](https://platform.claude.com/docs/en/api/versioning?sdk=http) for the available versions.

- `"x-api-key": optional string`

#### Returns

- `id: string`

  Project document identifier (tagged ID)

- `claude_project_id: string`

  The project this document belongs to

- `created_at: string`

  Document creation timestamp

  format: date-time

- `filename: string`

  Document filename

- `md5: string`

  Lowercase hex MD5 of the document content (UTF-8 encoded). Matches the `content` field returned by the sibling content endpoint.

- `mime_type: "text/plain"`

  MIME type of the document content, always plain text

  default: text/plain

- `size_bytes: number`

  Size in bytes of the document content (UTF-8 encoded)

- `user: object or null`

  Document creator information, or null if the creator's account has been deleted or the creator is no longer a member of an organization the key may read

  - `id: string`

    User identifier (tagged ID)

  - `email_address: string`

    User's email address

#### Example

```bash
curl https://api.anthropic.com/v1/compliance/apps/projects/documents/$DOCUMENT_ID/metadata \
    -H 'anthropic-version: 2026-10-21' \
    -H "Authorization: Bearer $ANTHROPIC_COMPLIANCE_API_KEY"
```

##### Response (200)

```json
{
  "id": "id",
  "claude_project_id": "claude_project_id",
  "created_at": "2019-12-27T18:11:19.117Z",
  "filename": "filename",
  "md5": "md5",
  "mime_type": "text/plain",
  "size_bytes": 0,
  "user": {
    "id": "user_01WxYzAbCdEfGhJkMnPqRsTu",
    "email_address": "jane.doe@example.com"
  }
}
```

### Delete project document

**DELETE** `/v1/compliance/apps/projects/documents/{document_id}`

Delete a project document for compliance purposes.

Hard-deletes the project document permanently.

#### Path parameters

- `document_id: string`

  The document ID (tagged ID, e.g., claude_proj_doc_abc123)

#### Headers

- `"anthropic-version": string`

  The version of the Claude API to use. Send an available version on every request. A request that sends any other value, including an empty one, returns a 400 error. This endpoint treats a request that omits this header as version `2023-06-01`; some other Compliance API endpoints return a 400 error instead.

  See [API versions](https://platform.claude.com/docs/en/api/versioning?sdk=http) for the available versions.

- `"x-api-key": optional string`

#### Returns

- `type: "claude_project_document_deleted"`

  Constant string confirming deletion.

  default: claude_project_document_deleted

- `claude_project_document_id: string`

  The ID of the project document that was deleted

- `id: string`

  **Deprecated**: Use `claude_project_document_id` instead; `id` always has the same value.

  Use `claude_project_document_id` instead; it has the same value.

#### Example

```bash
curl https://api.anthropic.com/v1/compliance/apps/projects/documents/$DOCUMENT_ID \
    -X DELETE \
    -H 'anthropic-version: 2026-10-21' \
    -H "Authorization: Bearer $ANTHROPIC_COMPLIANCE_API_KEY"
```

##### Response (200)

```json
{
  "id": "id",
  "claude_project_document_id": "claude_project_document_id",
  "type": "claude_project_document_deleted"
}
```