---
title: Query compliance activities
url: https://platform.claude.com/docs/en/api/compliance/activities/list
---

# Query compliance activities

**GET** `/v1/compliance/activities`

List compliance activities for the authenticated tenant.

The tenant is the caller's parent organization, or — for an organization
with no parent — the organization itself. Returns a paginated list of
compliance activities that can be filtered by various criteria.

Some sign-in, failed sign-in, and sign-out activities, and some changes to
the parent organization's security settings, apply to several
organizations. The feed records a copy of such an activity for each
organization it applies to. A key restricted to one organization returns
that organization's copies. A copy has its own `id`, and its
`organization_id` and `organization_uuid` identify the organization it was
copied to. A key for the parent organization never returns copies, even
when the request filters by `organization_ids[]`.

A page can hold fewer than `limit` activities while `has_more` is `true`,
so keep paging until `has_more` is `false`.

## Query parameters

- `"activity_types[]": optional array of "abuse_decision_received" or "account_deleted" or "account_migration_completed" or 711 more`

  Filter activities by type. See the response `data` schema for the additional fields each type returns. Cannot be combined with `exclude_activity_types[]`.

  - `"abuse_decision_received"`

    An external anti-abuse service reported a consequential decision about a sign-in or sign-up attempt.

  - `"account_deleted"`

    User-initiated self-service account deletion.

  - `"account_migration_completed"`

    A personal Claude account's migration into the organization finished: the migrated data is now part of the organization.

  - `"account_migration_failed"`

    A personal Claude account's migration into the organization did not complete.

  - `"account_migration_started"`

    A personal Claude account began migrating into the organization: its data, including conversations, projects and files, is being moved from the member's personal account into this organization.

  - `"admin_api_key_created"`

    An admin API key was created.

  - `"admin_api_key_deleted"`

    An admin API key was deleted.

  - `"admin_api_key_updated"`

    An admin API key was updated (renamed or activated/deactivated).

  - `"admin_connector_request_resolved"`

    Admin approved or dismissed pending member requests to enable an MCP connector.

  - `"admin_request_created"`

    Admin request created by an org member (seat upgrade, role upgrade, limit increase, join org, end-user invite).

  - `"admin_request_resolved"`

    A member's request for admin action, such as a request for the Developer role, was approved or dismissed. Recorded even when the decision changed nothing else about the member.

  - `"admin_setup_checklist_step_delegated"`

    A step of the Claude Enterprise admin setup checklist was delegated to a teammate — an organization member, or an email address that has not joined the organization yet — replacing any earlier delegation of that step.

  - `"admin_setup_checklist_step_delegation_cancelled"`

    The delegation of a Claude Enterprise admin setup checklist step was cancelled.

  - `"age_verified"`

    User age was verified.

    This activity type is retired: this feed no longer records age
    verifications. Activities of this type recorded earlier are still returned.

  - `"anonymous_mobile_login_attempted"`

    Anonymous mobile login was attempted.

  - `"anthropic_access"`

    An Anthropic employee accessed customer data under a permitted access reason.

  - `"api_key_created"`

    Activity logged when a new API key is created.

  - `"apple_watch_login_succeeded"`

    A user's Apple Watch was signed in to Claude through the Claude app on their iPhone.

  - `"audit_log_export_accessed"`

    Audit log export file was accessed/downloaded via signed URL.

  - `"audit_log_export_started"`

    Audit log export was initiated.

  - `"billing_detail_updated"`

    One of the organization's billing details was changed (a value was set or removed, or a change Anthropic proposed was accepted or declined); the value itself is not included.

  - `"billing_emails_updated"`

    The organization's billing email recipients were updated.

  - `"ccr_agent_created"`

    A Claude Code agent was created.

  - `"ccr_agent_deleted"`

    A Claude Code agent was deleted.

  - `"ccr_agent_proxy_anthropic_oidc_token_exchanged"`

    The Claude Code agent proxy exchanged a minted identity token for short-lived credentials in the organization's own cloud. Recorded for exchange targets only (such as "aws" and "gcp"; the "direct" target has no exchange step). One event is recorded per exchange call; a request served from the proxy's exchanged-credential cache does not exchange again and is not recorded here. Per-request detail for traffic the credentials were injected into is available in the agent proxy network events.

  - `"ccr_agent_proxy_anthropic_oidc_token_minted"`

    The Claude Code agent proxy minted a short-lived identity token for an anthropic_oidc credential. One event is recorded per fresh token issuance; a request served from the proxy's short-lived token cache does not mint a new token and is not recorded here. Per-request detail for traffic the credential was injected into is available in the agent proxy network events.

  - `"ccr_agent_proxy_credential_created"`

    A Claude Code agent proxy credential was created. Credentials hold the secrets the agent proxy injects into requests Claude Code sessions send to approved external services; each credential belongs to an agent proxy profile. Audit events carry only credential names and settings, never the secret material itself.

  - `"ccr_agent_proxy_credential_deleted"`

    A Claude Code agent proxy credential was deleted. Its secret material was removed and can no longer be sent to any host.

  - `"ccr_agent_proxy_credential_rotated"`

    A Claude Code agent proxy credential's secret material was replaced. The replacement keeps the same name, profile, and allowed hosts under a new credential identifier, and everything that referenced the old credential now uses the replacement.

  - `"ccr_agent_proxy_credential_updated"`

    A Claude Code agent proxy credential's settings were updated. Only the display name and the allowed host patterns can be updated; the secret material can only be replaced through a rotation.

  - `"ccr_agent_proxy_destination_created"`

    An agent proxy destination was created: a server to which a rule can send a session's allowed outbound requests in place of the host each request names.

  - `"ccr_agent_proxy_destination_deleted"`

    An agent proxy destination was deleted.

  - `"ccr_agent_proxy_network_events_listed"`

    A Claude Code network activity export was accessed for the given hour.

  - `"ccr_agent_proxy_profile_bound"`

    A Claude Code agent proxy profile was bound to a scope, applying its policy to Claude Code sessions in that scope.

  - `"ccr_agent_proxy_profile_created"`

    A Claude Code agent proxy profile was created. Agent proxy profiles are named, reusable bundles of access policy that administrators bind to parts of the organization.

  - `"ccr_agent_proxy_profile_deleted"`

    A Claude Code agent proxy profile was deleted, removing its policy from everything it was bound to.

  - `"ccr_agent_proxy_profile_unbound"`

    A Claude Code agent proxy profile was unbound from a scope, removing its policy from Claude Code sessions in that scope.

  - `"ccr_agent_proxy_profile_updated"`

    A Claude Code agent proxy profile's configuration was updated.

  - `"ccr_agent_proxy_provisioning_credential_rejected"`

    An organization owner rejected a credential that a teammate submitted via an agent proxy provisioning link: the credential and its disabled rule were deleted and the link was revoked. The actor is the owner; the submitter is recorded for attribution.

  - `"ccr_agent_proxy_provisioning_link_enabled"`

    An organization owner enabled a credential that a teammate submitted via an agent proxy provisioning link: the disabled rule created at submission was switched to enforce, so the credential now takes traffic. The actor is the owner; the submitter is the actor on the prior ccr_agent_proxy_provisioning_link_submitted event.

  - `"ccr_agent_proxy_provisioning_link_generated"`

    An organization owner generated a one-time agent proxy credential provisioning link so a teammate can submit a credential into the target agent proxy profile without holding the owner role.

  - `"ccr_agent_proxy_provisioning_link_revoked"`

    An organization owner revoked an unfilled agent proxy provisioning link.

  - `"ccr_agent_proxy_provisioning_link_submitted"`

    A teammate submitted a credential via an agent proxy provisioning link. The credential and a disabled rule are created; the credential takes traffic only after an organization owner enables the submitted credential. This event records the link-mediated lifecycle; the credential itself additionally emits ccr_agent_proxy_credential_created.

  - `"ccr_agent_proxy_rule_created"`

    An agent proxy rule was created. A rule decides what happens to a session's outbound requests that match it.

  - `"ccr_agent_proxy_rule_deleted"`

    An agent proxy rule was deleted.

  - `"ccr_agent_proxy_rule_updated"`

    An agent proxy rule was updated. An update replaces everything the rule matches and does, so the host name patterns here are the rule's complete set after the update.

  - `"ccr_agent_slack_access_scope_created"`

    A Claude Code agent was granted access to read or write in an additional Slack channel beyond the one it is assigned to.

  - `"ccr_agent_slack_access_scope_deleted"`

    A Claude Code agent's access to an additional Slack channel was revoked.

  - `"ccr_agent_slack_binding_created"`

    A Claude Code agent was assigned to a Slack channel or workspace as its dedicated agent.

  - `"ccr_agent_slack_binding_deleted"`

    A Claude Code agent's assignment to a Slack channel or workspace was removed.

  - `"ccr_agent_updated"`

    A Claude Code agent's configuration was updated. Also emitted with updated_fields ["is_virtual"] alone when an auto-provisioned agent is promoted to a configured one, whether by an update request targeting it or by binding an agent proxy profile to it.

  - `"ccr_channel_manager_added"`

    An org owner/admin assigned an organization member to manage the Claude-in-Slack configuration of one Slack channel.

  - `"ccr_channel_manager_removed"`

    An org owner/admin removed an organization member's assignment to manage the Claude-in-Slack configuration of one Slack channel.

  - `"ccr_cross_session_message_accepted"`

    A message from one of a user's Claude Code cloud sessions was accepted into another of the same user's sessions that requires a trusted device. A cloud session has no device, so the server checked that the sending session requires a trusted device too. The message text is not recorded.

  - `"ccr_role_channel_assignment_deleted"`

    CcrRoleChannelAssignmentDeleted is emitted when an org owner/admin removes an RBAC role's channel assignment row (the role reverts to granting zero channels).

  - `"ccr_role_channel_assignment_updated"`

    CcrRoleChannelAssignmentUpdated is emitted when an org owner/admin sets or replaces the list of Slack channels an RBAC role's holders may configure via the delegated Claude-in-Slack channel-manage surface.

  - `"ccr_routine_tags_updated"`

    The tags on a Claude Code routine (also called a scheduled task in the apps) were changed: a value was set or changed for some tag keys, or removed for others.

  - `"ccr_session_created"`

    A Claude Code session was created. A session is one coding interaction with Claude.

  - `"ccr_session_deleted"`

    A Claude Code session was deleted.

  - `"ccr_session_feedback_submitted"`

    A user sent feedback on a Claude Code session to Anthropic with part of the session's transcript, or with the ID of a model response in it; not every such report produces this activity.

  - `"ccr_session_file_added"`

    A user added a file to a Claude Code session; not every file added to a session produces this activity.

  - `"ccr_session_tags_updated"`

    The tags on a Claude Code session were changed: a value was set or changed for some tag keys, or removed for others.

  - `"ccr_session_updated"`

    A Claude Code session's settings were updated.

  - `"ccr_slack_channel_joined"`

    Claude's Slack app joined a public Slack channel at an organization administrator's request.

  - `"claude_artifact_access_failed"`

    An attempt to access an artifact failed.

  - `"claude_artifact_commented"`

    Comment activity on a published artifact: a comment was added, a thread's resolved state was changed, or a thread was deleted. The actor is the user who performed the action; the comment text itself is stored with the artifact and is not part of this record.

  - `"claude_artifact_comments_viewed"`

    An artifact's comments were viewed.

  - `"claude_artifact_connector_share_created"`

    A member turned on Live sharing for one of their connectors on an artifact. The calls they approved run with their access when other people view the artifact, as the organization's sharing settings allow. Results can be saved in the artifact.

  - `"claude_artifact_connector_share_revoked"`

    A member's share of a connector (MCP server) on an artifact was revoked, so the artifact no longer runs that connector's calls with the member's access; the actor is whoever revoked it, or the system when the sharing member was found to have view access only. A share can also stop working, for a time or for good, with no such record: for example when the artifact is deleted (see claude_published_artifact_deleted), when the member removes the connector or their account is removed, when the sharing member has not opened the artifact for a long time, when the sharing member no longer has direct access to the artifact, or when an administrator turns Live sharing off.

  - `"claude_artifact_created"`

    An artifact was created.

  - `"claude_artifact_duplicated"`

    A user duplicated an artifact they could view into a new artifact that they own. The actor is the user who created the copy; the source artifact is not modified.

  - `"claude_artifact_exported"`

    A person exported a Claude Docs document from its page on claude.ai, saved a file from an artifact's page, or sent a Claude Docs, Sheets or Slides file to Google Drive, or Claude or an artifact's code exported a document through the Claude Docs connector; one export can record more than one activity, and some exports by an artifact's code are not recorded.

  - `"claude_artifact_external_sharing_permission_updated"`

    An organization admin allowed one artifact to be shared outside the organization by link while the organization-wide external sharing setting was off, or revoked that permission.

  - `"claude_artifact_folder_created"`

    A folder for artifacts was created, inside another folder or in none.

  - `"claude_artifact_folder_moved"`

    A folder for artifacts was moved into, out of or between other folders, by its owner or by someone else, whether or not a folder is shared; the artifacts and folders inside it moved with it and were not recorded as moves of their own.

  - `"claude_artifact_invite_accepted"`

    Someone outside the organization signed in with a verified account and accepted an invitation to an artifact, and can now open it; recorded in the artifact owner's organization. The person who accepted is identified by `invitee_user_id`.

  - `"claude_artifact_invite_created"`

    A member invited (or re-invited) an email address outside the organization to an artifact; recorded in the artifact owner's organization with the inviting member as the actor.

  - `"claude_artifact_invite_revoked"`

    A member withdrew an invitation to an artifact for someone outside the organization, removing any access that invitation had granted; recorded in the artifact owner's organization with that member as the actor.

  - `"claude_artifact_invite_role_updated"`

    A member changed the access level of an email invitation to an artifact for someone outside the organization, whether the invitation was still pending or had been accepted; recorded in the artifact owner's organization with that member as the actor.

  - `"claude_artifact_listing_lock_updated"`

    An organization admin locked an artifact as unlisted, so that its owner cannot list it again, or removed the lock. A lock does not change who can open the artifact.

  - `"claude_artifact_moved"`

    An artifact was moved into, out of or between folders, by its owner or by someone else, whether or not a folder is shared; an artifact that leaves its folder as part of another event, such as its own deletion or the erasure of an account, might not be recorded as a move.

  - `"claude_artifact_organization_pin_updated"`

    An artifact was pinned so that members see it first among the organization's shared artifacts, or the pin was removed. Pinning does not change who can open the artifact.

  - `"claude_artifact_partner_send_requested"`

    A member used "Send to" on an artifact to ask Claude to make a copy in a partner application, whether or not Claude made it; the member's Claude app reports these requests, and some may not be recorded.

  - `"claude_artifact_published"`

    A new version of an artifact was published — for an artifact created in a chat this is the action that made it publicly viewable; for an artifact created outside a chat it is recorded when the artifact is saved, including saves of private artifacts and, for some artifacts, edits to stored content that make no new version, except that such edits, and automatic saves made while a person keeps editing, may be recorded periodically for that person rather than once per save; changes to who can access the artifact are recorded separately as claude_artifact_sharing_updated.

  - `"claude_artifact_sent_to_partner"`

    A member sent an export of an artifact to a partner application ("Send to …" on the artifact; a partner is a third-party application listed in Claude's connector directory): a file exported from the artifact was made available over a temporary link for the chosen partner to fetch. One activity is recorded per send, in the artifact owner's organization with the sending member as actor, whether or not the partner then retrieved the file; the partner's own import of the file is not part of this record. The file's name and contents are not recorded.

  - `"claude_artifact_sharing_updated"`

    An artifact's sharing settings were updated.

  - `"claude_artifact_type_default_updated"`

    An organization's default artifact for an artifact type (for example, its default design system) was set or cleared. Neither artifact named is itself modified.

  - `"claude_artifact_type_pin_updated"`

    An artifact was pinned or unpinned for an artifact type (for example, a design system was pinned so every member sees it in their picker). Neither artifact named is itself modified, and pinning does not change who can open it.

  - `"claude_artifact_viewed"`

    An artifact was viewed.

  - `"claude_chat_access_failed"`

    A user was denied access to a Claude.ai chat conversation.

  - `"claude_chat_created"`

    User created a chat.

  - `"claude_chat_deleted"`

    A Claude.ai chat conversation was deleted.

  - `"claude_chat_deletion_failed"`

    A request to delete a Claude.ai chat conversation failed.

  - `"claude_chat_settings_updated"`

    User updated the settings for a conversation.

  - `"claude_chat_snapshot_created"`

    User created/shared a chat snapshot.

  - `"claude_chat_snapshot_deleted"`

    User deleted/unshared a chat snapshot.

  - `"claude_chat_snapshot_viewed"`

    User viewed a chat snapshot (authenticated or public/unauthenticated).

  - `"claude_chat_sync_source_created"`

    A sync source was connected for syncing external content into Claude chats.

  - `"claude_chat_sync_source_deleted"`

    A sync source was disconnected from Claude chats.

  - `"claude_chat_sync_source_updated"`

    A Claude chat sync source's configuration was updated.

  - `"claude_chat_tags_updated"`

    The tags on a chat were changed: a value was set or changed for some tag keys, or removed for others.

  - `"claude_chat_updated"`

    A chat's metadata, such as its name or model, was updated.

  - `"claude_chat_viewed"`

    A user viewed a Claude.ai chat conversation.

  - `"claude_code_approvals_org_policy_updated"`

    An admin changed the organization policy setting of Claude Approvals for one GitHub organization: whether its policy applies, or which repository holds it.

  - `"claude_code_approvals_org_settings_updated"`

    Claude Approvals was set to on or off for the whole Claude organization. When the actor is a person, that person set it in the organization's settings. With a `system_actor`, a policy file in one of the organization's repositories turned it on. With an `anthropic_actor`, Anthropic staff turned it off. These last two happen only where the organization had no saved value.

  - `"claude_code_credential_revoked"`

    A Claude Code credential (runner pool key, agent proxy key, runner token, or session token) was revoked. The credential itself is never recorded.

  - `"claude_code_review_config_updated"`

    Claude Code Review configuration was enabled/disabled for an org.

  - `"claude_code_review_promo_enrolled"`

    An organization admin enrolled the organization in a Claude Code Review promotion, for example by claiming promotional credits.

  - `"claude_code_review_repository_added"`

    A repository was added to org-level Claude Code Review configuration.

  - `"claude_code_review_repository_removed"`

    A repository was removed from org-level Claude Code Review configuration.

  - `"claude_code_review_repository_updated"`

    A Claude Code Review repository configuration was updated.

  - `"claude_code_runner_deleted"`

    A self-hosted runner was forcibly removed from its pool. Sessions assigned to the runner were returned to the pool queue, unless a session had already been requeued repeatedly, in which case it was marked stuck instead of being requeued again.

  - `"claude_code_runner_pool_created"`

    A self-hosted runner pool for Claude Code was created.

  - `"claude_code_runner_pool_deleted"`

    A self-hosted runner pool was deleted.

  - `"claude_code_runner_pool_proxy_key_minted"`

    An administrator minted an agent proxy key for a self-hosted runner pool: a key a customer-run agent proxy trades for short-lived proxy tokens. It cannot register runners. The key itself is never recorded.

  - `"claude_code_runner_pool_secret_minted"`

    A registration key for a self-hosted runner pool was minted. Runners present this key to join the pool. The key itself is never recorded.

  - `"claude_code_runner_pool_session_queue_updated"`

    An admin changed a session's position in its self-hosted runner pool's queue: requeued it onto a different runner, dismissed it from the queue, or re-admitted it for another runner provisioning attempt.

  - `"claude_code_runner_pool_updated"`

    A self-hosted runner pool's settings were updated.

  - `"claude_code_security_center_config_updated"`

    Claude Code Security Center scanning was enabled/disabled for an org.

  - `"claude_code_security_scan_cancelled"`

    In-flight Claude Code Security scans were cancelled for a project.

  - `"claude_code_security_scan_created"`

    A Claude Code Security scan was started.

  - `"claude_code_security_scan_project_member_updated"`

    A person's access to a Claude Code Security scan project was granted, changed, or revoked.

  - `"claude_code_security_scan_project_updated"`

    A Claude Code Security scan project was archived, unarchived, created, or migrated to a new product experience, or a user paused the project's scheduled scanning, unpaused it, lifted a billing pause on it, or changed the project's settings.

  - `"claude_code_security_scan_project_visibility_updated"`

    A Claude Code Security scan project was shared with the organization or made private.

  - `"claude_code_security_scan_run_updated"`

    A single Claude Code Security scan run was archived, unarchived, or resumed after a billing pause.

  - `"claude_code_security_scan_schedule_deleted"`

    A recurring scan schedule was deleted for a Claude Code Security project.

  - `"claude_code_security_scan_schedule_updated"`

    A recurring scan schedule was set or replaced for a Claude Code Security project.

  - `"claude_code_security_vulnerability_deleted"`

    A Claude Code Security vulnerability finding was permanently deleted.

  - `"claude_code_security_vulnerability_fix_session_created"`

    A Claude Code remediation session was created for a Claude Code Security vulnerability finding.

  - `"claude_code_security_vulnerability_updated"`

    A Claude Code Security vulnerability finding was dismissed, restored, marked fixed, or reopened.

  - `"claude_code_security_webhook_created"`

    A Claude Code Security outbound webhook was created.

  - `"claude_code_security_webhook_deleted"`

    A Claude Code Security outbound webhook was deleted.

  - `"claude_code_security_webhook_secret_updated"`

    The HMAC signing secret for a Claude Code Security webhook was rotated.

  - `"claude_code_security_webhook_updated"`

    A Claude Code Security outbound webhook was updated.

  - `"claude_code_team_memory_acl_updated"`

    An RBAC group was added to or removed from the Claude Code team-memory ACL.

  - `"claude_code_team_memory_updated"`

    Claude Code team memory shared with the organization was updated.

  - `"claude_code_team_onboarding_guide_updated"`

    A Claude Code team onboarding guide was created, updated, or deleted.

  - `"claude_code_usage_data_deleted"`

    All of the organization's Claude Code usage data was deleted from its usage analytics.

  - `"claude_code_user_marketplaces_updated"`

    A user's Claude Code plugin marketplace selections were updated on Anthropic servers.

  - `"claude_code_user_memory_updated"`

    A user's synced private Claude Code memory was updated or deleted on Anthropic servers.

  - `"claude_code_user_plugins_updated"`

    A user's Claude Code plugin selections — which plugins are installed and enabled — were updated on Anthropic servers.

  - `"claude_code_user_settings_updated"`

    A user's synced Claude Code settings were updated or deleted on Anthropic servers.

  - `"claude_command_created"`

    Command was created.

  - `"claude_command_deleted"`

    Command was deleted.

  - `"claude_command_replaced"`

    Command was replaced.

  - `"claude_desktop_deployment_configuration_updated"`

    An administrator created or replaced the organization's Claude Desktop deployment configuration, which tells members' desktop apps which inference provider to use and which desktop policies apply; the event records the resulting provider, status and version, which endpoint settings changed and the host names they pointed at before and after, which settings that run or read something on members' machines changed, and which non-URL provider / project / account / client settings changed -- not the configuration content.

  - `"claude_directory_case_created"`

    A member of the organization opened a case in the Claude directory, such as a request for Verified status or an appeal of a directory decision.

  - `"claude_directory_case_replied"`

    A member of the organization replied to one of the organization's open cases in the Claude directory.

  - `"claude_directory_domain_added"`

    An organization added a domain name it intends to prove it controls; this is separate from the organization's email domains.

  - `"claude_directory_domain_checked"`

    A check was made of whether an organization controls a domain name it added; this is separate from the organization's email domains.

  - `"claude_directory_domain_removed"`

    An organization removed a domain name it had added; this is separate from the organization's email domains. Also recorded when an organization adds again a domain name that it did not prove in the time allowed: the name is removed and added anew, so a `claude_directory_domain_added` record for the same name is created just after this one.

  - `"claude_enterprise_upgrade_credit_updated"`

    An organization admin cancelled, or turned back on, the monthly usage credit the organization receives for upgrading from the Team plan to the Enterprise plan, together with the recurring monthly charge that accompanies it.

  - `"claude_file_access_failed"`

    A user was denied access to a file in Claude.ai.

  - `"claude_file_deleted"`

    A file was deleted.

  - `"claude_file_exported"`

    A file was exported from Claude to an external storage destination, or a person used a Claude app to download a file from the sandbox of a chat, their own or one shared with them. Downloading several files at once is one activity. A file downloaded by its file ID is recorded as `claude_file_viewed` instead.

  - `"claude_file_imported"`

    Claude downloaded a file, or part of one, from a connector.

  - `"claude_file_text_extracted"`

    Text was extracted from a file that a user added, and the file had a Microsoft Purview sensitivity label.

  - `"claude_file_uploaded"`

    A file was uploaded.

  - `"claude_file_viewed"`

    A user viewed a file in Claude.ai.

  - `"claude_gdrive_integration_created"`

    A Google Drive integration was enabled for the organization.

  - `"claude_gdrive_integration_deleted"`

    A Google Drive integration was disabled for the organization.

  - `"claude_gdrive_integration_updated"`

    A Google Drive integration's configuration was updated.

  - `"claude_github_integration_created"`

    A GitHub integration was enabled for the organization.

  - `"claude_github_integration_deleted"`

    A GitHub integration was disabled for the organization.

  - `"claude_github_integration_updated"`

    A GitHub integration's configuration was updated.

  - `"claude_insights_attribution_setting_updated"`

    An organization admin set the organization's setting that allows Smart Reports to be opened in the rendering that attributes findings to individual, identified members (off: no member can open that rendering). Every write is recorded, so the two values are equal when the setting was written with the value it already had.

  - `"claude_insights_report_archived"`

    A Smart Report was archived, hiding it from the organization's default report list, by an organization admin or by the delegate who ran it (a member the organization allowed to run reports on a limited scope).

  - `"claude_insights_report_attribution_viewed"`

    A Smart Report was viewed or downloaded with its usage findings attributed to individual, identified members of the organization (rather than in the default rendering, which identifies no member), one session it lists was inspected from that attributed rendering, or an organization admin was shown which members one of its recommendations suggests.

  - `"claude_insights_report_deleted"`

    An archived Smart Report was permanently deleted, by an organization admin or by the delegate who ran it (a member the organization allowed to run reports on a limited scope): its document was removed; purge_confirmed says whether it was also removed from the organization's report list.

  - `"claude_insights_report_feedback_submitted"`

    Feedback was submitted on a Smart Report by an organization admin, by the delegate who ran it (a member the organization allowed to run reports on a limited scope), or by a member it was shared with. The event records which report was rated, not the ratings themselves or the member's written comment.

  - `"claude_insights_report_renamed"`

    A Smart Report was renamed, by an organization admin or by the delegate who ran it (a member the organization allowed to run reports on a limited scope).

  - `"claude_insights_report_sharing_updated"`

    An organization admin, or the delegate who ran the report (a member the organization allowed to run reports on a limited scope), changed who a Smart Report is shared with: the organization members who may open the report by link, and whether they may open the rendering that attributes findings to individual members.

  - `"claude_insights_report_template_created"`

    An organization admin saved a new Smart Reports template that reports can be started from.

  - `"claude_insights_report_template_deleted"`

    An organization admin permanently deleted one of the organization's Smart Reports templates; reports already started from it are kept.

  - `"claude_insights_report_template_updated"`

    An organization admin saved changes to one of the organization's Smart Reports templates.

  - `"claude_insights_report_triggered"`

    A Smart Report was triggered by an organization admin, or by a delegate: a member the organization allowed to run reports on a limited scope. A Smart Report is an aggregate analysis of the organization's usage over a date range, optionally scoped to one or more directory groups, to a directory attribute's values, or to product surfaces.

  - `"claude_insights_report_unarchived"`

    An archived Smart Report was restored to the organization's default report list, by an organization admin or by the delegate who ran it (a member the organization allowed to run reports on a limited scope).

  - `"claude_insights_report_viewed"`

    A Smart Report was viewed or downloaded in its default rendering, which identifies no member of the organization (viewing or downloading the rendering that attributes findings to individual members is recorded as a separate activity).

  - `"claude_insights_resource_access_updated"`

    Which directory groups, or which values of one directory attribute, a member may run Smart Reports on (the member's delegated scope) changed: an organization admin set or revoked it, or Smart Reports itself (a system actor) revoked it when the member left the organization.

  - `"claude_organization_settings_updated"`

    Organization settings were updated.

  - `"claude_plugin_archive_accessed"`

    A version archive of a member-owned plugin, containing that member's own files, was downloaded.

  - `"claude_plugin_created"`

    Plugin was created.

  - `"claude_plugin_deleted"`

    Plugin was deleted.

  - `"claude_plugin_disabled"`

    User disabled a plugin for their account.

  - `"claude_plugin_downloaded"`

    The archive of the plugin version a member was served was downloaded to install or update the plugin in one of the member's Claude apps (Claude in the browser, the Claude desktop app, Claude Code, or a cloud session). Recorded when the member explicitly installs, updates or downloads the plugin (user_action), and when a fetch creates the member's install record for the plugin — its first delivery to them, whether a background sync of a plugin distributed to them or their own first install, which then carries both records (first_delivery). A plugin the member enabled in Claude is on the feed as claude_plugin_enabled and its later delivery by a client's background sync is not recorded again; nor are re-syncs, or fetches that only display the plugin's files in the browser.

  - `"claude_plugin_enabled"`

    User enabled a plugin for their account.

  - `"claude_plugin_listed_web_request_sites_accepted"`

    The new sites in a plugin version were accepted for the organization by an admin, so Claude can reach them.

  - `"claude_plugin_replaced"`

    Plugin was replaced.

  - `"claude_plugin_security_scan_completed"`

    A security scan of a plugin completed and produced a verdict.

  - `"claude_plugin_security_scan_override_updated"`

    An administrator allowed a plugin version despite its security scan's verdict, or that allowance was revoked.

  - `"claude_plugin_served_version_updated"`

    A plugin's served version was updated: an administrator or the owner chose a version, a saved or synchronized version became the served version, or an accepted library submission was published into the plugin.

  - `"claude_plugin_updated"`

    Plugin was updated.

  - `"claude_plugin_version_created"`

    A new version of a plugin was created.

  - `"claude_project_archived"`

    A Claude project was archived.

  - `"claude_project_created"`

    A Claude project was created.

  - `"claude_project_deleted"`

    A Claude project was deleted.

  - `"claude_project_document_access_failed"`

    An attempt to access a document in a Claude project failed.

  - `"claude_project_document_bulk_deletion_audit_truncated"`

    A bulk request to delete documents from a Claude project failed with more documents requested than were individually recorded in the audit log.

  - `"claude_project_document_deleted"`

    A document was deleted from a Claude project.

  - `"claude_project_document_deletion_failed"`

    A request to delete a document from a Claude project failed.

  - `"claude_project_document_updated"`

    The content of a document in a Claude project was replaced in place.

  - `"claude_project_document_uploaded"`

    A document was uploaded to a Claude project.

  - `"claude_project_document_viewed"`

    A document in a Claude project was viewed.

  - `"claude_project_file_access_failed"`

    An attempt to access a file in a Claude project failed.

  - `"claude_project_file_bulk_deletion_audit_truncated"`

    A bulk request to delete files from a Claude project failed with more files requested than were individually recorded in the audit log.

  - `"claude_project_file_deleted"`

    A file was deleted from a Claude project.

  - `"claude_project_file_deletion_failed"`

    A request to delete a file from a Claude project failed.

  - `"claude_project_file_uploaded"`

    A file was uploaded to a Claude project.

  - `"claude_project_reported"`

    A Claude project was reported.

  - `"claude_project_sharing_updated"`

    A Claude project's sharing settings were updated.

  - `"claude_project_sync_source_created"`

    A sync source was connected to a Claude project's knowledge base.

  - `"claude_project_sync_source_deleted"`

    A sync source was disconnected from a Claude project's knowledge base.

  - `"claude_project_sync_source_updated"`

    A Claude project sync source's configuration was updated.

  - `"claude_project_tag_key_created"`

    A tag key for Claude projects, such as a cost code, was created.

  - `"claude_project_tag_key_updated"`

    A tag key for Claude projects was archived or made active again, its setting for asking for a value on new projects or for allowing or requiring the key on chats and sessions was changed, or it was switched between accepting any value and accepting only values from its list.

  - `"claude_project_tag_key_values_updated"`

    Values were added to, put back on or archived from the list of values a tag key for Claude projects accepts.

  - `"claude_project_tags_updated"`

    The tags on a Claude project were changed: a value was set or changed for some tag keys, or removed for others.

  - `"claude_project_viewed"`

    A Claude project was viewed.

  - `"claude_published_artifact_deleted"`

    A published artifact was deleted or unpublished — by its creator, by an organization admin, through the Compliance API, or by Anthropic (for example, when it was removed for a policy violation); one artifact can have more than one of these activities, such as when its deletion is retried.

  - `"claude_published_artifact_restored"`

    A published artifact that Anthropic had unpublished was made available again by Anthropic, reversing any `claude_published_artifact_deleted` activity recorded for it.

  - `"claude_pubsec_identity_configured"`

    SAML IdP configuration updated for a public sector organization.

  - `"claude_security_access_token_created"`

    A user created a personal access token for the Claude Security API.

  - `"claude_security_access_token_revoked"`

    A user revoked one of their personal access tokens for the Claude Security API. Some revocations are not recorded, such as those made outside Claude Security.

  - `"claude_security_finding_deleted"`

    A Claude Security finding was permanently deleted by a user.

  - `"claude_security_finding_updated"`

    A Claude Security finding was resolved or reopened by a user, or by an automated Claude Security process (a system actor whose service field names the process).

  - `"claude_security_knowledge_document_created"`

    A knowledge document was created in a Claude Security scan project.

  - `"claude_security_knowledge_document_deleted"`

    A knowledge document was deleted from a Claude Security scan project.

  - `"claude_security_knowledge_document_updated"`

    A Claude Security scan project's knowledge document, such as its threat model, was changed.

  - `"claude_security_knowledge_document_version_restored"`

    An earlier version of a Claude Security scan project's knowledge document, such as its threat model, was written back as the document's newest version.

  - `"claude_security_scan_project_asset_added"`

    A repository was added to a Claude Security scan project.

  - `"claude_security_scan_project_asset_removed"`

    A repository was removed from a Claude Security scan project.

  - `"claude_security_scan_project_asset_updated"`

    A repository's scan settings, such as its branch or directories, were changed in a Claude Security scan project.

  - `"claude_security_scan_project_ownership_transferred"`

    Ownership of a Claude Security scan project was transferred to a member of the organization.

  - `"claude_skill_auto_disabled"`

    A skill that had been turned on for a member automatically was turned off for them automatically, not by the member; reason says why.

  - `"claude_skill_auto_enabled"`

    A skill was turned on for a member automatically, not by the member; trigger gives the cause, such as another member sharing an eligible skill with them.

  - `"claude_skill_created"`

    Skill was created.

    For a skill that works as a plugin, claude_plugin_created is recorded
    instead.

  - `"claude_skill_deleted"`

    Skill was deleted.

    For a skill that works as a plugin, claude_plugin_deleted is recorded
    instead.

  - `"claude_skill_disabled"`

    User disabled a skill for their account.

    For a skill that works as a plugin, claude_plugin_disabled is recorded
    instead.

  - `"claude_skill_downloaded"`

    A member explicitly downloaded a skill's files to their device: the Download action in Claude, a single file saved from the skill viewer, or an install they asked one of their Claude apps for. Background syncs to the Claude apps, viewing a skill in the app and services reading a skill on the member's behalf are not recorded.

  - `"claude_skill_enabled"`

    User enabled a skill for their account.

    For a skill that works as a plugin, claude_plugin_enabled is recorded
    instead.

  - `"claude_skill_replaced"`

    Skill was replaced.

    For a skill that works as a plugin, claude_plugin_version_created is
    recorded instead.

  - `"claude_skill_security_scan_completed"`

    A security scan of a skill completed and produced a verdict.

    For a skill that works as a plugin, claude_plugin_security_scan_completed
    is recorded instead.

  - `"claude_skill_security_scan_override_updated"`

    An administrator allowed a skill version despite its security scan's verdict, or that allowance was revoked.

    For a skill that works as a plugin,
    claude_plugin_security_scan_override_updated is recorded instead.

  - `"claude_skill_served_version_updated"`

    A skill's served version, the version that members get, was updated: an administrator or the owner chose a version, a saved version became the served version, or an accepted library submission was published into the skill. A new version that is served as soon as it is saved may appear only as claude_skill_version_created.

    For a skill that works as a plugin, claude_plugin_served_version_updated is
    recorded instead.

  - `"claude_skill_version_created"`

    A new version of a skill was created.

    For a skill that works as a plugin, claude_plugin_version_created is
    recorded instead.

  - `"claude_survey_closed"`

    An organization admin closed an in-app survey before its end date, ending the collection of responses; a survey that reaches its end date records no event.

  - `"claude_survey_created"`

    An organization admin launched an in-app survey to its chosen audience, opening it immediately or at a scheduled start time.

  - `"claude_survey_deleted"`

    An organization admin permanently deleted a closed in-app survey together with every response collected for it.

  - `"claude_survey_response_submitted"`

    A member submitted their response to an in-app survey run by their organization; the record omits the response content, and a retried submission can produce more than one record for the same response.

  - `"claude_survey_responses_exported"`

    An organization admin downloaded a survey's responses as a CSV file, one row per response with the member's email address (blank if it is no longer available, for example because they left the organization), the groups, department and cost center they were invited through, the product they answered in, the submission time, and their answers.

  - `"claude_user_role_updated"`

    A user's role within the organization was changed, or the user was added to or removed from the organization.

  - `"claude_user_seat_tier_updated"`

    An organization member's seat tier was changed. A null `previous_seat_tier` means the member previously had no seat assigned; a null `current_seat_tier` means the seat was removed.

  - `"claude_user_settings_updated"`

    User updated their personal settings. Only changes to `account_advisor_memory_enabled`, `analysis_tool_enabled`, `artifacts_enabled`, `claude_code_pr_steward_enabled`, `claude_code_pr_steward_instructions`, `claude_code_workflows_enabled`, `cli_op_permissions_enabled`, `conversation_preferences`, `cowork_global_instructions`, `enabled_saffron` (memory, when saved for one organization), `google_calendar_integration_enabled`, `mcp_tools_enabled`, `past_chat_search_enabled` (when saved for one organization) and `web_search_enabled` are recorded; older events may also list other settings. The `previous_value` and `current_value` of `mcp_tools_enabled` can be null or absent, and are always null when `organization_id` is null.

  - `"cli_plugin_exec_policy_updated"`

    Admin set or cleared the per-op permission ceiling for a plugin CLI.

  - `"compliance_api_accessed"`

    Logging event auto-generated for each compliance API request.

  - `"compliance_review_case_responded"`

    A customer's response closed a review case through the Compliance API.

  - `"cowork_session_updated"`

    A Cowork session was updated.

  - `"design_project_artifact_published"`

    A Claude Design project's content was published as a claude.ai artifact, making a snapshot of one of its files viewable outside the project's sharing settings.

  - `"design_project_created"`

    A Claude Design project was created.

  - `"design_project_deleted"`

    A Claude Design project was deleted.

  - `"design_project_member_added"`

    A member was granted access to a Claude Design project.

  - `"design_project_member_removed"`

    A member's access to a Claude Design project was revoked.

  - `"design_project_member_role_updated"`

    A Claude Design project member's role was changed.

  - `"design_project_published"`

    A Claude Design template or design system was published, making it discoverable by everyone in its organization.

  - `"design_project_sharing_updated"`

    A Claude Design project's link-sharing settings were changed — who the project's link works for, and what people opening it through the link may do. Access granted to individual members is reported separately (see design_project_member_added).

  - `"design_project_statement_accepted"`

    A member at a HIPAA organization chose to move Claude Design projects to claude.ai artifacts after being shown a statement about the move.

  - `"design_project_unpublished"`

    A Claude Design template or design system was unpublished, removing it from its organization's shared gallery.

  - `"design_project_updated"`

    A Claude Design project's metadata was updated.

  - `"design_project_version_restored"`

    A Claude Design project's working tree was rolled back to a previously saved version, replacing its current files with that version's files.

  - `"design_project_viewed"`

    A Claude Design project's content was read. The surface field records which kind of read — a project open, a full-content read, a single-file read, a saved-version read, or an export request. The actor is the reader.

    This activity type is retired: project content reads are no longer
    recorded. Events of this type may still appear in feeds for reads that
    occurred while it was active.

  - `"design_systems_migration_started"`

    A member started a migration run that publishes Claude Design projects, of the types listed in project_types, as claude.ai artifacts.

  - `"design_systems_migration_stop_requested"`

    A member asked to stop a migration of Claude Design projects to claude.ai artifacts before it ended: from then on the migration starts publishing no further projects and does not interrupt any it is already publishing. Only an accepted request is recorded, and at most one for each migration.

  - `"desktop_extension_allowlisted"`

    A desktop extension was added to an org's allowlist.

  - `"desktop_extension_blocklisted"`

    A desktop extension was added to the global blocklist.

  - `"desktop_extension_deleted"`

    A desktop extension was deleted, either globally by an admin or org-scoped by an org owner.

  - `"desktop_extension_removed_from_allowlist"`

    A desktop extension was removed from an org's allowlist.

  - `"desktop_extension_unblocked"`

    A desktop extension was removed from the global blocklist.

  - `"desktop_extension_uploaded"`

    A desktop extension was uploaded, either globally by an admin or org-scoped by an org owner.

  - `"desktop_extension_version_uploaded"`

    A new version of an existing org-owned desktop extension was uploaded.

  - `"domain_claim_cancelled"`

    A pending domain claim was cancelled before it took effect, so the personal accounts on the claimed domains will no longer be migrated or deactivated at its deadline.

  - `"domain_claim_deadline_updated"`

    The migration deadline of a pending domain claim was moved to a later or an earlier date by Anthropic staff or an automated process.

  - `"domain_claim_initiated"`

    Domain capture claim initiated over personal accounts on verified domains.

  - `"end_user_invite_requested"`

    Non-admin member submitted an invite request for a new org member.

  - `"environment_archived"`

    An environment was archived.

  - `"environment_created"`

    An environment was created.

  - `"environment_deleted"`

    An environment was deleted.

  - `"environment_token_minted"`

    An environment access token, which the Claude Console calls an environment key, was generated.

  - `"environment_token_revoked"`

    An environment access token, which the Claude Console calls an environment key, was revoked.

  - `"environment_updated"`

    An environment was updated.

  - `"extra_usage_billing_enabled"`

    Usage credit billing was enabled for an organization.

  - `"extra_usage_credit_granted"`

    A promotional usage credit grant was claimed.

  - `"extra_usage_spend_limit_created"`

    Usage credit spend limit was created.

  - `"extra_usage_spend_limit_deleted"`

    Usage credit spend limit was deleted.

  - `"extra_usage_spend_limit_increase_request_approved"`

    A usage credit spend limit increase request was approved.

  - `"extra_usage_spend_limit_increase_request_denied"`

    A usage credit spend limit increase request was denied.

  - `"extra_usage_spend_limit_updated"`

    Usage credit spend limit was updated.

  - `"ghe_configuration_created"`

    Admin created a GHE configuration.

  - `"ghe_configuration_deleted"`

    Admin deleted a GHE configuration.

  - `"ghe_configuration_updated"`

    Admin updated a GHE configuration. Previous/new field pairs are recorded only for settings that changed in the update; secret credentials are never recorded, only whether they were replaced.

  - `"ghe_user_connected"`

    User connected to a GHE instance.

  - `"ghe_user_disconnected"`

    User disconnected from a GHE instance.

  - `"ghe_webhook_signature_invalid"`

    Webhook signature validation failed.

  - `"github_app_installation_linked"`

    An installation of the Claude GitHub App or the Claude Approvals GitHub App (a GitHub organization or user account where the App is installed) was linked to the organization, letting the organization's Claude Code features act on that GitHub account's repositories through it.

  - `"github_app_installation_unlinked"`

    An installation of the Claude GitHub App or the Claude Approvals GitHub App was unlinked from the organization, so the organization's Claude Code features can no longer act on that GitHub account's repositories through it.

  - `"github_app_link_allowlist_updated"`

    The organization's allowlist of GitHub accounts for the Claude GitHub App was turned on or off, or the accounts on it were changed.

  - `"github_token_import"`

    A user attempted to import a personal GitHub access token for use with Claude Code. The `result` field indicates the outcome of the import (imported, rejected, or failed).

  - `"gitlab_configuration_created"`

    An organization admin created a self-managed GitLab configuration for syncing plugin marketplaces.

  - `"gitlab_configuration_deleted"`

    An organization admin deleted a self-managed GitLab configuration.

  - `"gitlab_configuration_updated"`

    An organization admin updated a self-managed GitLab configuration. Previous/new field pairs are recorded only for settings that changed in the update; secret credentials are never recorded, only whether they were replaced.

  - `"group_created"`

    A group was created (RBAC admin or SCIM provisioning).

  - `"group_deleted"`

    A group was deleted (RBAC admin or SCIM provisioning).

  - `"group_list_viewed"`

    Admin viewed the list of RBAC groups.

  - `"group_member_added"`

    One or more members were added to a group.

  - `"group_member_addition_failed"`

    A request to add members to a group failed. Some of the requested members may have been added before the failure.

  - `"group_member_list_viewed"`

    Admin viewed the members of an RBAC group.

  - `"group_member_removal_failed"`

    A request to remove members from a group failed. Some of the requested members may have been removed before the failure.

  - `"group_member_removed"`

    One or more members were removed from a group.

  - `"group_project_shares_revoked"`

    An RBAC group's project shares in one organization were revoked in bulk.

  - `"group_skill_shares_revoked"`

    An RBAC group's skill shares in one organization were revoked in bulk.

  - `"group_updated"`

    A group was updated (RBAC admin or SCIM provisioning).

  - `"group_viewed"`

    A group was viewed.

  - `"group_visibility_updated"`

    An RBAC group's visibility policy was updated.

  - `"inference_hooks_circuit_breaker_tripped"`

    The organization's Inference hooks circuit breaker tripped automatically: calls to the organization's Inference hooks endpoint crossed a failure threshold, and inspection was suspended to protect live traffic. While tripped, requests are handled according to the organization's failure handling setting — allowed through uninspected (fail open) or rejected (fail closed) — and no per-request Inference hooks activities are recorded. Inspection turns back on by itself once the organization's Inference hooks endpoint returns a valid allow or deny answer to Anthropic's test request again, at least 3 minutes after the trip. An administrator can also end the tripped state by re-enabling Inference hooks inspection. If an administrator saves the Inference hooks settings after the trip (even without changing anything) or generates a new signing secret, inspection no longer turns back on by itself and stays off until an administrator re-enables it.

  - `"inference_hooks_config_deleted"`

    Inference hooks configuration was removed for the organization.

  - `"inference_hooks_config_updated"`

    Inference hooks configuration was created or updated for the organization.

  - `"inference_hooks_request_denied"`

    Inference hooks inspection denied a request. The request was blocked.

  - `"inference_hooks_request_failed_open"`

    A request proceeded without Inference hooks inspection because a verdict could not be obtained and the organization's Inference hooks configuration is set to fail open.

  - `"inference_hooks_signing_secret_generated"`

    A request signing secret was generated for the organization's Inference hooks configuration.

  - `"integration_user_connected"`

    User connected to an integration.

  - `"integration_user_disconnected"`

    User disconnected from an integration.

  - `"invoice_collection_method_updated"`

    Invoice collection method was changed.

  - `"lti_launch_initiated"`

    LTI launch was initiated.

  - `"lti_launch_success"`

    LTI launch completed successfully.

  - `"lti_platform_created"`

    Anthropic staff created an LTI platform integration on behalf of an org.

  - `"lti_platform_updated"`

    Anthropic staff updated an LTI platform integration on behalf of an org.

  - `"magic_link_login_failed"`

    A magic link sign-in attempt failed.

  - `"magic_link_login_initiated"`

    A user requested a magic link sign-in email.

  - `"magic_link_login_succeeded"`

    A user successfully signed in with a magic link email.

  - `"managed_organization_setup_completed"`

    Managed (AWS Marketplace) organization setup was completed.

  - `"marketplace_created"`

    Admin created an organization marketplace.

  - `"marketplace_deleted"`

    Admin deleted an organization marketplace.

  - `"marketplace_manager_role_assigned"`

    Admin allowed an RBAC custom role to manage an organization plugin marketplace.

  - `"marketplace_manager_role_unassigned"`

    Admin stopped an RBAC custom role from managing an organization plugin marketplace.

  - `"marketplace_updated"`

    Admin updated an organization marketplace.

  - `"marketplace_webhook_deleted"`

    Admin removed the GitHub push webhook for a marketplace.

  - `"marketplace_webhook_provisioned"`

    Admin provisioned a GitHub push webhook for a marketplace.

  - `"mcp_directory_server_created"`

    The organization created a draft MCP directory listing.

  - `"mcp_directory_server_deleted"`

    The organization deleted its MCP directory listing.

  - `"mcp_directory_server_published"`

    The organization published its approved MCP directory listing.

  - `"mcp_directory_server_updated"`

    The organization changed its MCP directory listing.

  - `"mcp_server_created"`

    An MCP server was added to the organization.

  - `"mcp_server_deleted"`

    An MCP server was removed from the organization.

  - `"mcp_server_managed_auth_issuer_registered"`

    An administrator asked an MCP server's authorization server to trust an identity issuer for the organization's enterprise managed authorization (auto-connect); the event is recorded whether the server accepted the request, refused it or gave no clear answer. Most attempts that ended before Claude tried to send the request, for example because the administrator declined at the authorization server's sign-in page, are not recorded, and rarely an attempt that got further may also go unrecorded.

  - `"mcp_server_managed_auth_token_exchanged"`

    A user attempted to obtain an access token for an MCP server via enterprise managed authorization (auto-connect). This event reports the outcomes of attempted token exchanges. Repeated failures with the same cause may be reported once until the cause changes, and requests refused before a token exchange is attempted are not reported, except the "connector_scope_not_granted" and "identity_assertion_refused" failures described under error_type.

  - `"mcp_server_managed_auth_updated"`

    An MCP server's enterprise managed authorization (auto-connect) settings were set, changed, or cleared, including when they were supplied while the server was being added or edited. Fields without a "previous_" prefix describe the settings after the change and are null when the server has no managed authorization settings afterwards; "previous_" fields describe the settings before the change and are null when the server had none before (always the case for a newly added server).

  - `"mcp_server_updated"`

    An MCP server's configuration was updated.

  - `"mcp_tool_policy_updated"`

    The permission restriction for an MCP tool was set or cleared.

  - `"meeting_assistant_access_failed"`

    A request to start or stop the Claude Meetings assistant was refused.

  - `"meeting_assistant_started"`

    The Claude Meetings assistant was started for a meeting on a member's behalf, to join as a separate participant and write its notes to a Claude project.

  - `"meeting_assistant_stopped"`

    The Claude Meetings assistant was stopped by a member or by the service.

  - `"meeting_assistant_updated"`

    The Claude Meetings assistant joined a meeting, did not join it or left it, was asked to pause or resume, or was told whether to treat an external guest as a colleague in the meeting.

  - `"meeting_notes_distributed"`

    The Claude Meetings assistant's notes of a meeting were distributed after the meeting, or could not be.

  - `"meeting_trusted_guest_added"`

    A member added an external guest to their list of trusted guests for meetings.

  - `"meeting_trusted_guest_removed"`

    A member removed an external guest from their list of trusted guests for meetings.

  - `"org_analytics_api_capability_updated"`

    Organization analytics_api capability was enabled or disabled.

  - `"org_ban_appeal_submitted"`

    A member asked Anthropic to review a ban on the organization.

  - `"org_bulk_delete_initiated"`

    Organization bulk deletion was initiated.

  - `"org_capability_grant_added"`

    A capability grant was added to a workspace, a role, or a cloud account linked in the Verification Portal.

  - `"org_capability_grant_removed"`

    A capability grant was removed from a workspace, a role, or a cloud account linked in the Verification Portal.

  - `"org_chat_cowork_unified_disabled"`

    The organization's setting for the unified Chat and Cowork experience was turned off.

  - `"org_chat_cowork_unified_enabled"`

    The organization's setting for the unified Chat and Cowork experience was turned on.

  - `"org_claude_code_data_sharing_disabled"`

    Organization Claude Code data sharing was disabled.

  - `"org_claude_code_data_sharing_enabled"`

    Organization Claude Code data sharing was enabled.

  - `"org_claude_code_desktop_disabled"`

    Organization Claude Code Desktop was disabled.

  - `"org_claude_code_desktop_enabled"`

    Organization Claude Code Desktop was enabled.

  - `"org_claude_code_managed_settings_assignment_deactivated"`

    A group with an assigned Claude Code managed-settings profile was deleted, so the profile no longer applies through that group.

  - `"org_claude_code_managed_settings_assignments_updated"`

    The organization's Claude Code group-based managed-settings assignment list was replaced: the ranked mapping of user groups to settings profiles, and the optional catch-all profile for users in no listed group.

  - `"org_claude_code_managed_settings_mode_updated"`

    The organization's Claude Code managed-settings serving mode was switched between the single organization-wide settings document and group-based profiles.

  - `"org_claude_code_managed_settings_profile_created"`

    A Claude Code managed-settings profile was created for the organization. Profile contents are referenced by identifier and version; the settings document itself is not part of the activity record.

  - `"org_claude_code_managed_settings_profile_deleted"`

    A Claude Code managed-settings profile was deleted.

  - `"org_claude_code_managed_settings_profile_updated"`

    A Claude Code managed-settings profile was updated (renamed, or its settings document replaced). Profile contents are referenced by identifier and version; the settings document itself is not part of the activity record.

  - `"org_claude_code_zero_data_retention_disabled"`

    A primary owner disabled zero data retention for Claude Code, so Claude Code content is retained according to the organization's data retention settings.

  - `"org_compliance_api_settings_updated"`

    Organization compliance API settings were updated.

  - `"org_connector_domain_guard_updated"`

    Enterprise admin changed whether connectors are restricted to verified domains.

  - `"org_cowork_act_without_asking_mode_disabled"`

    The "Act without asking" mode in Cowork was disabled for the organization, so members can no longer let Claude act without asking for approval.

  - `"org_cowork_act_without_asking_mode_enabled"`

    The "Act without asking" mode in Cowork was enabled for the organization, allowing members to let Claude act without asking for approval.

  - `"org_cowork_agent_disabled"`

    Organization Cowork Agent was disabled.

  - `"org_cowork_agent_enabled"`

    Organization Cowork Agent was enabled.

  - `"org_cowork_auto_mode_disabled"`

    The "Auto" permission mode in Cowork was disabled for the organization, so members can no longer let Claude approve its own actions after a safety check.

  - `"org_cowork_auto_mode_enabled"`

    The "Auto" permission mode in Cowork was enabled for the organization, allowing members to let Claude approve its own actions after a safety check.

  - `"org_cowork_browser_pane_disabled"`

    The in-app browser in Cowork was disabled for the organization, so Claude can no longer open or use websites in a browser pane during members' Cowork sessions.

  - `"org_cowork_browser_pane_enabled"`

    The in-app browser in Cowork was enabled for the organization, letting Claude open and use websites in a browser pane during members' Cowork sessions.

  - `"org_cowork_disabled"`

    Organization cowork was disabled.

  - `"org_cowork_enabled"`

    Organization cowork was enabled.

  - `"org_cowork_mcp_always_allow_disabled"`

    The "Always allow" option for connector tools in Cowork was disabled for the organization, so each use of a connector tool that can make changes requires approval. Read-only connector tools are not affected by this setting.

  - `"org_cowork_mcp_always_allow_enabled"`

    The "Always allow" option for connector tools in Cowork was enabled for the organization, letting members approve a connector tool that can make changes once and allow its later uses automatically. Read-only connector tools are not affected by this setting.

  - `"org_cowork_otlp_settings_updated"`

    The organization's Cowork OpenTelemetry monitoring export settings were updated.

  - `"org_cowork_remote_disabled"`

    Running Cowork in the cloud was disabled for the organization, so members can no longer run Cowork sessions in Anthropic-hosted remote environments.

  - `"org_cowork_remote_enabled"`

    Running Cowork in the cloud was enabled for the organization, allowing members to run Cowork sessions in Anthropic-hosted remote environments.

  - `"org_creation_blocked"`

    Organization creation was blocked.

  - `"org_data_export_accessed"`

    Organization data export file was accessed/downloaded via signed URL.

  - `"org_data_export_completed"`

    Organization data export was completed.

  - `"org_data_export_started"`

    Organization data export was started.

  - `"org_data_residency_updated"`

    The organization's inference data residency settings were updated.

  - `"org_deleted_via_bulk"`

    Organization was deleted via bulk operation.

  - `"org_deletion_requested"`

    Organization deletion was requested.

  - `"org_directory_resync_completed"`

    Organization directory resync completed successfully.

  - `"org_directory_resync_failed"`

    Organization directory resync failed.

  - `"org_directory_resync_started"`

    Organization directory resync was started asynchronously.

  - `"org_directory_sync_activated"`

    Organization directory sync was activated.

  - `"org_directory_sync_add_initiated"`

    Organization directory sync setup was initiated.

  - `"org_directory_sync_deleted"`

    Organization directory sync was deleted.

  - `"org_discoverability_disabled"`

    Admin disabled organization discoverability.

  - `"org_discoverability_enabled"`

    Admin enabled organization discoverability.

  - `"org_discoverability_settings_updated"`

    Admin updated organization discoverability settings.

  - `"org_domain_add_initiated"`

    Organization domain verification was initiated.

  - `"org_domain_removed"`

    Organization domain was removed.

  - `"org_domain_sso_enforcement_updated"`

    A verified domain's single sign-on requirement changed, per surface.

  - `"org_domain_sso_routing_updated"`

    A verified domain's single sign-on routing was saved or changed. Lists the identity provider connections the domain's users sign in through before and after; the two lists are the same when a save changed nothing.

  - `"org_domain_verified"`

    Organization domain was verified.

  - `"org_entra_tenant_linked"`

    A Microsoft Entra tenant was linked to the organization.

  - `"org_entra_tenant_unlinked"`

    A Microsoft Entra tenant was unlinked from the organization.

  - `"org_external_key_created"`

    A CMEK external key config was created.

  - `"org_external_key_deleted"`

    A CMEK external key config was deleted.

  - `"org_external_key_updated"`

    A CMEK external key config was updated.

  - `"org_external_key_validated"`

    A CMEK external key config was validated against the customer's KMS.

  - `"org_external_storage_activated"`

    An organization activated its External Storage after the storage passed verification.

  - `"org_external_storage_created"`

    An organization registered a storage bucket it owns as External Storage.

  - `"org_external_storage_deleted"`

    An organization deleted its External Storage.

  - `"org_external_storage_draining"`

    External Storage began draining: the workspace update or archive that detached it left no workspace using it. Once that detach takes effect, no new data goes to the storage's bucket; the data already in the bucket is kept until it expires.

  - `"org_external_storage_updated"`

    An organization updated its External Storage.

  - `"org_hipaa_artifacts_terms_accepted"`

    An owner of the organization accepted the terms for using artifacts with the HIPAA configuration enabled.

  - `"org_hipaa_claude_code_cowork_restrictions_deferred"`

    The HIPAA configuration for Claude Code (local mode) and Cowork (local mode) was left off for the organization when the configuration launched, and stays off until it is applied.

  - `"org_hipaa_claude_code_cowork_restrictions_enabled"`

    The HIPAA configuration was applied to Claude Code (local mode) and Cowork (local mode) for the organization.

  - `"org_hipaa_full_configuration_enabled"`

    The unified HIPAA configuration, which extends the HIPAA configuration to unified Claude, Claude Code cloud sessions and other cloud features, was enabled for the organization.

  - `"org_hipaa_self_serve_enabled"`

    A primary owner accepted the Business Associate Agreement and enabled the HIPAA configuration for the organization through the self-serve flow.

  - `"org_idp_connection_created"`

    An identity provider connection was added to the parent organization.

  - `"org_idp_connection_deleted"`

    An identity provider connection was removed from the parent organization, along with the settings that referenced it.

  - `"org_idp_connection_updated"`

    An identity provider connection's settings were changed.

  - `"org_invite_link_disabled"`

    Organization invite link was disabled.

  - `"org_invite_link_generated"`

    Organization invite link was generated.

  - `"org_invite_link_regenerated"`

    Organization invite link was regenerated (previous link invalidated).

  - `"org_invite_viewed"`

    An organization invite was viewed.

  - `"org_invites_listed"`

    Organization invites were listed.

  - `"org_ip_restriction_created"`

    Organization IP restriction was created.

  - `"org_ip_restriction_deleted"`

    Organization IP restriction was deleted.

  - `"org_ip_restriction_updated"`

    Organization IP restriction was updated.

  - `"org_join_proposal_decided"`

    Approve or reject decision on a parent-org join proposal.

  - `"org_join_request_approved"`

    Admin approved a join request.

  - `"org_join_request_created"`

    User requested to join an organization.

  - `"org_join_request_dismissed"`

    Admin dismissed a join request.

  - `"org_join_request_instant_approved"`

    Join request was instantly approved.

  - `"org_join_requests_bulk_dismissed"`

    Admin bulk-dismissed join requests.

  - `"org_library_submission_created"`

    A member submitted one of their own skills or plugins for publication into the organization library.

  - `"org_library_submission_resolved"`

    A member's submission of a skill or plugin to the organization library was accepted or denied, or an accepted one finished publishing.

  - `"org_library_submission_withdrawn"`

    A pending submission to the organization library was withdrawn before any reviewer decided on it.

  - `"org_magic_link_second_factor_toggled"`

    Organization magic link second factor was toggled.

  - `"org_member_avatar_removed"`

    An administrator removed another member's profile picture.

  - `"org_member_invites_disabled"`

    Admin disabled member invites for the organization.

  - `"org_member_invites_enabled"`

    Admin enabled member invites for the organization.

  - `"org_members_exported"`

    Organization members list was exported as CSV.

  - `"org_model_default_updated"`

    An organization or role default model setting was changed by an administrator.

  - `"org_model_low_agentic_mode_updated"`

    An administrator turned efficient mode for unified Chat and Cowork on or off for an organization or a role.

  - `"org_model_router_updated"`

    An administrator turned the model router for unified Chat and Cowork on or off for an organization or a role.

  - `"org_office_agents_otlp_settings_updated"`

    The organization's Office agents OpenTelemetry monitoring export settings were updated.

  - `"org_parent_join_proposal_created"`

    Organization parent join proposal was created.

  - `"org_parent_search_performed"`

    Organization parent search was performed.

  - `"org_product_data_deletion_requested"`

    Deletion of a product's data for all members of the organization was requested.

  - `"org_purview_sensitivity_label_updated"`

    A Microsoft Purview sensitivity label was added to or removed from the organization's list of blocked labels.

  - `"org_security_control_attestation_updated"`

    The organization's attestation for a security control was recorded, changed, renewed or cleared by an administrator, or was ended automatically.

  - `"org_sso_add_initiated"`

    Organization SSO setup was initiated.

  - `"org_sso_connection_activated"`

    Organization SSO connection was activated.

  - `"org_sso_connection_deactivated"`

    Organization SSO connection was deactivated.

  - `"org_sso_connection_deleted"`

    Organization SSO connection was deleted.

  - `"org_sso_group_role_mappings_updated"`

    Organization SSO group role mappings were updated.

  - `"org_sso_provisioning_mode_changed"`

    Organization SSO provisioning mode was changed.

  - `"org_sso_scim_welcome_email_toggled"`

    Organization SCIM-provisioned welcome email was toggled.

  - `"org_sso_seat_tier_assignment_toggled"`

    Organization SSO seat tier assignment was toggled.

  - `"org_sso_seat_tier_mappings_updated"`

    Organization SSO seat tier mappings were updated.

  - `"org_sso_toggled"`

    Organization SSO was toggled on or off.

  - `"org_sync_deleting_synchronized_files_started"`

    Organization started deleting synchronized files.

  - `"org_sync_synchronized_files_deleted"`

    Organization synchronized files were deleted.

  - `"org_taint_added"`

    A compliance marker (taint) was added to an organization, for example the marker that records its HIPAA configuration.

  - `"org_taint_removed"`

    A compliance marker (taint) was removed from an organization.

  - `"org_user_deleted"`

    User was removed from organization.

  - `"org_user_invite_accepted"`

    Organization user invite was accepted.

  - `"org_user_invite_deleted"`

    Organization user invite was deleted.

  - `"org_user_invite_re_sent"`

    Organization user invite was re-sent.

  - `"org_user_invite_rejected"`

    Organization user invite was rejected.

  - `"org_user_invite_sent"`

    Organization user invite was sent.

  - `"org_user_left"`

    User removed themselves from organization.

  - `"org_user_shares_retained"`

    A member left or was removed from the organization while projects, skills, plugins, or chats they had shared were still shared, and those shares were kept.

  - `"org_user_trusted_devices_revoked"`

    An organization admin revoked a member's trusted devices and signed the member out of all active sessions.

  - `"org_user_viewed"`

    An organization user was viewed.

  - `"org_users_listed"`

    Organization users were listed.

  - `"org_warning_appeal_submitted"`

    A member sent Anthropic a request to review a usage policy warning.

  - `"org_work_across_apps_disabled"`

    The organization's "Let Claude work across apps" setting was turned off.

  - `"org_work_across_apps_enabled"`

    The organization's "Let Claude work across apps" setting was turned on.

  - `"org_workspace_policy_updated"`

    An organization updated its Workspace Policy. Each member is included only when the organization is enabled for it.

  - `"organization_address_updated"`

    The organization's billing or shipping address was updated.

  - `"organization_icon_deleted"`

    Organization's custom icon deleted.

  - `"organization_icon_updated"`

    Organization's custom icon uploaded or replaced.

  - `"owned_projects_access_restored"`

    Access to owned projects was restored.

  - `"parent_organization_centralized_management_enrolled"`

    A parent organization was enrolled in centralized management.

  - `"parent_organization_centralized_management_organization_updated"`

    An organization's approval of its parent organization's Centralized Management setup changed, or its administrators were reminded to approve.

  - `"parent_organization_centralized_management_setup_updated"`

    The Centralized Management setup of a parent organization changed: it was started or abandoned, its proposed administrators changed, its remaining organizations were force approved, or it completed.

  - `"parent_organization_centralized_management_unenrolled"`

    A parent organization was unenrolled from centralized management.

  - `"parent_organization_child_attached"`

    An organization was attached to a parent organization.

  - `"parent_organization_child_detached"`

    An organization was detached from its parent organization.

  - `"parent_organization_member_removed"`

    A parent-organization admin role was removed from a user.

  - `"parent_organization_member_updated"`

    A parent-organization admin role was granted or changed for a user.

  - `"parent_organization_settings_updated"`

    Parent organization settings were updated.

  - `"payment_method_removed"`

    A saved payment method was removed from the organization.

  - `"payment_method_updated"`

    The organization's default payment method was updated.

  - `"pending_share_created"`

    A pending share of a project or skill was created for an email address that is not yet an organization member.

  - `"pending_share_revoked"`

    A pending share of a project or skill was revoked before the invitee joined the organization.

  - `"phone_code_sent"`

    User requested a phone verification code.

  - `"phone_code_verified"`

    User successfully verified their phone code.

  - `"platform_agent_archived"`

    An agent was archived on the API platform.

  - `"platform_agent_created"`

    An agent was created on the API platform.

  - `"platform_agent_deleted"`

    An agent was deleted from the API platform.

  - `"platform_agent_deployment_archived"`

    An agent deployment was archived on the API platform.

  - `"platform_agent_deployment_created"`

    An agent deployment was created on the API platform.

  - `"platform_agent_deployment_deleted"`

    An agent deployment was deleted from the API platform.

  - `"platform_agent_deployment_paused"`

    An agent deployment was paused on the API platform.

  - `"platform_agent_deployment_run_triggered"`

    An agent deployment was run on demand on the API platform.

  - `"platform_agent_deployment_unpaused"`

    An agent deployment was resumed on the API platform.

  - `"platform_agent_deployment_updated"`

    An agent deployment was updated on the API platform.

  - `"platform_agent_session_archived"`

    An agent session was archived on the API platform.

  - `"platform_agent_session_created"`

    An agent session was created on the API platform.

  - `"platform_agent_session_deleted"`

    An agent session was deleted from the API platform.

  - `"platform_agent_session_resource_added"`

    A resource was attached to an agent session.

  - `"platform_agent_session_resource_deleted"`

    A resource attached to an agent session was removed.

  - `"platform_agent_session_resource_updated"`

    A resource attached to an agent session was updated.

  - `"platform_agent_session_thread_archived"`

    A thread within an agent session was archived.

  - `"platform_agent_session_updated"`

    An agent session was updated on the API platform.

  - `"platform_agent_updated"`

    An agent was updated on the API platform.

  - `"platform_api_key_created"`

    An API key was created.

  - `"platform_api_key_updated"`

    An API key was updated.

  - `"platform_app_attest_authentication"`

    An attested mobile device attempted to exchange an Apple App Attest assertion for Anthropic API credentials.

  - `"platform_billing_upgraded_to_prepaid"`

    The organization's API billing was upgraded to the prepaid plan.

  - `"platform_clearance_workspace_grant_request_cleared"`

    A workspace's clearance grant request was removed.

  - `"platform_clearance_workspace_grant_request_set"`

    A workspace's clearance grant request was created or updated.

  - `"platform_clearance_workspace_program_request_cleared"`

    A workspace's clearance program assignment was removed.

  - `"platform_clearance_workspace_program_request_set"`

    A workspace's clearance program assignment was created or updated.

  - `"platform_cost_report_viewed"`

    The cost report was viewed.

  - `"platform_dream_archived"`

    A Dream (asynchronous memory-consolidation job) was archived.

  - `"platform_dream_cancelled"`

    A Dream (asynchronous memory-consolidation job) was cancelled before it completed.

  - `"platform_dream_created"`

    A Dream (asynchronous memory-consolidation job) was created.

  - `"platform_federated_authentication"`

    A federated workload identity attempted to exchange an OIDC token for Anthropic API credentials, or an OAuth app attempted to authenticate with a token from its identity provider.

  - `"platform_federation_issuer_archived"`

    An OIDC federation issuer was archived.

  - `"platform_federation_issuer_created"`

    An OIDC federation issuer was created, registering an external identity provider that federation rules can trust for workload authentication.

  - `"platform_federation_issuer_updated"`

    An OIDC federation issuer was updated.

  - `"platform_federation_rule_archived"`

    An OIDC federation rule was archived.

  - `"platform_federation_rule_created"`

    An OIDC federation rule was created, allowing tokens from a federation issuer to authenticate as a service account, a user or an OAuth app. Rules may additionally match on token claims or a condition expression, which are not included in this event.

  - `"platform_federation_rule_updated"`

    An OIDC federation rule was updated.

  - `"platform_federation_rule_workspace_added"`

    A federation rule was enabled for a workspace.

  - `"platform_federation_rule_workspace_removed"`

    A federation rule was disabled for a workspace.

  - `"platform_file_content_downloaded"`

    Activity logged when file content is downloaded via GET /v1/files/{file_id}/content.

  - `"platform_file_deleted"`

    Activity logged when a file is deleted via DELETE /v1/files/{file_id}.

  - `"platform_file_uploaded"`

    Activity logged when a file is uploaded via POST /v1/files.

  - `"platform_google_managed_project_data_controls_updated"`

    The Google-managed data controls of a Google Cloud project were updated.

  - `"platform_memory_created"`

    An agent memory document was created.

  - `"platform_memory_deleted"`

    An agent memory document was deleted.

  - `"platform_memory_store_archived"`

    An agent memory store was archived. Archived stores reject new memory writes and cannot be attached to new sessions; deletion and redaction remain permitted for privacy scrubbing.

  - `"platform_memory_store_created"`

    An agent memory store was created.

  - `"platform_memory_store_deleted"`

    An agent memory store was deleted. Memory content removal may complete asynchronously for very large stores.

  - `"platform_memory_store_updated"`

    An agent memory store's name, description, or metadata was updated.

  - `"platform_memory_updated"`

    An agent memory document's content or path was updated.

  - `"platform_memory_version_redacted"`

    A historical version of an agent memory document was redacted. Redaction scrubs the stored content of a specific version while preserving the version's existence in the history.

  - `"platform_message_batch_deleted"`

    A Message Batch, with its results, was deleted via DELETE /v1/messages/batches/{message_batch_id}.

  - `"platform_oauth_app_client_secret_created"`

    A client secret was created for an OAuth app, so the app can authenticate with it.

  - `"platform_oauth_app_client_secret_revoked"`

    A client secret of an OAuth app was revoked, so the app can no longer authenticate with it.

  - `"platform_oauth_app_created"`

    An OAuth app was created.

  - `"platform_oauth_app_revoked"`

    An OAuth app was revoked.

  - `"platform_oauth_app_updated"`

    An OAuth app was updated.

  - `"platform_oauth_connection_granted"`

    A member of the organization approved an OAuth app's request to connect, creating a new OAuth connection.

  - `"platform_oauth_connection_revoked"`

    An OAuth connection, the consent given to an OAuth app, was revoked, so the app can no longer get new tokens through it. Not every revocation is recorded. One by the app, or by the organization that registered the app, is recorded, if at all, only in that organization.

  - `"platform_organization_created"`

    An owner of the organization created a Claude Console organization under the same parent organization.

  - `"platform_plugin_directory_submission_created"`

    A plugin directory submission was created on the API platform. A plugin directory submission is a request to list a plugin in the public plugin directory.

  - `"platform_plugin_directory_submission_deleted"`

    A plugin directory submission was deleted on the API platform.

  - `"platform_plugin_directory_submission_updated"`

    A plugin directory submission was updated on the API platform.

  - `"platform_prepaid_credits_purchased"`

    Prepaid credits were purchased for the organization.

  - `"platform_service_account_archived"`

    A service account was archived.

  - `"platform_service_account_created"`

    A service account was created.

  - `"platform_service_account_updated"`

    A service account was updated.

  - `"platform_service_account_workspace_member_added"`

    A service account was added as a member of a workspace.

  - `"platform_service_account_workspace_member_removed"`

    A service account was removed from a workspace.

  - `"platform_service_account_workspace_member_updated"`

    A service account's workspace membership role was updated.

  - `"platform_signing_key_created"`

    Activity logged when a new request-signing key is registered for the org.

  - `"platform_signing_key_deleted"`

    Activity logged when a signing key is permanently deleted.

  - `"platform_signing_key_rotated"`

    Activity logged when an in-memory signing key is rotated.

  - `"platform_skill_version_content_downloaded"`

    The content of a skill version was downloaded through the Skills API.

  - `"platform_skill_version_created"`

    Activity logged when a skill version is created via POST /v1/skills/{skill_id}/versions.

  - `"platform_skill_version_deleted"`

    Activity logged when a skill version is deleted via DELETE /v1/skills/{skill_id}/versions/{version}.

  - `"platform_spend_limit_alert_emails_updated"`

    Spend limit alert email addresses and role targets were updated for an org.

  - `"platform_spend_limit_created"`

    An org-level fixed-dollar spend limit was created.

  - `"platform_spend_limit_deleted"`

    An org-level spend limit was removed.

  - `"platform_spend_limit_updated"`

    The amount of an org-level spend limit was changed, or the limit was snoozed or its snooze was removed.

  - `"platform_telemetry_destination_auto_disabled"`

    A telemetry destination was disabled automatically after deliveries to it failed, so no telemetry is sent to it until an administrator enables it again.

  - `"platform_telemetry_destination_created"`

    A telemetry destination was registered for the organization.

  - `"platform_telemetry_destination_deleted"`

    A telemetry destination was deleted.

  - `"platform_telemetry_destination_updated"`

    A telemetry destination's configuration was updated. State changes and changes of its workspace scope (the type, or the list through an update's workspace_ids) are included; the workspaces an update took off or put on the list are also recorded as workspace_removed and workspace_added activities. Previous and current values are recorded only for the endpoint URL, the traces URL, the content mode and the workspaces type.

  - `"platform_telemetry_destination_workspace_added"`

    A workspace was added to the workspace list of a telemetry destination. When the list type is "include", the destination starts to receive the spans of that workspace; when it is "exclude", the destination stops receiving them.

  - `"platform_telemetry_destination_workspace_removed"`

    A workspace was removed from the workspace list of a telemetry destination, by a change to the list or because the destination was deleted. When the list type is "include", the destination stops receiving the spans of that workspace; when it is "exclude", the destination receives them again unless the destination was deleted.

  - `"platform_usage_report_claude_code_viewed"`

    The Claude Code usage report was viewed.

  - `"platform_usage_report_messages_viewed"`

    The messages usage report was viewed.

  - `"platform_user_profile_deleted"`

    A user profile was deleted.

  - `"platform_user_profile_google_managed_data_controls_updated"`

    The Google-managed data controls of a user profile were updated.

  - `"platform_vault_archived"`

    A vault was archived on the API platform. Credentials stored in the vault were archived with it.

  - `"platform_vault_created"`

    A vault was created on the API platform. Vaults are workspace-scoped containers that store credentials that agents use to access external tools.

  - `"platform_vault_credential_archived"`

    A vault credential was archived on the API platform.

  - `"platform_vault_credential_created"`

    A credential was added to a vault on the API platform.

  - `"platform_vault_credential_deleted"`

    A vault credential was permanently deleted on the API platform.

  - `"platform_vault_credential_updated"`

    A vault credential's settings were updated on the API platform.

  - `"platform_vault_deleted"`

    A vault was permanently deleted on the API platform. Credentials stored in the vault were deleted with it.

  - `"platform_vault_updated"`

    A vault's settings were updated on the API platform.

  - `"platform_webhook_endpoint_created"`

    A webhook endpoint was created.

  - `"platform_webhook_endpoint_deleted"`

    A webhook endpoint was deleted.

  - `"platform_webhook_endpoint_secret_updated"`

    A webhook endpoint's signing secret was rotated. The previous secret was invalidated immediately.

  - `"platform_webhook_endpoint_updated"`

    A webhook endpoint's configuration was updated.

  - `"platform_workspace_anthropic_human_review_updated"`

    The Anthropic human review setting of a workspace was enabled or disabled.

  - `"platform_workspace_archived"`

    A workspace was archived.

  - `"platform_workspace_created"`

    A workspace was created.

  - `"platform_workspace_external_storage_attached"`

    External Storage was attached to a workspace. Once the attach takes effect, the prompts and completions Anthropic retains from the workspace go to the storage's bucket.

  - `"platform_workspace_external_storage_detached"`

    External Storage was detached from a workspace, by an update that cleared or changed the workspace's storage, or by archiving the workspace.

  - `"platform_workspace_inference_data_retention_disabled"`

    The zero data retention override was disabled for a workspace.

  - `"platform_workspace_inference_data_retention_enabled"`

    The zero data retention override was enabled for a workspace.

  - `"platform_workspace_member_added"`

    A member was added to a workspace.

  - `"platform_workspace_member_removed"`

    A member was removed from a workspace.

  - `"platform_workspace_member_updated"`

    A workspace member was updated.

  - `"platform_workspace_member_viewed"`

    A workspace member was viewed.

  - `"platform_workspace_members_listed"`

    Workspace members were listed.

  - `"platform_workspace_rate_limit_deleted"`

    A workspace rate limit was deleted.

  - `"platform_workspace_rate_limit_updated"`

    A workspace rate limit was created or updated.

  - `"platform_workspace_updated"`

    A workspace was updated.

  - `"platform_workspace_user_profile_attached"`

    A user profile was attached to a workspace, so that inference requests served by the workspace must name that profile.

  - `"plugin_installation_preference_updated"`

    An org admin changed the installation preference for a plugin.

  - `"prepaid_auto_recharge_disabled"`

    Auto-recharge was disabled for API prepaid org.

  - `"prepaid_auto_recharge_updated"`

    Auto-recharge settings were updated for API prepaid org.

  - `"prepaid_extra_usage_auto_reload_disabled"`

    Prepaid usage credit auto-reload was disabled.

  - `"prepaid_extra_usage_auto_reload_enabled"`

    Prepaid usage credit auto-reload was enabled.

  - `"prepaid_extra_usage_auto_reload_settings_updated"`

    Prepaid usage credit auto-reload settings were updated.

  - `"primary_owner_transferred"`

    Primary owner role was transferred to another org member.

  - `"rbac_role_assigned"`

    Admin assigned an RBAC custom role to a principal.

  - `"rbac_role_created"`

    Admin created an RBAC custom role.

  - `"rbac_role_deleted"`

    Admin deleted an RBAC custom role.

  - `"rbac_role_grant_updated"`

    Admin requested a capability grant for an RBAC custom role, or removed it.

    Records the admin's change to the role. Whether the grant is currently in
    effect on the role is reported separately.

  - `"rbac_role_permission_added"`

    A permission was added to an RBAC custom role.

    A request records one activity per permission it asks to add, including any
    the role already had, so a retry still leaves a complete audit record.

  - `"rbac_role_permission_removed"`

    A permission was removed from an RBAC custom role.

    A request records one activity per permission it asks to remove, including
    any the role already lacked, so a retry still leaves a complete audit
    record.

  - `"rbac_role_unassigned"`

    Admin unassigned an RBAC custom role from a principal.

  - `"rbac_role_updated"`

    Admin updated an RBAC custom role.

  - `"role_assignment_granted"`

    Role assignment was granted.

  - `"role_assignment_revoked"`

    Role assignment was revoked.

  - `"scim_user_created"`

    A SCIM user was provisioned.

  - `"scim_user_deleted"`

    A SCIM user was deleted.

  - `"scim_user_updated"`

    A SCIM user was updated.

  - `"scoped_api_key_deleted"`

    A scoped API key was deleted.

  - `"scoped_api_key_updated"`

    A scoped API key was renamed or its activation state changed.

  - `"seat_tier_changes_cancelled"`

    Scheduled seat tier downgrades were cancelled.

  - `"seat_tiers_purchased"`

    Seat tiers were purchased or upgraded on a subscription.

  - `"service_created"`

    Activity logged when an org service is explicitly created.

  - `"service_deleted"`

    Activity logged when an org service is deleted.

  - `"service_key_created"`

    Activity logged when a new org service key is created.

  - `"service_key_revoked"`

    Activity logged when an org service key is revoked.

  - `"session_revoked"`

    User revoked a specific session.

  - `"session_share_accessed"`

    Session share was accessed.

  - `"session_share_created"`

    Session share was created.

  - `"session_share_revoked"`

    Session share was revoked.

  - `"slack_workspace_claim_revoked"`

    A Slack workspace or Enterprise Grid organization was disconnected from the organization for Claude in Slack.

  - `"slack_workspace_claimed"`

    A Slack workspace or Enterprise Grid organization was connected to the organization for Claude in Slack.

  - `"social_login_succeeded"`

    A user successfully signed in with a social identity provider (Google, Apple, or Microsoft).

  - `"sso_login_failed"`

    An SSO sign-in attempt failed.

  - `"sso_login_initiated"`

    A user started an SSO sign-in flow.

  - `"sso_login_succeeded"`

    A user successfully signed in with SSO.

  - `"sso_second_factor_magic_link"`

    SSO second factor magic link was used.

  - `"step_up_authentication_failed"`

    An additional identity check failed.

  - `"step_up_authentication_succeeded"`

    The user completed an additional identity check to confirm a sensitive action.

  - `"step_up_credential_enrolled"`

    A user enrolled a passkey for confirming sensitive actions on their account.

  - `"step_up_credential_revoked"`

    A passkey for confirming sensitive actions was removed from a user's account.

  - `"subscription_cancellation_scheduled"`

    Subscription cancellation was scheduled at end of billing period.

  - `"subscription_quantity_updated"`

    Contracted subscription seat quantity was updated.

  - `"subscription_renewed"`

    A subscription was renewed.

  - `"subscription_resumed"`

    A scheduled subscription cancellation was reversed.

  - `"subscription_started"`

    A new subscription was created (Team or Enterprise).

  - `"subscription_upgraded"`

    Subscription plan was upgraded (e.g. Team to Enterprise).

  - `"trusted_device_credential_rotated"`

    The identity-verification credential of a trusted device was rotated to a new key.

  - `"trusted_device_enrolled"`

    A device was enrolled as a trusted device for the user's account. Trusted devices can be used to confirm the user's identity for sensitive actions.

  - `"trusted_device_revoked"`

    A trusted device was removed from the user's account.

  - `"tunnel_archived"`

    An MCP tunnel was archived.

  - `"tunnel_certificate_added"`

    An inner-TLS CA certificate was added to a tunnel.

  - `"tunnel_certificate_revoked"`

    An inner-TLS CA certificate was revoked from a tunnel.

  - `"tunnel_created"`

    An MCP tunnel was created.

  - `"tunnel_token_minted"`

    An access token for MCP tunnels was created.

  - `"tunnel_token_revealed"`

    The Cloudflare connector secret for a tunnel was revealed to the caller.

  - `"tunnel_token_revoked"`

    An access token for MCP tunnels was revoked.

  - `"tunnel_token_rotated"`

    The Cloudflare connector secret for a tunnel was rotated.

    `tunnel_token_id` is the id of the *newly-issued* token. The previous
    token is invalidated by the rotation and its id is not recorded here.

  - `"two_step_verification_method_added"`

    A two-step verification method was added to a user's account.

  - `"two_step_verification_method_removed"`

    A two-step verification method was removed from a user's account.

  - `"user_consent_recorded"`

    User granted a consent for a specific entity (e.g. consumer health consent for an MCP server).

  - `"user_consent_revoked"`

    User revoked a previously granted consent for a specific entity.

  - `"user_logged_out"`

    A user signed out of one or all sessions.

  - `"verification_evidence_submitted"`

    Verification evidence was submitted for an organization's verification.

  - `"verification_portal_account_linked"`

    An account was linked to the organization in the Verification Portal.

  - `"verification_portal_account_unlinked"`

    An account that had been linked in the Verification Portal was unlinked from the organization.

  - `"verification_program_application_created"`

    An organization applied to a verification program.

  - `"verification_program_role_invite_sent"`

    A person was invited by email to hold a role in the organization's verification program.

  - `"workspace_member_spend_limit_created"`

    A per-member or workspace-default Claude Code spend limit was created.

  - `"workspace_member_spend_limit_deleted"`

    A per-member or workspace-default Claude Code spend limit was deleted.

  - `"workspace_member_spend_limit_updated"`

    A per-member Claude Code spend limit amount was updated.

  - `"workspace_spend_limit_alert_emails_updated"`

    Spend limit alert email recipients were updated for a workspace.

  - `"workspace_spend_limit_created"`

    A workspace-level API spend limit was created.

  - `"workspace_spend_limit_deleted"`

    A workspace-level API spend limit was deleted.

  - `"workspace_spend_limit_updated"`

    The amount of a workspace-level API spend limit was changed.

- `"actor_ids[]": optional array of string`

  Filter activities by actor IDs (currently only `user_...` IDs are supported). Enumerate IDs via `GET /v1/compliance/organizations/{org_uuid}/users`.

- `after_id: optional string`

  Pagination cursor for retrieving the next page of results. To paginate, pass the `last_id` value from the most recent response. Clients should treat this value as an opaque string and not attempt to parse or interpret its contents, as the format may change without notice.

- `before_id: optional string`

  Pagination cursor for retrieving the previous page of results. To paginate, pass the `first_id` value from the most recent response. Clients should treat this value as an opaque string and not attempt to parse or interpret its contents, as the format may change without notice.

- `created_at: optional object`

  - `gt: optional string`

    Filter activities created after this time (RFC 3339 format)

    format: date-time

  - `gte: optional string`

    Filter activities created at or after this time (RFC 3339 format)

    format: date-time

  - `lt: optional string`

    Filter activities created before this time (RFC 3339 format)

    format: date-time

  - `lte: optional string`

    Filter activities created at or before this time (RFC 3339 format)

    format: date-time

- `"exclude_activity_types[]": optional array of "abuse_decision_received" or "account_deleted" or "account_migration_completed" or 711 more`

  Exclude activities of these types. Cannot be combined with `activity_types[]`.

  - `"abuse_decision_received"`

    An external anti-abuse service reported a consequential decision about a sign-in or sign-up attempt.

  - `"account_deleted"`

    User-initiated self-service account deletion.

  - `"account_migration_completed"`

    A personal Claude account's migration into the organization finished: the migrated data is now part of the organization.

  - `"account_migration_failed"`

    A personal Claude account's migration into the organization did not complete.

  - `"account_migration_started"`

    A personal Claude account began migrating into the organization: its data, including conversations, projects and files, is being moved from the member's personal account into this organization.

  - `"admin_api_key_created"`

    An admin API key was created.

  - `"admin_api_key_deleted"`

    An admin API key was deleted.

  - `"admin_api_key_updated"`

    An admin API key was updated (renamed or activated/deactivated).

  - `"admin_connector_request_resolved"`

    Admin approved or dismissed pending member requests to enable an MCP connector.

  - `"admin_request_created"`

    Admin request created by an org member (seat upgrade, role upgrade, limit increase, join org, end-user invite).

  - `"admin_request_resolved"`

    A member's request for admin action, such as a request for the Developer role, was approved or dismissed. Recorded even when the decision changed nothing else about the member.

  - `"admin_setup_checklist_step_delegated"`

    A step of the Claude Enterprise admin setup checklist was delegated to a teammate — an organization member, or an email address that has not joined the organization yet — replacing any earlier delegation of that step.

  - `"admin_setup_checklist_step_delegation_cancelled"`

    The delegation of a Claude Enterprise admin setup checklist step was cancelled.

  - `"age_verified"`

    User age was verified.

    This activity type is retired: this feed no longer records age
    verifications. Activities of this type recorded earlier are still returned.

  - `"anonymous_mobile_login_attempted"`

    Anonymous mobile login was attempted.

  - `"anthropic_access"`

    An Anthropic employee accessed customer data under a permitted access reason.

  - `"api_key_created"`

    Activity logged when a new API key is created.

  - `"apple_watch_login_succeeded"`

    A user's Apple Watch was signed in to Claude through the Claude app on their iPhone.

  - `"audit_log_export_accessed"`

    Audit log export file was accessed/downloaded via signed URL.

  - `"audit_log_export_started"`

    Audit log export was initiated.

  - `"billing_detail_updated"`

    One of the organization's billing details was changed (a value was set or removed, or a change Anthropic proposed was accepted or declined); the value itself is not included.

  - `"billing_emails_updated"`

    The organization's billing email recipients were updated.

  - `"ccr_agent_created"`

    A Claude Code agent was created.

  - `"ccr_agent_deleted"`

    A Claude Code agent was deleted.

  - `"ccr_agent_proxy_anthropic_oidc_token_exchanged"`

    The Claude Code agent proxy exchanged a minted identity token for short-lived credentials in the organization's own cloud. Recorded for exchange targets only (such as "aws" and "gcp"; the "direct" target has no exchange step). One event is recorded per exchange call; a request served from the proxy's exchanged-credential cache does not exchange again and is not recorded here. Per-request detail for traffic the credentials were injected into is available in the agent proxy network events.

  - `"ccr_agent_proxy_anthropic_oidc_token_minted"`

    The Claude Code agent proxy minted a short-lived identity token for an anthropic_oidc credential. One event is recorded per fresh token issuance; a request served from the proxy's short-lived token cache does not mint a new token and is not recorded here. Per-request detail for traffic the credential was injected into is available in the agent proxy network events.

  - `"ccr_agent_proxy_credential_created"`

    A Claude Code agent proxy credential was created. Credentials hold the secrets the agent proxy injects into requests Claude Code sessions send to approved external services; each credential belongs to an agent proxy profile. Audit events carry only credential names and settings, never the secret material itself.

  - `"ccr_agent_proxy_credential_deleted"`

    A Claude Code agent proxy credential was deleted. Its secret material was removed and can no longer be sent to any host.

  - `"ccr_agent_proxy_credential_rotated"`

    A Claude Code agent proxy credential's secret material was replaced. The replacement keeps the same name, profile, and allowed hosts under a new credential identifier, and everything that referenced the old credential now uses the replacement.

  - `"ccr_agent_proxy_credential_updated"`

    A Claude Code agent proxy credential's settings were updated. Only the display name and the allowed host patterns can be updated; the secret material can only be replaced through a rotation.

  - `"ccr_agent_proxy_destination_created"`

    An agent proxy destination was created: a server to which a rule can send a session's allowed outbound requests in place of the host each request names.

  - `"ccr_agent_proxy_destination_deleted"`

    An agent proxy destination was deleted.

  - `"ccr_agent_proxy_network_events_listed"`

    A Claude Code network activity export was accessed for the given hour.

  - `"ccr_agent_proxy_profile_bound"`

    A Claude Code agent proxy profile was bound to a scope, applying its policy to Claude Code sessions in that scope.

  - `"ccr_agent_proxy_profile_created"`

    A Claude Code agent proxy profile was created. Agent proxy profiles are named, reusable bundles of access policy that administrators bind to parts of the organization.

  - `"ccr_agent_proxy_profile_deleted"`

    A Claude Code agent proxy profile was deleted, removing its policy from everything it was bound to.

  - `"ccr_agent_proxy_profile_unbound"`

    A Claude Code agent proxy profile was unbound from a scope, removing its policy from Claude Code sessions in that scope.

  - `"ccr_agent_proxy_profile_updated"`

    A Claude Code agent proxy profile's configuration was updated.

  - `"ccr_agent_proxy_provisioning_credential_rejected"`

    An organization owner rejected a credential that a teammate submitted via an agent proxy provisioning link: the credential and its disabled rule were deleted and the link was revoked. The actor is the owner; the submitter is recorded for attribution.

  - `"ccr_agent_proxy_provisioning_link_enabled"`

    An organization owner enabled a credential that a teammate submitted via an agent proxy provisioning link: the disabled rule created at submission was switched to enforce, so the credential now takes traffic. The actor is the owner; the submitter is the actor on the prior ccr_agent_proxy_provisioning_link_submitted event.

  - `"ccr_agent_proxy_provisioning_link_generated"`

    An organization owner generated a one-time agent proxy credential provisioning link so a teammate can submit a credential into the target agent proxy profile without holding the owner role.

  - `"ccr_agent_proxy_provisioning_link_revoked"`

    An organization owner revoked an unfilled agent proxy provisioning link.

  - `"ccr_agent_proxy_provisioning_link_submitted"`

    A teammate submitted a credential via an agent proxy provisioning link. The credential and a disabled rule are created; the credential takes traffic only after an organization owner enables the submitted credential. This event records the link-mediated lifecycle; the credential itself additionally emits ccr_agent_proxy_credential_created.

  - `"ccr_agent_proxy_rule_created"`

    An agent proxy rule was created. A rule decides what happens to a session's outbound requests that match it.

  - `"ccr_agent_proxy_rule_deleted"`

    An agent proxy rule was deleted.

  - `"ccr_agent_proxy_rule_updated"`

    An agent proxy rule was updated. An update replaces everything the rule matches and does, so the host name patterns here are the rule's complete set after the update.

  - `"ccr_agent_slack_access_scope_created"`

    A Claude Code agent was granted access to read or write in an additional Slack channel beyond the one it is assigned to.

  - `"ccr_agent_slack_access_scope_deleted"`

    A Claude Code agent's access to an additional Slack channel was revoked.

  - `"ccr_agent_slack_binding_created"`

    A Claude Code agent was assigned to a Slack channel or workspace as its dedicated agent.

  - `"ccr_agent_slack_binding_deleted"`

    A Claude Code agent's assignment to a Slack channel or workspace was removed.

  - `"ccr_agent_updated"`

    A Claude Code agent's configuration was updated. Also emitted with updated_fields ["is_virtual"] alone when an auto-provisioned agent is promoted to a configured one, whether by an update request targeting it or by binding an agent proxy profile to it.

  - `"ccr_channel_manager_added"`

    An org owner/admin assigned an organization member to manage the Claude-in-Slack configuration of one Slack channel.

  - `"ccr_channel_manager_removed"`

    An org owner/admin removed an organization member's assignment to manage the Claude-in-Slack configuration of one Slack channel.

  - `"ccr_cross_session_message_accepted"`

    A message from one of a user's Claude Code cloud sessions was accepted into another of the same user's sessions that requires a trusted device. A cloud session has no device, so the server checked that the sending session requires a trusted device too. The message text is not recorded.

  - `"ccr_role_channel_assignment_deleted"`

    CcrRoleChannelAssignmentDeleted is emitted when an org owner/admin removes an RBAC role's channel assignment row (the role reverts to granting zero channels).

  - `"ccr_role_channel_assignment_updated"`

    CcrRoleChannelAssignmentUpdated is emitted when an org owner/admin sets or replaces the list of Slack channels an RBAC role's holders may configure via the delegated Claude-in-Slack channel-manage surface.

  - `"ccr_routine_tags_updated"`

    The tags on a Claude Code routine (also called a scheduled task in the apps) were changed: a value was set or changed for some tag keys, or removed for others.

  - `"ccr_session_created"`

    A Claude Code session was created. A session is one coding interaction with Claude.

  - `"ccr_session_deleted"`

    A Claude Code session was deleted.

  - `"ccr_session_feedback_submitted"`

    A user sent feedback on a Claude Code session to Anthropic with part of the session's transcript, or with the ID of a model response in it; not every such report produces this activity.

  - `"ccr_session_file_added"`

    A user added a file to a Claude Code session; not every file added to a session produces this activity.

  - `"ccr_session_tags_updated"`

    The tags on a Claude Code session were changed: a value was set or changed for some tag keys, or removed for others.

  - `"ccr_session_updated"`

    A Claude Code session's settings were updated.

  - `"ccr_slack_channel_joined"`

    Claude's Slack app joined a public Slack channel at an organization administrator's request.

  - `"claude_artifact_access_failed"`

    An attempt to access an artifact failed.

  - `"claude_artifact_commented"`

    Comment activity on a published artifact: a comment was added, a thread's resolved state was changed, or a thread was deleted. The actor is the user who performed the action; the comment text itself is stored with the artifact and is not part of this record.

  - `"claude_artifact_comments_viewed"`

    An artifact's comments were viewed.

  - `"claude_artifact_connector_share_created"`

    A member turned on Live sharing for one of their connectors on an artifact. The calls they approved run with their access when other people view the artifact, as the organization's sharing settings allow. Results can be saved in the artifact.

  - `"claude_artifact_connector_share_revoked"`

    A member's share of a connector (MCP server) on an artifact was revoked, so the artifact no longer runs that connector's calls with the member's access; the actor is whoever revoked it, or the system when the sharing member was found to have view access only. A share can also stop working, for a time or for good, with no such record: for example when the artifact is deleted (see claude_published_artifact_deleted), when the member removes the connector or their account is removed, when the sharing member has not opened the artifact for a long time, when the sharing member no longer has direct access to the artifact, or when an administrator turns Live sharing off.

  - `"claude_artifact_created"`

    An artifact was created.

  - `"claude_artifact_duplicated"`

    A user duplicated an artifact they could view into a new artifact that they own. The actor is the user who created the copy; the source artifact is not modified.

  - `"claude_artifact_exported"`

    A person exported a Claude Docs document from its page on claude.ai, saved a file from an artifact's page, or sent a Claude Docs, Sheets or Slides file to Google Drive, or Claude or an artifact's code exported a document through the Claude Docs connector; one export can record more than one activity, and some exports by an artifact's code are not recorded.

  - `"claude_artifact_external_sharing_permission_updated"`

    An organization admin allowed one artifact to be shared outside the organization by link while the organization-wide external sharing setting was off, or revoked that permission.

  - `"claude_artifact_folder_created"`

    A folder for artifacts was created, inside another folder or in none.

  - `"claude_artifact_folder_moved"`

    A folder for artifacts was moved into, out of or between other folders, by its owner or by someone else, whether or not a folder is shared; the artifacts and folders inside it moved with it and were not recorded as moves of their own.

  - `"claude_artifact_invite_accepted"`

    Someone outside the organization signed in with a verified account and accepted an invitation to an artifact, and can now open it; recorded in the artifact owner's organization. The person who accepted is identified by `invitee_user_id`.

  - `"claude_artifact_invite_created"`

    A member invited (or re-invited) an email address outside the organization to an artifact; recorded in the artifact owner's organization with the inviting member as the actor.

  - `"claude_artifact_invite_revoked"`

    A member withdrew an invitation to an artifact for someone outside the organization, removing any access that invitation had granted; recorded in the artifact owner's organization with that member as the actor.

  - `"claude_artifact_invite_role_updated"`

    A member changed the access level of an email invitation to an artifact for someone outside the organization, whether the invitation was still pending or had been accepted; recorded in the artifact owner's organization with that member as the actor.

  - `"claude_artifact_listing_lock_updated"`

    An organization admin locked an artifact as unlisted, so that its owner cannot list it again, or removed the lock. A lock does not change who can open the artifact.

  - `"claude_artifact_moved"`

    An artifact was moved into, out of or between folders, by its owner or by someone else, whether or not a folder is shared; an artifact that leaves its folder as part of another event, such as its own deletion or the erasure of an account, might not be recorded as a move.

  - `"claude_artifact_organization_pin_updated"`

    An artifact was pinned so that members see it first among the organization's shared artifacts, or the pin was removed. Pinning does not change who can open the artifact.

  - `"claude_artifact_partner_send_requested"`

    A member used "Send to" on an artifact to ask Claude to make a copy in a partner application, whether or not Claude made it; the member's Claude app reports these requests, and some may not be recorded.

  - `"claude_artifact_published"`

    A new version of an artifact was published — for an artifact created in a chat this is the action that made it publicly viewable; for an artifact created outside a chat it is recorded when the artifact is saved, including saves of private artifacts and, for some artifacts, edits to stored content that make no new version, except that such edits, and automatic saves made while a person keeps editing, may be recorded periodically for that person rather than once per save; changes to who can access the artifact are recorded separately as claude_artifact_sharing_updated.

  - `"claude_artifact_sent_to_partner"`

    A member sent an export of an artifact to a partner application ("Send to …" on the artifact; a partner is a third-party application listed in Claude's connector directory): a file exported from the artifact was made available over a temporary link for the chosen partner to fetch. One activity is recorded per send, in the artifact owner's organization with the sending member as actor, whether or not the partner then retrieved the file; the partner's own import of the file is not part of this record. The file's name and contents are not recorded.

  - `"claude_artifact_sharing_updated"`

    An artifact's sharing settings were updated.

  - `"claude_artifact_type_default_updated"`

    An organization's default artifact for an artifact type (for example, its default design system) was set or cleared. Neither artifact named is itself modified.

  - `"claude_artifact_type_pin_updated"`

    An artifact was pinned or unpinned for an artifact type (for example, a design system was pinned so every member sees it in their picker). Neither artifact named is itself modified, and pinning does not change who can open it.

  - `"claude_artifact_viewed"`

    An artifact was viewed.

  - `"claude_chat_access_failed"`

    A user was denied access to a Claude.ai chat conversation.

  - `"claude_chat_created"`

    User created a chat.

  - `"claude_chat_deleted"`

    A Claude.ai chat conversation was deleted.

  - `"claude_chat_deletion_failed"`

    A request to delete a Claude.ai chat conversation failed.

  - `"claude_chat_settings_updated"`

    User updated the settings for a conversation.

  - `"claude_chat_snapshot_created"`

    User created/shared a chat snapshot.

  - `"claude_chat_snapshot_deleted"`

    User deleted/unshared a chat snapshot.

  - `"claude_chat_snapshot_viewed"`

    User viewed a chat snapshot (authenticated or public/unauthenticated).

  - `"claude_chat_sync_source_created"`

    A sync source was connected for syncing external content into Claude chats.

  - `"claude_chat_sync_source_deleted"`

    A sync source was disconnected from Claude chats.

  - `"claude_chat_sync_source_updated"`

    A Claude chat sync source's configuration was updated.

  - `"claude_chat_tags_updated"`

    The tags on a chat were changed: a value was set or changed for some tag keys, or removed for others.

  - `"claude_chat_updated"`

    A chat's metadata, such as its name or model, was updated.

  - `"claude_chat_viewed"`

    A user viewed a Claude.ai chat conversation.

  - `"claude_code_approvals_org_policy_updated"`

    An admin changed the organization policy setting of Claude Approvals for one GitHub organization: whether its policy applies, or which repository holds it.

  - `"claude_code_approvals_org_settings_updated"`

    Claude Approvals was set to on or off for the whole Claude organization. When the actor is a person, that person set it in the organization's settings. With a `system_actor`, a policy file in one of the organization's repositories turned it on. With an `anthropic_actor`, Anthropic staff turned it off. These last two happen only where the organization had no saved value.

  - `"claude_code_credential_revoked"`

    A Claude Code credential (runner pool key, agent proxy key, runner token, or session token) was revoked. The credential itself is never recorded.

  - `"claude_code_review_config_updated"`

    Claude Code Review configuration was enabled/disabled for an org.

  - `"claude_code_review_promo_enrolled"`

    An organization admin enrolled the organization in a Claude Code Review promotion, for example by claiming promotional credits.

  - `"claude_code_review_repository_added"`

    A repository was added to org-level Claude Code Review configuration.

  - `"claude_code_review_repository_removed"`

    A repository was removed from org-level Claude Code Review configuration.

  - `"claude_code_review_repository_updated"`

    A Claude Code Review repository configuration was updated.

  - `"claude_code_runner_deleted"`

    A self-hosted runner was forcibly removed from its pool. Sessions assigned to the runner were returned to the pool queue, unless a session had already been requeued repeatedly, in which case it was marked stuck instead of being requeued again.

  - `"claude_code_runner_pool_created"`

    A self-hosted runner pool for Claude Code was created.

  - `"claude_code_runner_pool_deleted"`

    A self-hosted runner pool was deleted.

  - `"claude_code_runner_pool_proxy_key_minted"`

    An administrator minted an agent proxy key for a self-hosted runner pool: a key a customer-run agent proxy trades for short-lived proxy tokens. It cannot register runners. The key itself is never recorded.

  - `"claude_code_runner_pool_secret_minted"`

    A registration key for a self-hosted runner pool was minted. Runners present this key to join the pool. The key itself is never recorded.

  - `"claude_code_runner_pool_session_queue_updated"`

    An admin changed a session's position in its self-hosted runner pool's queue: requeued it onto a different runner, dismissed it from the queue, or re-admitted it for another runner provisioning attempt.

  - `"claude_code_runner_pool_updated"`

    A self-hosted runner pool's settings were updated.

  - `"claude_code_security_center_config_updated"`

    Claude Code Security Center scanning was enabled/disabled for an org.

  - `"claude_code_security_scan_cancelled"`

    In-flight Claude Code Security scans were cancelled for a project.

  - `"claude_code_security_scan_created"`

    A Claude Code Security scan was started.

  - `"claude_code_security_scan_project_member_updated"`

    A person's access to a Claude Code Security scan project was granted, changed, or revoked.

  - `"claude_code_security_scan_project_updated"`

    A Claude Code Security scan project was archived, unarchived, created, or migrated to a new product experience, or a user paused the project's scheduled scanning, unpaused it, lifted a billing pause on it, or changed the project's settings.

  - `"claude_code_security_scan_project_visibility_updated"`

    A Claude Code Security scan project was shared with the organization or made private.

  - `"claude_code_security_scan_run_updated"`

    A single Claude Code Security scan run was archived, unarchived, or resumed after a billing pause.

  - `"claude_code_security_scan_schedule_deleted"`

    A recurring scan schedule was deleted for a Claude Code Security project.

  - `"claude_code_security_scan_schedule_updated"`

    A recurring scan schedule was set or replaced for a Claude Code Security project.

  - `"claude_code_security_vulnerability_deleted"`

    A Claude Code Security vulnerability finding was permanently deleted.

  - `"claude_code_security_vulnerability_fix_session_created"`

    A Claude Code remediation session was created for a Claude Code Security vulnerability finding.

  - `"claude_code_security_vulnerability_updated"`

    A Claude Code Security vulnerability finding was dismissed, restored, marked fixed, or reopened.

  - `"claude_code_security_webhook_created"`

    A Claude Code Security outbound webhook was created.

  - `"claude_code_security_webhook_deleted"`

    A Claude Code Security outbound webhook was deleted.

  - `"claude_code_security_webhook_secret_updated"`

    The HMAC signing secret for a Claude Code Security webhook was rotated.

  - `"claude_code_security_webhook_updated"`

    A Claude Code Security outbound webhook was updated.

  - `"claude_code_team_memory_acl_updated"`

    An RBAC group was added to or removed from the Claude Code team-memory ACL.

  - `"claude_code_team_memory_updated"`

    Claude Code team memory shared with the organization was updated.

  - `"claude_code_team_onboarding_guide_updated"`

    A Claude Code team onboarding guide was created, updated, or deleted.

  - `"claude_code_usage_data_deleted"`

    All of the organization's Claude Code usage data was deleted from its usage analytics.

  - `"claude_code_user_marketplaces_updated"`

    A user's Claude Code plugin marketplace selections were updated on Anthropic servers.

  - `"claude_code_user_memory_updated"`

    A user's synced private Claude Code memory was updated or deleted on Anthropic servers.

  - `"claude_code_user_plugins_updated"`

    A user's Claude Code plugin selections — which plugins are installed and enabled — were updated on Anthropic servers.

  - `"claude_code_user_settings_updated"`

    A user's synced Claude Code settings were updated or deleted on Anthropic servers.

  - `"claude_command_created"`

    Command was created.

  - `"claude_command_deleted"`

    Command was deleted.

  - `"claude_command_replaced"`

    Command was replaced.

  - `"claude_desktop_deployment_configuration_updated"`

    An administrator created or replaced the organization's Claude Desktop deployment configuration, which tells members' desktop apps which inference provider to use and which desktop policies apply; the event records the resulting provider, status and version, which endpoint settings changed and the host names they pointed at before and after, which settings that run or read something on members' machines changed, and which non-URL provider / project / account / client settings changed -- not the configuration content.

  - `"claude_directory_case_created"`

    A member of the organization opened a case in the Claude directory, such as a request for Verified status or an appeal of a directory decision.

  - `"claude_directory_case_replied"`

    A member of the organization replied to one of the organization's open cases in the Claude directory.

  - `"claude_directory_domain_added"`

    An organization added a domain name it intends to prove it controls; this is separate from the organization's email domains.

  - `"claude_directory_domain_checked"`

    A check was made of whether an organization controls a domain name it added; this is separate from the organization's email domains.

  - `"claude_directory_domain_removed"`

    An organization removed a domain name it had added; this is separate from the organization's email domains. Also recorded when an organization adds again a domain name that it did not prove in the time allowed: the name is removed and added anew, so a `claude_directory_domain_added` record for the same name is created just after this one.

  - `"claude_enterprise_upgrade_credit_updated"`

    An organization admin cancelled, or turned back on, the monthly usage credit the organization receives for upgrading from the Team plan to the Enterprise plan, together with the recurring monthly charge that accompanies it.

  - `"claude_file_access_failed"`

    A user was denied access to a file in Claude.ai.

  - `"claude_file_deleted"`

    A file was deleted.

  - `"claude_file_exported"`

    A file was exported from Claude to an external storage destination, or a person used a Claude app to download a file from the sandbox of a chat, their own or one shared with them. Downloading several files at once is one activity. A file downloaded by its file ID is recorded as `claude_file_viewed` instead.

  - `"claude_file_imported"`

    Claude downloaded a file, or part of one, from a connector.

  - `"claude_file_text_extracted"`

    Text was extracted from a file that a user added, and the file had a Microsoft Purview sensitivity label.

  - `"claude_file_uploaded"`

    A file was uploaded.

  - `"claude_file_viewed"`

    A user viewed a file in Claude.ai.

  - `"claude_gdrive_integration_created"`

    A Google Drive integration was enabled for the organization.

  - `"claude_gdrive_integration_deleted"`

    A Google Drive integration was disabled for the organization.

  - `"claude_gdrive_integration_updated"`

    A Google Drive integration's configuration was updated.

  - `"claude_github_integration_created"`

    A GitHub integration was enabled for the organization.

  - `"claude_github_integration_deleted"`

    A GitHub integration was disabled for the organization.

  - `"claude_github_integration_updated"`

    A GitHub integration's configuration was updated.

  - `"claude_insights_attribution_setting_updated"`

    An organization admin set the organization's setting that allows Smart Reports to be opened in the rendering that attributes findings to individual, identified members (off: no member can open that rendering). Every write is recorded, so the two values are equal when the setting was written with the value it already had.

  - `"claude_insights_report_archived"`

    A Smart Report was archived, hiding it from the organization's default report list, by an organization admin or by the delegate who ran it (a member the organization allowed to run reports on a limited scope).

  - `"claude_insights_report_attribution_viewed"`

    A Smart Report was viewed or downloaded with its usage findings attributed to individual, identified members of the organization (rather than in the default rendering, which identifies no member), one session it lists was inspected from that attributed rendering, or an organization admin was shown which members one of its recommendations suggests.

  - `"claude_insights_report_deleted"`

    An archived Smart Report was permanently deleted, by an organization admin or by the delegate who ran it (a member the organization allowed to run reports on a limited scope): its document was removed; purge_confirmed says whether it was also removed from the organization's report list.

  - `"claude_insights_report_feedback_submitted"`

    Feedback was submitted on a Smart Report by an organization admin, by the delegate who ran it (a member the organization allowed to run reports on a limited scope), or by a member it was shared with. The event records which report was rated, not the ratings themselves or the member's written comment.

  - `"claude_insights_report_renamed"`

    A Smart Report was renamed, by an organization admin or by the delegate who ran it (a member the organization allowed to run reports on a limited scope).

  - `"claude_insights_report_sharing_updated"`

    An organization admin, or the delegate who ran the report (a member the organization allowed to run reports on a limited scope), changed who a Smart Report is shared with: the organization members who may open the report by link, and whether they may open the rendering that attributes findings to individual members.

  - `"claude_insights_report_template_created"`

    An organization admin saved a new Smart Reports template that reports can be started from.

  - `"claude_insights_report_template_deleted"`

    An organization admin permanently deleted one of the organization's Smart Reports templates; reports already started from it are kept.

  - `"claude_insights_report_template_updated"`

    An organization admin saved changes to one of the organization's Smart Reports templates.

  - `"claude_insights_report_triggered"`

    A Smart Report was triggered by an organization admin, or by a delegate: a member the organization allowed to run reports on a limited scope. A Smart Report is an aggregate analysis of the organization's usage over a date range, optionally scoped to one or more directory groups, to a directory attribute's values, or to product surfaces.

  - `"claude_insights_report_unarchived"`

    An archived Smart Report was restored to the organization's default report list, by an organization admin or by the delegate who ran it (a member the organization allowed to run reports on a limited scope).

  - `"claude_insights_report_viewed"`

    A Smart Report was viewed or downloaded in its default rendering, which identifies no member of the organization (viewing or downloading the rendering that attributes findings to individual members is recorded as a separate activity).

  - `"claude_insights_resource_access_updated"`

    Which directory groups, or which values of one directory attribute, a member may run Smart Reports on (the member's delegated scope) changed: an organization admin set or revoked it, or Smart Reports itself (a system actor) revoked it when the member left the organization.

  - `"claude_organization_settings_updated"`

    Organization settings were updated.

  - `"claude_plugin_archive_accessed"`

    A version archive of a member-owned plugin, containing that member's own files, was downloaded.

  - `"claude_plugin_created"`

    Plugin was created.

  - `"claude_plugin_deleted"`

    Plugin was deleted.

  - `"claude_plugin_disabled"`

    User disabled a plugin for their account.

  - `"claude_plugin_downloaded"`

    The archive of the plugin version a member was served was downloaded to install or update the plugin in one of the member's Claude apps (Claude in the browser, the Claude desktop app, Claude Code, or a cloud session). Recorded when the member explicitly installs, updates or downloads the plugin (user_action), and when a fetch creates the member's install record for the plugin — its first delivery to them, whether a background sync of a plugin distributed to them or their own first install, which then carries both records (first_delivery). A plugin the member enabled in Claude is on the feed as claude_plugin_enabled and its later delivery by a client's background sync is not recorded again; nor are re-syncs, or fetches that only display the plugin's files in the browser.

  - `"claude_plugin_enabled"`

    User enabled a plugin for their account.

  - `"claude_plugin_listed_web_request_sites_accepted"`

    The new sites in a plugin version were accepted for the organization by an admin, so Claude can reach them.

  - `"claude_plugin_replaced"`

    Plugin was replaced.

  - `"claude_plugin_security_scan_completed"`

    A security scan of a plugin completed and produced a verdict.

  - `"claude_plugin_security_scan_override_updated"`

    An administrator allowed a plugin version despite its security scan's verdict, or that allowance was revoked.

  - `"claude_plugin_served_version_updated"`

    A plugin's served version was updated: an administrator or the owner chose a version, a saved or synchronized version became the served version, or an accepted library submission was published into the plugin.

  - `"claude_plugin_updated"`

    Plugin was updated.

  - `"claude_plugin_version_created"`

    A new version of a plugin was created.

  - `"claude_project_archived"`

    A Claude project was archived.

  - `"claude_project_created"`

    A Claude project was created.

  - `"claude_project_deleted"`

    A Claude project was deleted.

  - `"claude_project_document_access_failed"`

    An attempt to access a document in a Claude project failed.

  - `"claude_project_document_bulk_deletion_audit_truncated"`

    A bulk request to delete documents from a Claude project failed with more documents requested than were individually recorded in the audit log.

  - `"claude_project_document_deleted"`

    A document was deleted from a Claude project.

  - `"claude_project_document_deletion_failed"`

    A request to delete a document from a Claude project failed.

  - `"claude_project_document_updated"`

    The content of a document in a Claude project was replaced in place.

  - `"claude_project_document_uploaded"`

    A document was uploaded to a Claude project.

  - `"claude_project_document_viewed"`

    A document in a Claude project was viewed.

  - `"claude_project_file_access_failed"`

    An attempt to access a file in a Claude project failed.

  - `"claude_project_file_bulk_deletion_audit_truncated"`

    A bulk request to delete files from a Claude project failed with more files requested than were individually recorded in the audit log.

  - `"claude_project_file_deleted"`

    A file was deleted from a Claude project.

  - `"claude_project_file_deletion_failed"`

    A request to delete a file from a Claude project failed.

  - `"claude_project_file_uploaded"`

    A file was uploaded to a Claude project.

  - `"claude_project_reported"`

    A Claude project was reported.

  - `"claude_project_sharing_updated"`

    A Claude project's sharing settings were updated.

  - `"claude_project_sync_source_created"`

    A sync source was connected to a Claude project's knowledge base.

  - `"claude_project_sync_source_deleted"`

    A sync source was disconnected from a Claude project's knowledge base.

  - `"claude_project_sync_source_updated"`

    A Claude project sync source's configuration was updated.

  - `"claude_project_tag_key_created"`

    A tag key for Claude projects, such as a cost code, was created.

  - `"claude_project_tag_key_updated"`

    A tag key for Claude projects was archived or made active again, its setting for asking for a value on new projects or for allowing or requiring the key on chats and sessions was changed, or it was switched between accepting any value and accepting only values from its list.

  - `"claude_project_tag_key_values_updated"`

    Values were added to, put back on or archived from the list of values a tag key for Claude projects accepts.

  - `"claude_project_tags_updated"`

    The tags on a Claude project were changed: a value was set or changed for some tag keys, or removed for others.

  - `"claude_project_viewed"`

    A Claude project was viewed.

  - `"claude_published_artifact_deleted"`

    A published artifact was deleted or unpublished — by its creator, by an organization admin, through the Compliance API, or by Anthropic (for example, when it was removed for a policy violation); one artifact can have more than one of these activities, such as when its deletion is retried.

  - `"claude_published_artifact_restored"`

    A published artifact that Anthropic had unpublished was made available again by Anthropic, reversing any `claude_published_artifact_deleted` activity recorded for it.

  - `"claude_pubsec_identity_configured"`

    SAML IdP configuration updated for a public sector organization.

  - `"claude_security_access_token_created"`

    A user created a personal access token for the Claude Security API.

  - `"claude_security_access_token_revoked"`

    A user revoked one of their personal access tokens for the Claude Security API. Some revocations are not recorded, such as those made outside Claude Security.

  - `"claude_security_finding_deleted"`

    A Claude Security finding was permanently deleted by a user.

  - `"claude_security_finding_updated"`

    A Claude Security finding was resolved or reopened by a user, or by an automated Claude Security process (a system actor whose service field names the process).

  - `"claude_security_knowledge_document_created"`

    A knowledge document was created in a Claude Security scan project.

  - `"claude_security_knowledge_document_deleted"`

    A knowledge document was deleted from a Claude Security scan project.

  - `"claude_security_knowledge_document_updated"`

    A Claude Security scan project's knowledge document, such as its threat model, was changed.

  - `"claude_security_knowledge_document_version_restored"`

    An earlier version of a Claude Security scan project's knowledge document, such as its threat model, was written back as the document's newest version.

  - `"claude_security_scan_project_asset_added"`

    A repository was added to a Claude Security scan project.

  - `"claude_security_scan_project_asset_removed"`

    A repository was removed from a Claude Security scan project.

  - `"claude_security_scan_project_asset_updated"`

    A repository's scan settings, such as its branch or directories, were changed in a Claude Security scan project.

  - `"claude_security_scan_project_ownership_transferred"`

    Ownership of a Claude Security scan project was transferred to a member of the organization.

  - `"claude_skill_auto_disabled"`

    A skill that had been turned on for a member automatically was turned off for them automatically, not by the member; reason says why.

  - `"claude_skill_auto_enabled"`

    A skill was turned on for a member automatically, not by the member; trigger gives the cause, such as another member sharing an eligible skill with them.

  - `"claude_skill_created"`

    Skill was created.

    For a skill that works as a plugin, claude_plugin_created is recorded
    instead.

  - `"claude_skill_deleted"`

    Skill was deleted.

    For a skill that works as a plugin, claude_plugin_deleted is recorded
    instead.

  - `"claude_skill_disabled"`

    User disabled a skill for their account.

    For a skill that works as a plugin, claude_plugin_disabled is recorded
    instead.

  - `"claude_skill_downloaded"`

    A member explicitly downloaded a skill's files to their device: the Download action in Claude, a single file saved from the skill viewer, or an install they asked one of their Claude apps for. Background syncs to the Claude apps, viewing a skill in the app and services reading a skill on the member's behalf are not recorded.

  - `"claude_skill_enabled"`

    User enabled a skill for their account.

    For a skill that works as a plugin, claude_plugin_enabled is recorded
    instead.

  - `"claude_skill_replaced"`

    Skill was replaced.

    For a skill that works as a plugin, claude_plugin_version_created is
    recorded instead.

  - `"claude_skill_security_scan_completed"`

    A security scan of a skill completed and produced a verdict.

    For a skill that works as a plugin, claude_plugin_security_scan_completed
    is recorded instead.

  - `"claude_skill_security_scan_override_updated"`

    An administrator allowed a skill version despite its security scan's verdict, or that allowance was revoked.

    For a skill that works as a plugin,
    claude_plugin_security_scan_override_updated is recorded instead.

  - `"claude_skill_served_version_updated"`

    A skill's served version, the version that members get, was updated: an administrator or the owner chose a version, a saved version became the served version, or an accepted library submission was published into the skill. A new version that is served as soon as it is saved may appear only as claude_skill_version_created.

    For a skill that works as a plugin, claude_plugin_served_version_updated is
    recorded instead.

  - `"claude_skill_version_created"`

    A new version of a skill was created.

    For a skill that works as a plugin, claude_plugin_version_created is
    recorded instead.

  - `"claude_survey_closed"`

    An organization admin closed an in-app survey before its end date, ending the collection of responses; a survey that reaches its end date records no event.

  - `"claude_survey_created"`

    An organization admin launched an in-app survey to its chosen audience, opening it immediately or at a scheduled start time.

  - `"claude_survey_deleted"`

    An organization admin permanently deleted a closed in-app survey together with every response collected for it.

  - `"claude_survey_response_submitted"`

    A member submitted their response to an in-app survey run by their organization; the record omits the response content, and a retried submission can produce more than one record for the same response.

  - `"claude_survey_responses_exported"`

    An organization admin downloaded a survey's responses as a CSV file, one row per response with the member's email address (blank if it is no longer available, for example because they left the organization), the groups, department and cost center they were invited through, the product they answered in, the submission time, and their answers.

  - `"claude_user_role_updated"`

    A user's role within the organization was changed, or the user was added to or removed from the organization.

  - `"claude_user_seat_tier_updated"`

    An organization member's seat tier was changed. A null `previous_seat_tier` means the member previously had no seat assigned; a null `current_seat_tier` means the seat was removed.

  - `"claude_user_settings_updated"`

    User updated their personal settings. Only changes to `account_advisor_memory_enabled`, `analysis_tool_enabled`, `artifacts_enabled`, `claude_code_pr_steward_enabled`, `claude_code_pr_steward_instructions`, `claude_code_workflows_enabled`, `cli_op_permissions_enabled`, `conversation_preferences`, `cowork_global_instructions`, `enabled_saffron` (memory, when saved for one organization), `google_calendar_integration_enabled`, `mcp_tools_enabled`, `past_chat_search_enabled` (when saved for one organization) and `web_search_enabled` are recorded; older events may also list other settings. The `previous_value` and `current_value` of `mcp_tools_enabled` can be null or absent, and are always null when `organization_id` is null.

  - `"cli_plugin_exec_policy_updated"`

    Admin set or cleared the per-op permission ceiling for a plugin CLI.

  - `"compliance_api_accessed"`

    Logging event auto-generated for each compliance API request.

  - `"compliance_review_case_responded"`

    A customer's response closed a review case through the Compliance API.

  - `"cowork_session_updated"`

    A Cowork session was updated.

  - `"design_project_artifact_published"`

    A Claude Design project's content was published as a claude.ai artifact, making a snapshot of one of its files viewable outside the project's sharing settings.

  - `"design_project_created"`

    A Claude Design project was created.

  - `"design_project_deleted"`

    A Claude Design project was deleted.

  - `"design_project_member_added"`

    A member was granted access to a Claude Design project.

  - `"design_project_member_removed"`

    A member's access to a Claude Design project was revoked.

  - `"design_project_member_role_updated"`

    A Claude Design project member's role was changed.

  - `"design_project_published"`

    A Claude Design template or design system was published, making it discoverable by everyone in its organization.

  - `"design_project_sharing_updated"`

    A Claude Design project's link-sharing settings were changed — who the project's link works for, and what people opening it through the link may do. Access granted to individual members is reported separately (see design_project_member_added).

  - `"design_project_statement_accepted"`

    A member at a HIPAA organization chose to move Claude Design projects to claude.ai artifacts after being shown a statement about the move.

  - `"design_project_unpublished"`

    A Claude Design template or design system was unpublished, removing it from its organization's shared gallery.

  - `"design_project_updated"`

    A Claude Design project's metadata was updated.

  - `"design_project_version_restored"`

    A Claude Design project's working tree was rolled back to a previously saved version, replacing its current files with that version's files.

  - `"design_project_viewed"`

    A Claude Design project's content was read. The surface field records which kind of read — a project open, a full-content read, a single-file read, a saved-version read, or an export request. The actor is the reader.

    This activity type is retired: project content reads are no longer
    recorded. Events of this type may still appear in feeds for reads that
    occurred while it was active.

  - `"design_systems_migration_started"`

    A member started a migration run that publishes Claude Design projects, of the types listed in project_types, as claude.ai artifacts.

  - `"design_systems_migration_stop_requested"`

    A member asked to stop a migration of Claude Design projects to claude.ai artifacts before it ended: from then on the migration starts publishing no further projects and does not interrupt any it is already publishing. Only an accepted request is recorded, and at most one for each migration.

  - `"desktop_extension_allowlisted"`

    A desktop extension was added to an org's allowlist.

  - `"desktop_extension_blocklisted"`

    A desktop extension was added to the global blocklist.

  - `"desktop_extension_deleted"`

    A desktop extension was deleted, either globally by an admin or org-scoped by an org owner.

  - `"desktop_extension_removed_from_allowlist"`

    A desktop extension was removed from an org's allowlist.

  - `"desktop_extension_unblocked"`

    A desktop extension was removed from the global blocklist.

  - `"desktop_extension_uploaded"`

    A desktop extension was uploaded, either globally by an admin or org-scoped by an org owner.

  - `"desktop_extension_version_uploaded"`

    A new version of an existing org-owned desktop extension was uploaded.

  - `"domain_claim_cancelled"`

    A pending domain claim was cancelled before it took effect, so the personal accounts on the claimed domains will no longer be migrated or deactivated at its deadline.

  - `"domain_claim_deadline_updated"`

    The migration deadline of a pending domain claim was moved to a later or an earlier date by Anthropic staff or an automated process.

  - `"domain_claim_initiated"`

    Domain capture claim initiated over personal accounts on verified domains.

  - `"end_user_invite_requested"`

    Non-admin member submitted an invite request for a new org member.

  - `"environment_archived"`

    An environment was archived.

  - `"environment_created"`

    An environment was created.

  - `"environment_deleted"`

    An environment was deleted.

  - `"environment_token_minted"`

    An environment access token, which the Claude Console calls an environment key, was generated.

  - `"environment_token_revoked"`

    An environment access token, which the Claude Console calls an environment key, was revoked.

  - `"environment_updated"`

    An environment was updated.

  - `"extra_usage_billing_enabled"`

    Usage credit billing was enabled for an organization.

  - `"extra_usage_credit_granted"`

    A promotional usage credit grant was claimed.

  - `"extra_usage_spend_limit_created"`

    Usage credit spend limit was created.

  - `"extra_usage_spend_limit_deleted"`

    Usage credit spend limit was deleted.

  - `"extra_usage_spend_limit_increase_request_approved"`

    A usage credit spend limit increase request was approved.

  - `"extra_usage_spend_limit_increase_request_denied"`

    A usage credit spend limit increase request was denied.

  - `"extra_usage_spend_limit_updated"`

    Usage credit spend limit was updated.

  - `"ghe_configuration_created"`

    Admin created a GHE configuration.

  - `"ghe_configuration_deleted"`

    Admin deleted a GHE configuration.

  - `"ghe_configuration_updated"`

    Admin updated a GHE configuration. Previous/new field pairs are recorded only for settings that changed in the update; secret credentials are never recorded, only whether they were replaced.

  - `"ghe_user_connected"`

    User connected to a GHE instance.

  - `"ghe_user_disconnected"`

    User disconnected from a GHE instance.

  - `"ghe_webhook_signature_invalid"`

    Webhook signature validation failed.

  - `"github_app_installation_linked"`

    An installation of the Claude GitHub App or the Claude Approvals GitHub App (a GitHub organization or user account where the App is installed) was linked to the organization, letting the organization's Claude Code features act on that GitHub account's repositories through it.

  - `"github_app_installation_unlinked"`

    An installation of the Claude GitHub App or the Claude Approvals GitHub App was unlinked from the organization, so the organization's Claude Code features can no longer act on that GitHub account's repositories through it.

  - `"github_app_link_allowlist_updated"`

    The organization's allowlist of GitHub accounts for the Claude GitHub App was turned on or off, or the accounts on it were changed.

  - `"github_token_import"`

    A user attempted to import a personal GitHub access token for use with Claude Code. The `result` field indicates the outcome of the import (imported, rejected, or failed).

  - `"gitlab_configuration_created"`

    An organization admin created a self-managed GitLab configuration for syncing plugin marketplaces.

  - `"gitlab_configuration_deleted"`

    An organization admin deleted a self-managed GitLab configuration.

  - `"gitlab_configuration_updated"`

    An organization admin updated a self-managed GitLab configuration. Previous/new field pairs are recorded only for settings that changed in the update; secret credentials are never recorded, only whether they were replaced.

  - `"group_created"`

    A group was created (RBAC admin or SCIM provisioning).

  - `"group_deleted"`

    A group was deleted (RBAC admin or SCIM provisioning).

  - `"group_list_viewed"`

    Admin viewed the list of RBAC groups.

  - `"group_member_added"`

    One or more members were added to a group.

  - `"group_member_addition_failed"`

    A request to add members to a group failed. Some of the requested members may have been added before the failure.

  - `"group_member_list_viewed"`

    Admin viewed the members of an RBAC group.

  - `"group_member_removal_failed"`

    A request to remove members from a group failed. Some of the requested members may have been removed before the failure.

  - `"group_member_removed"`

    One or more members were removed from a group.

  - `"group_project_shares_revoked"`

    An RBAC group's project shares in one organization were revoked in bulk.

  - `"group_skill_shares_revoked"`

    An RBAC group's skill shares in one organization were revoked in bulk.

  - `"group_updated"`

    A group was updated (RBAC admin or SCIM provisioning).

  - `"group_viewed"`

    A group was viewed.

  - `"group_visibility_updated"`

    An RBAC group's visibility policy was updated.

  - `"inference_hooks_circuit_breaker_tripped"`

    The organization's Inference hooks circuit breaker tripped automatically: calls to the organization's Inference hooks endpoint crossed a failure threshold, and inspection was suspended to protect live traffic. While tripped, requests are handled according to the organization's failure handling setting — allowed through uninspected (fail open) or rejected (fail closed) — and no per-request Inference hooks activities are recorded. Inspection turns back on by itself once the organization's Inference hooks endpoint returns a valid allow or deny answer to Anthropic's test request again, at least 3 minutes after the trip. An administrator can also end the tripped state by re-enabling Inference hooks inspection. If an administrator saves the Inference hooks settings after the trip (even without changing anything) or generates a new signing secret, inspection no longer turns back on by itself and stays off until an administrator re-enables it.

  - `"inference_hooks_config_deleted"`

    Inference hooks configuration was removed for the organization.

  - `"inference_hooks_config_updated"`

    Inference hooks configuration was created or updated for the organization.

  - `"inference_hooks_request_denied"`

    Inference hooks inspection denied a request. The request was blocked.

  - `"inference_hooks_request_failed_open"`

    A request proceeded without Inference hooks inspection because a verdict could not be obtained and the organization's Inference hooks configuration is set to fail open.

  - `"inference_hooks_signing_secret_generated"`

    A request signing secret was generated for the organization's Inference hooks configuration.

  - `"integration_user_connected"`

    User connected to an integration.

  - `"integration_user_disconnected"`

    User disconnected from an integration.

  - `"invoice_collection_method_updated"`

    Invoice collection method was changed.

  - `"lti_launch_initiated"`

    LTI launch was initiated.

  - `"lti_launch_success"`

    LTI launch completed successfully.

  - `"lti_platform_created"`

    Anthropic staff created an LTI platform integration on behalf of an org.

  - `"lti_platform_updated"`

    Anthropic staff updated an LTI platform integration on behalf of an org.

  - `"magic_link_login_failed"`

    A magic link sign-in attempt failed.

  - `"magic_link_login_initiated"`

    A user requested a magic link sign-in email.

  - `"magic_link_login_succeeded"`

    A user successfully signed in with a magic link email.

  - `"managed_organization_setup_completed"`

    Managed (AWS Marketplace) organization setup was completed.

  - `"marketplace_created"`

    Admin created an organization marketplace.

  - `"marketplace_deleted"`

    Admin deleted an organization marketplace.

  - `"marketplace_manager_role_assigned"`

    Admin allowed an RBAC custom role to manage an organization plugin marketplace.

  - `"marketplace_manager_role_unassigned"`

    Admin stopped an RBAC custom role from managing an organization plugin marketplace.

  - `"marketplace_updated"`

    Admin updated an organization marketplace.

  - `"marketplace_webhook_deleted"`

    Admin removed the GitHub push webhook for a marketplace.

  - `"marketplace_webhook_provisioned"`

    Admin provisioned a GitHub push webhook for a marketplace.

  - `"mcp_directory_server_created"`

    The organization created a draft MCP directory listing.

  - `"mcp_directory_server_deleted"`

    The organization deleted its MCP directory listing.

  - `"mcp_directory_server_published"`

    The organization published its approved MCP directory listing.

  - `"mcp_directory_server_updated"`

    The organization changed its MCP directory listing.

  - `"mcp_server_created"`

    An MCP server was added to the organization.

  - `"mcp_server_deleted"`

    An MCP server was removed from the organization.

  - `"mcp_server_managed_auth_issuer_registered"`

    An administrator asked an MCP server's authorization server to trust an identity issuer for the organization's enterprise managed authorization (auto-connect); the event is recorded whether the server accepted the request, refused it or gave no clear answer. Most attempts that ended before Claude tried to send the request, for example because the administrator declined at the authorization server's sign-in page, are not recorded, and rarely an attempt that got further may also go unrecorded.

  - `"mcp_server_managed_auth_token_exchanged"`

    A user attempted to obtain an access token for an MCP server via enterprise managed authorization (auto-connect). This event reports the outcomes of attempted token exchanges. Repeated failures with the same cause may be reported once until the cause changes, and requests refused before a token exchange is attempted are not reported, except the "connector_scope_not_granted" and "identity_assertion_refused" failures described under error_type.

  - `"mcp_server_managed_auth_updated"`

    An MCP server's enterprise managed authorization (auto-connect) settings were set, changed, or cleared, including when they were supplied while the server was being added or edited. Fields without a "previous_" prefix describe the settings after the change and are null when the server has no managed authorization settings afterwards; "previous_" fields describe the settings before the change and are null when the server had none before (always the case for a newly added server).

  - `"mcp_server_updated"`

    An MCP server's configuration was updated.

  - `"mcp_tool_policy_updated"`

    The permission restriction for an MCP tool was set or cleared.

  - `"meeting_assistant_access_failed"`

    A request to start or stop the Claude Meetings assistant was refused.

  - `"meeting_assistant_started"`

    The Claude Meetings assistant was started for a meeting on a member's behalf, to join as a separate participant and write its notes to a Claude project.

  - `"meeting_assistant_stopped"`

    The Claude Meetings assistant was stopped by a member or by the service.

  - `"meeting_assistant_updated"`

    The Claude Meetings assistant joined a meeting, did not join it or left it, was asked to pause or resume, or was told whether to treat an external guest as a colleague in the meeting.

  - `"meeting_notes_distributed"`

    The Claude Meetings assistant's notes of a meeting were distributed after the meeting, or could not be.

  - `"meeting_trusted_guest_added"`

    A member added an external guest to their list of trusted guests for meetings.

  - `"meeting_trusted_guest_removed"`

    A member removed an external guest from their list of trusted guests for meetings.

  - `"org_analytics_api_capability_updated"`

    Organization analytics_api capability was enabled or disabled.

  - `"org_ban_appeal_submitted"`

    A member asked Anthropic to review a ban on the organization.

  - `"org_bulk_delete_initiated"`

    Organization bulk deletion was initiated.

  - `"org_capability_grant_added"`

    A capability grant was added to a workspace, a role, or a cloud account linked in the Verification Portal.

  - `"org_capability_grant_removed"`

    A capability grant was removed from a workspace, a role, or a cloud account linked in the Verification Portal.

  - `"org_chat_cowork_unified_disabled"`

    The organization's setting for the unified Chat and Cowork experience was turned off.

  - `"org_chat_cowork_unified_enabled"`

    The organization's setting for the unified Chat and Cowork experience was turned on.

  - `"org_claude_code_data_sharing_disabled"`

    Organization Claude Code data sharing was disabled.

  - `"org_claude_code_data_sharing_enabled"`

    Organization Claude Code data sharing was enabled.

  - `"org_claude_code_desktop_disabled"`

    Organization Claude Code Desktop was disabled.

  - `"org_claude_code_desktop_enabled"`

    Organization Claude Code Desktop was enabled.

  - `"org_claude_code_managed_settings_assignment_deactivated"`

    A group with an assigned Claude Code managed-settings profile was deleted, so the profile no longer applies through that group.

  - `"org_claude_code_managed_settings_assignments_updated"`

    The organization's Claude Code group-based managed-settings assignment list was replaced: the ranked mapping of user groups to settings profiles, and the optional catch-all profile for users in no listed group.

  - `"org_claude_code_managed_settings_mode_updated"`

    The organization's Claude Code managed-settings serving mode was switched between the single organization-wide settings document and group-based profiles.

  - `"org_claude_code_managed_settings_profile_created"`

    A Claude Code managed-settings profile was created for the organization. Profile contents are referenced by identifier and version; the settings document itself is not part of the activity record.

  - `"org_claude_code_managed_settings_profile_deleted"`

    A Claude Code managed-settings profile was deleted.

  - `"org_claude_code_managed_settings_profile_updated"`

    A Claude Code managed-settings profile was updated (renamed, or its settings document replaced). Profile contents are referenced by identifier and version; the settings document itself is not part of the activity record.

  - `"org_claude_code_zero_data_retention_disabled"`

    A primary owner disabled zero data retention for Claude Code, so Claude Code content is retained according to the organization's data retention settings.

  - `"org_compliance_api_settings_updated"`

    Organization compliance API settings were updated.

  - `"org_connector_domain_guard_updated"`

    Enterprise admin changed whether connectors are restricted to verified domains.

  - `"org_cowork_act_without_asking_mode_disabled"`

    The "Act without asking" mode in Cowork was disabled for the organization, so members can no longer let Claude act without asking for approval.

  - `"org_cowork_act_without_asking_mode_enabled"`

    The "Act without asking" mode in Cowork was enabled for the organization, allowing members to let Claude act without asking for approval.

  - `"org_cowork_agent_disabled"`

    Organization Cowork Agent was disabled.

  - `"org_cowork_agent_enabled"`

    Organization Cowork Agent was enabled.

  - `"org_cowork_auto_mode_disabled"`

    The "Auto" permission mode in Cowork was disabled for the organization, so members can no longer let Claude approve its own actions after a safety check.

  - `"org_cowork_auto_mode_enabled"`

    The "Auto" permission mode in Cowork was enabled for the organization, allowing members to let Claude approve its own actions after a safety check.

  - `"org_cowork_browser_pane_disabled"`

    The in-app browser in Cowork was disabled for the organization, so Claude can no longer open or use websites in a browser pane during members' Cowork sessions.

  - `"org_cowork_browser_pane_enabled"`

    The in-app browser in Cowork was enabled for the organization, letting Claude open and use websites in a browser pane during members' Cowork sessions.

  - `"org_cowork_disabled"`

    Organization cowork was disabled.

  - `"org_cowork_enabled"`

    Organization cowork was enabled.

  - `"org_cowork_mcp_always_allow_disabled"`

    The "Always allow" option for connector tools in Cowork was disabled for the organization, so each use of a connector tool that can make changes requires approval. Read-only connector tools are not affected by this setting.

  - `"org_cowork_mcp_always_allow_enabled"`

    The "Always allow" option for connector tools in Cowork was enabled for the organization, letting members approve a connector tool that can make changes once and allow its later uses automatically. Read-only connector tools are not affected by this setting.

  - `"org_cowork_otlp_settings_updated"`

    The organization's Cowork OpenTelemetry monitoring export settings were updated.

  - `"org_cowork_remote_disabled"`

    Running Cowork in the cloud was disabled for the organization, so members can no longer run Cowork sessions in Anthropic-hosted remote environments.

  - `"org_cowork_remote_enabled"`

    Running Cowork in the cloud was enabled for the organization, allowing members to run Cowork sessions in Anthropic-hosted remote environments.

  - `"org_creation_blocked"`

    Organization creation was blocked.

  - `"org_data_export_accessed"`

    Organization data export file was accessed/downloaded via signed URL.

  - `"org_data_export_completed"`

    Organization data export was completed.

  - `"org_data_export_started"`

    Organization data export was started.

  - `"org_data_residency_updated"`

    The organization's inference data residency settings were updated.

  - `"org_deleted_via_bulk"`

    Organization was deleted via bulk operation.

  - `"org_deletion_requested"`

    Organization deletion was requested.

  - `"org_directory_resync_completed"`

    Organization directory resync completed successfully.

  - `"org_directory_resync_failed"`

    Organization directory resync failed.

  - `"org_directory_resync_started"`

    Organization directory resync was started asynchronously.

  - `"org_directory_sync_activated"`

    Organization directory sync was activated.

  - `"org_directory_sync_add_initiated"`

    Organization directory sync setup was initiated.

  - `"org_directory_sync_deleted"`

    Organization directory sync was deleted.

  - `"org_discoverability_disabled"`

    Admin disabled organization discoverability.

  - `"org_discoverability_enabled"`

    Admin enabled organization discoverability.

  - `"org_discoverability_settings_updated"`

    Admin updated organization discoverability settings.

  - `"org_domain_add_initiated"`

    Organization domain verification was initiated.

  - `"org_domain_removed"`

    Organization domain was removed.

  - `"org_domain_sso_enforcement_updated"`

    A verified domain's single sign-on requirement changed, per surface.

  - `"org_domain_sso_routing_updated"`

    A verified domain's single sign-on routing was saved or changed. Lists the identity provider connections the domain's users sign in through before and after; the two lists are the same when a save changed nothing.

  - `"org_domain_verified"`

    Organization domain was verified.

  - `"org_entra_tenant_linked"`

    A Microsoft Entra tenant was linked to the organization.

  - `"org_entra_tenant_unlinked"`

    A Microsoft Entra tenant was unlinked from the organization.

  - `"org_external_key_created"`

    A CMEK external key config was created.

  - `"org_external_key_deleted"`

    A CMEK external key config was deleted.

  - `"org_external_key_updated"`

    A CMEK external key config was updated.

  - `"org_external_key_validated"`

    A CMEK external key config was validated against the customer's KMS.

  - `"org_external_storage_activated"`

    An organization activated its External Storage after the storage passed verification.

  - `"org_external_storage_created"`

    An organization registered a storage bucket it owns as External Storage.

  - `"org_external_storage_deleted"`

    An organization deleted its External Storage.

  - `"org_external_storage_draining"`

    External Storage began draining: the workspace update or archive that detached it left no workspace using it. Once that detach takes effect, no new data goes to the storage's bucket; the data already in the bucket is kept until it expires.

  - `"org_external_storage_updated"`

    An organization updated its External Storage.

  - `"org_hipaa_artifacts_terms_accepted"`

    An owner of the organization accepted the terms for using artifacts with the HIPAA configuration enabled.

  - `"org_hipaa_claude_code_cowork_restrictions_deferred"`

    The HIPAA configuration for Claude Code (local mode) and Cowork (local mode) was left off for the organization when the configuration launched, and stays off until it is applied.

  - `"org_hipaa_claude_code_cowork_restrictions_enabled"`

    The HIPAA configuration was applied to Claude Code (local mode) and Cowork (local mode) for the organization.

  - `"org_hipaa_full_configuration_enabled"`

    The unified HIPAA configuration, which extends the HIPAA configuration to unified Claude, Claude Code cloud sessions and other cloud features, was enabled for the organization.

  - `"org_hipaa_self_serve_enabled"`

    A primary owner accepted the Business Associate Agreement and enabled the HIPAA configuration for the organization through the self-serve flow.

  - `"org_idp_connection_created"`

    An identity provider connection was added to the parent organization.

  - `"org_idp_connection_deleted"`

    An identity provider connection was removed from the parent organization, along with the settings that referenced it.

  - `"org_idp_connection_updated"`

    An identity provider connection's settings were changed.

  - `"org_invite_link_disabled"`

    Organization invite link was disabled.

  - `"org_invite_link_generated"`

    Organization invite link was generated.

  - `"org_invite_link_regenerated"`

    Organization invite link was regenerated (previous link invalidated).

  - `"org_invite_viewed"`

    An organization invite was viewed.

  - `"org_invites_listed"`

    Organization invites were listed.

  - `"org_ip_restriction_created"`

    Organization IP restriction was created.

  - `"org_ip_restriction_deleted"`

    Organization IP restriction was deleted.

  - `"org_ip_restriction_updated"`

    Organization IP restriction was updated.

  - `"org_join_proposal_decided"`

    Approve or reject decision on a parent-org join proposal.

  - `"org_join_request_approved"`

    Admin approved a join request.

  - `"org_join_request_created"`

    User requested to join an organization.

  - `"org_join_request_dismissed"`

    Admin dismissed a join request.

  - `"org_join_request_instant_approved"`

    Join request was instantly approved.

  - `"org_join_requests_bulk_dismissed"`

    Admin bulk-dismissed join requests.

  - `"org_library_submission_created"`

    A member submitted one of their own skills or plugins for publication into the organization library.

  - `"org_library_submission_resolved"`

    A member's submission of a skill or plugin to the organization library was accepted or denied, or an accepted one finished publishing.

  - `"org_library_submission_withdrawn"`

    A pending submission to the organization library was withdrawn before any reviewer decided on it.

  - `"org_magic_link_second_factor_toggled"`

    Organization magic link second factor was toggled.

  - `"org_member_avatar_removed"`

    An administrator removed another member's profile picture.

  - `"org_member_invites_disabled"`

    Admin disabled member invites for the organization.

  - `"org_member_invites_enabled"`

    Admin enabled member invites for the organization.

  - `"org_members_exported"`

    Organization members list was exported as CSV.

  - `"org_model_default_updated"`

    An organization or role default model setting was changed by an administrator.

  - `"org_model_low_agentic_mode_updated"`

    An administrator turned efficient mode for unified Chat and Cowork on or off for an organization or a role.

  - `"org_model_router_updated"`

    An administrator turned the model router for unified Chat and Cowork on or off for an organization or a role.

  - `"org_office_agents_otlp_settings_updated"`

    The organization's Office agents OpenTelemetry monitoring export settings were updated.

  - `"org_parent_join_proposal_created"`

    Organization parent join proposal was created.

  - `"org_parent_search_performed"`

    Organization parent search was performed.

  - `"org_product_data_deletion_requested"`

    Deletion of a product's data for all members of the organization was requested.

  - `"org_purview_sensitivity_label_updated"`

    A Microsoft Purview sensitivity label was added to or removed from the organization's list of blocked labels.

  - `"org_security_control_attestation_updated"`

    The organization's attestation for a security control was recorded, changed, renewed or cleared by an administrator, or was ended automatically.

  - `"org_sso_add_initiated"`

    Organization SSO setup was initiated.

  - `"org_sso_connection_activated"`

    Organization SSO connection was activated.

  - `"org_sso_connection_deactivated"`

    Organization SSO connection was deactivated.

  - `"org_sso_connection_deleted"`

    Organization SSO connection was deleted.

  - `"org_sso_group_role_mappings_updated"`

    Organization SSO group role mappings were updated.

  - `"org_sso_provisioning_mode_changed"`

    Organization SSO provisioning mode was changed.

  - `"org_sso_scim_welcome_email_toggled"`

    Organization SCIM-provisioned welcome email was toggled.

  - `"org_sso_seat_tier_assignment_toggled"`

    Organization SSO seat tier assignment was toggled.

  - `"org_sso_seat_tier_mappings_updated"`

    Organization SSO seat tier mappings were updated.

  - `"org_sso_toggled"`

    Organization SSO was toggled on or off.

  - `"org_sync_deleting_synchronized_files_started"`

    Organization started deleting synchronized files.

  - `"org_sync_synchronized_files_deleted"`

    Organization synchronized files were deleted.

  - `"org_taint_added"`

    A compliance marker (taint) was added to an organization, for example the marker that records its HIPAA configuration.

  - `"org_taint_removed"`

    A compliance marker (taint) was removed from an organization.

  - `"org_user_deleted"`

    User was removed from organization.

  - `"org_user_invite_accepted"`

    Organization user invite was accepted.

  - `"org_user_invite_deleted"`

    Organization user invite was deleted.

  - `"org_user_invite_re_sent"`

    Organization user invite was re-sent.

  - `"org_user_invite_rejected"`

    Organization user invite was rejected.

  - `"org_user_invite_sent"`

    Organization user invite was sent.

  - `"org_user_left"`

    User removed themselves from organization.

  - `"org_user_shares_retained"`

    A member left or was removed from the organization while projects, skills, plugins, or chats they had shared were still shared, and those shares were kept.

  - `"org_user_trusted_devices_revoked"`

    An organization admin revoked a member's trusted devices and signed the member out of all active sessions.

  - `"org_user_viewed"`

    An organization user was viewed.

  - `"org_users_listed"`

    Organization users were listed.

  - `"org_warning_appeal_submitted"`

    A member sent Anthropic a request to review a usage policy warning.

  - `"org_work_across_apps_disabled"`

    The organization's "Let Claude work across apps" setting was turned off.

  - `"org_work_across_apps_enabled"`

    The organization's "Let Claude work across apps" setting was turned on.

  - `"org_workspace_policy_updated"`

    An organization updated its Workspace Policy. Each member is included only when the organization is enabled for it.

  - `"organization_address_updated"`

    The organization's billing or shipping address was updated.

  - `"organization_icon_deleted"`

    Organization's custom icon deleted.

  - `"organization_icon_updated"`

    Organization's custom icon uploaded or replaced.

  - `"owned_projects_access_restored"`

    Access to owned projects was restored.

  - `"parent_organization_centralized_management_enrolled"`

    A parent organization was enrolled in centralized management.

  - `"parent_organization_centralized_management_organization_updated"`

    An organization's approval of its parent organization's Centralized Management setup changed, or its administrators were reminded to approve.

  - `"parent_organization_centralized_management_setup_updated"`

    The Centralized Management setup of a parent organization changed: it was started or abandoned, its proposed administrators changed, its remaining organizations were force approved, or it completed.

  - `"parent_organization_centralized_management_unenrolled"`

    A parent organization was unenrolled from centralized management.

  - `"parent_organization_child_attached"`

    An organization was attached to a parent organization.

  - `"parent_organization_child_detached"`

    An organization was detached from its parent organization.

  - `"parent_organization_member_removed"`

    A parent-organization admin role was removed from a user.

  - `"parent_organization_member_updated"`

    A parent-organization admin role was granted or changed for a user.

  - `"parent_organization_settings_updated"`

    Parent organization settings were updated.

  - `"payment_method_removed"`

    A saved payment method was removed from the organization.

  - `"payment_method_updated"`

    The organization's default payment method was updated.

  - `"pending_share_created"`

    A pending share of a project or skill was created for an email address that is not yet an organization member.

  - `"pending_share_revoked"`

    A pending share of a project or skill was revoked before the invitee joined the organization.

  - `"phone_code_sent"`

    User requested a phone verification code.

  - `"phone_code_verified"`

    User successfully verified their phone code.

  - `"platform_agent_archived"`

    An agent was archived on the API platform.

  - `"platform_agent_created"`

    An agent was created on the API platform.

  - `"platform_agent_deleted"`

    An agent was deleted from the API platform.

  - `"platform_agent_deployment_archived"`

    An agent deployment was archived on the API platform.

  - `"platform_agent_deployment_created"`

    An agent deployment was created on the API platform.

  - `"platform_agent_deployment_deleted"`

    An agent deployment was deleted from the API platform.

  - `"platform_agent_deployment_paused"`

    An agent deployment was paused on the API platform.

  - `"platform_agent_deployment_run_triggered"`

    An agent deployment was run on demand on the API platform.

  - `"platform_agent_deployment_unpaused"`

    An agent deployment was resumed on the API platform.

  - `"platform_agent_deployment_updated"`

    An agent deployment was updated on the API platform.

  - `"platform_agent_session_archived"`

    An agent session was archived on the API platform.

  - `"platform_agent_session_created"`

    An agent session was created on the API platform.

  - `"platform_agent_session_deleted"`

    An agent session was deleted from the API platform.

  - `"platform_agent_session_resource_added"`

    A resource was attached to an agent session.

  - `"platform_agent_session_resource_deleted"`

    A resource attached to an agent session was removed.

  - `"platform_agent_session_resource_updated"`

    A resource attached to an agent session was updated.

  - `"platform_agent_session_thread_archived"`

    A thread within an agent session was archived.

  - `"platform_agent_session_updated"`

    An agent session was updated on the API platform.

  - `"platform_agent_updated"`

    An agent was updated on the API platform.

  - `"platform_api_key_created"`

    An API key was created.

  - `"platform_api_key_updated"`

    An API key was updated.

  - `"platform_app_attest_authentication"`

    An attested mobile device attempted to exchange an Apple App Attest assertion for Anthropic API credentials.

  - `"platform_billing_upgraded_to_prepaid"`

    The organization's API billing was upgraded to the prepaid plan.

  - `"platform_clearance_workspace_grant_request_cleared"`

    A workspace's clearance grant request was removed.

  - `"platform_clearance_workspace_grant_request_set"`

    A workspace's clearance grant request was created or updated.

  - `"platform_clearance_workspace_program_request_cleared"`

    A workspace's clearance program assignment was removed.

  - `"platform_clearance_workspace_program_request_set"`

    A workspace's clearance program assignment was created or updated.

  - `"platform_cost_report_viewed"`

    The cost report was viewed.

  - `"platform_dream_archived"`

    A Dream (asynchronous memory-consolidation job) was archived.

  - `"platform_dream_cancelled"`

    A Dream (asynchronous memory-consolidation job) was cancelled before it completed.

  - `"platform_dream_created"`

    A Dream (asynchronous memory-consolidation job) was created.

  - `"platform_federated_authentication"`

    A federated workload identity attempted to exchange an OIDC token for Anthropic API credentials, or an OAuth app attempted to authenticate with a token from its identity provider.

  - `"platform_federation_issuer_archived"`

    An OIDC federation issuer was archived.

  - `"platform_federation_issuer_created"`

    An OIDC federation issuer was created, registering an external identity provider that federation rules can trust for workload authentication.

  - `"platform_federation_issuer_updated"`

    An OIDC federation issuer was updated.

  - `"platform_federation_rule_archived"`

    An OIDC federation rule was archived.

  - `"platform_federation_rule_created"`

    An OIDC federation rule was created, allowing tokens from a federation issuer to authenticate as a service account, a user or an OAuth app. Rules may additionally match on token claims or a condition expression, which are not included in this event.

  - `"platform_federation_rule_updated"`

    An OIDC federation rule was updated.

  - `"platform_federation_rule_workspace_added"`

    A federation rule was enabled for a workspace.

  - `"platform_federation_rule_workspace_removed"`

    A federation rule was disabled for a workspace.

  - `"platform_file_content_downloaded"`

    Activity logged when file content is downloaded via GET /v1/files/{file_id}/content.

  - `"platform_file_deleted"`

    Activity logged when a file is deleted via DELETE /v1/files/{file_id}.

  - `"platform_file_uploaded"`

    Activity logged when a file is uploaded via POST /v1/files.

  - `"platform_google_managed_project_data_controls_updated"`

    The Google-managed data controls of a Google Cloud project were updated.

  - `"platform_memory_created"`

    An agent memory document was created.

  - `"platform_memory_deleted"`

    An agent memory document was deleted.

  - `"platform_memory_store_archived"`

    An agent memory store was archived. Archived stores reject new memory writes and cannot be attached to new sessions; deletion and redaction remain permitted for privacy scrubbing.

  - `"platform_memory_store_created"`

    An agent memory store was created.

  - `"platform_memory_store_deleted"`

    An agent memory store was deleted. Memory content removal may complete asynchronously for very large stores.

  - `"platform_memory_store_updated"`

    An agent memory store's name, description, or metadata was updated.

  - `"platform_memory_updated"`

    An agent memory document's content or path was updated.

  - `"platform_memory_version_redacted"`

    A historical version of an agent memory document was redacted. Redaction scrubs the stored content of a specific version while preserving the version's existence in the history.

  - `"platform_message_batch_deleted"`

    A Message Batch, with its results, was deleted via DELETE /v1/messages/batches/{message_batch_id}.

  - `"platform_oauth_app_client_secret_created"`

    A client secret was created for an OAuth app, so the app can authenticate with it.

  - `"platform_oauth_app_client_secret_revoked"`

    A client secret of an OAuth app was revoked, so the app can no longer authenticate with it.

  - `"platform_oauth_app_created"`

    An OAuth app was created.

  - `"platform_oauth_app_revoked"`

    An OAuth app was revoked.

  - `"platform_oauth_app_updated"`

    An OAuth app was updated.

  - `"platform_oauth_connection_granted"`

    A member of the organization approved an OAuth app's request to connect, creating a new OAuth connection.

  - `"platform_oauth_connection_revoked"`

    An OAuth connection, the consent given to an OAuth app, was revoked, so the app can no longer get new tokens through it. Not every revocation is recorded. One by the app, or by the organization that registered the app, is recorded, if at all, only in that organization.

  - `"platform_organization_created"`

    An owner of the organization created a Claude Console organization under the same parent organization.

  - `"platform_plugin_directory_submission_created"`

    A plugin directory submission was created on the API platform. A plugin directory submission is a request to list a plugin in the public plugin directory.

  - `"platform_plugin_directory_submission_deleted"`

    A plugin directory submission was deleted on the API platform.

  - `"platform_plugin_directory_submission_updated"`

    A plugin directory submission was updated on the API platform.

  - `"platform_prepaid_credits_purchased"`

    Prepaid credits were purchased for the organization.

  - `"platform_service_account_archived"`

    A service account was archived.

  - `"platform_service_account_created"`

    A service account was created.

  - `"platform_service_account_updated"`

    A service account was updated.

  - `"platform_service_account_workspace_member_added"`

    A service account was added as a member of a workspace.

  - `"platform_service_account_workspace_member_removed"`

    A service account was removed from a workspace.

  - `"platform_service_account_workspace_member_updated"`

    A service account's workspace membership role was updated.

  - `"platform_signing_key_created"`

    Activity logged when a new request-signing key is registered for the org.

  - `"platform_signing_key_deleted"`

    Activity logged when a signing key is permanently deleted.

  - `"platform_signing_key_rotated"`

    Activity logged when an in-memory signing key is rotated.

  - `"platform_skill_version_content_downloaded"`

    The content of a skill version was downloaded through the Skills API.

  - `"platform_skill_version_created"`

    Activity logged when a skill version is created via POST /v1/skills/{skill_id}/versions.

  - `"platform_skill_version_deleted"`

    Activity logged when a skill version is deleted via DELETE /v1/skills/{skill_id}/versions/{version}.

  - `"platform_spend_limit_alert_emails_updated"`

    Spend limit alert email addresses and role targets were updated for an org.

  - `"platform_spend_limit_created"`

    An org-level fixed-dollar spend limit was created.

  - `"platform_spend_limit_deleted"`

    An org-level spend limit was removed.

  - `"platform_spend_limit_updated"`

    The amount of an org-level spend limit was changed, or the limit was snoozed or its snooze was removed.

  - `"platform_telemetry_destination_auto_disabled"`

    A telemetry destination was disabled automatically after deliveries to it failed, so no telemetry is sent to it until an administrator enables it again.

  - `"platform_telemetry_destination_created"`

    A telemetry destination was registered for the organization.

  - `"platform_telemetry_destination_deleted"`

    A telemetry destination was deleted.

  - `"platform_telemetry_destination_updated"`

    A telemetry destination's configuration was updated. State changes and changes of its workspace scope (the type, or the list through an update's workspace_ids) are included; the workspaces an update took off or put on the list are also recorded as workspace_removed and workspace_added activities. Previous and current values are recorded only for the endpoint URL, the traces URL, the content mode and the workspaces type.

  - `"platform_telemetry_destination_workspace_added"`

    A workspace was added to the workspace list of a telemetry destination. When the list type is "include", the destination starts to receive the spans of that workspace; when it is "exclude", the destination stops receiving them.

  - `"platform_telemetry_destination_workspace_removed"`

    A workspace was removed from the workspace list of a telemetry destination, by a change to the list or because the destination was deleted. When the list type is "include", the destination stops receiving the spans of that workspace; when it is "exclude", the destination receives them again unless the destination was deleted.

  - `"platform_usage_report_claude_code_viewed"`

    The Claude Code usage report was viewed.

  - `"platform_usage_report_messages_viewed"`

    The messages usage report was viewed.

  - `"platform_user_profile_deleted"`

    A user profile was deleted.

  - `"platform_user_profile_google_managed_data_controls_updated"`

    The Google-managed data controls of a user profile were updated.

  - `"platform_vault_archived"`

    A vault was archived on the API platform. Credentials stored in the vault were archived with it.

  - `"platform_vault_created"`

    A vault was created on the API platform. Vaults are workspace-scoped containers that store credentials that agents use to access external tools.

  - `"platform_vault_credential_archived"`

    A vault credential was archived on the API platform.

  - `"platform_vault_credential_created"`

    A credential was added to a vault on the API platform.

  - `"platform_vault_credential_deleted"`

    A vault credential was permanently deleted on the API platform.

  - `"platform_vault_credential_updated"`

    A vault credential's settings were updated on the API platform.

  - `"platform_vault_deleted"`

    A vault was permanently deleted on the API platform. Credentials stored in the vault were deleted with it.

  - `"platform_vault_updated"`

    A vault's settings were updated on the API platform.

  - `"platform_webhook_endpoint_created"`

    A webhook endpoint was created.

  - `"platform_webhook_endpoint_deleted"`

    A webhook endpoint was deleted.

  - `"platform_webhook_endpoint_secret_updated"`

    A webhook endpoint's signing secret was rotated. The previous secret was invalidated immediately.

  - `"platform_webhook_endpoint_updated"`

    A webhook endpoint's configuration was updated.

  - `"platform_workspace_anthropic_human_review_updated"`

    The Anthropic human review setting of a workspace was enabled or disabled.

  - `"platform_workspace_archived"`

    A workspace was archived.

  - `"platform_workspace_created"`

    A workspace was created.

  - `"platform_workspace_external_storage_attached"`

    External Storage was attached to a workspace. Once the attach takes effect, the prompts and completions Anthropic retains from the workspace go to the storage's bucket.

  - `"platform_workspace_external_storage_detached"`

    External Storage was detached from a workspace, by an update that cleared or changed the workspace's storage, or by archiving the workspace.

  - `"platform_workspace_inference_data_retention_disabled"`

    The zero data retention override was disabled for a workspace.

  - `"platform_workspace_inference_data_retention_enabled"`

    The zero data retention override was enabled for a workspace.

  - `"platform_workspace_member_added"`

    A member was added to a workspace.

  - `"platform_workspace_member_removed"`

    A member was removed from a workspace.

  - `"platform_workspace_member_updated"`

    A workspace member was updated.

  - `"platform_workspace_member_viewed"`

    A workspace member was viewed.

  - `"platform_workspace_members_listed"`

    Workspace members were listed.

  - `"platform_workspace_rate_limit_deleted"`

    A workspace rate limit was deleted.

  - `"platform_workspace_rate_limit_updated"`

    A workspace rate limit was created or updated.

  - `"platform_workspace_updated"`

    A workspace was updated.

  - `"platform_workspace_user_profile_attached"`

    A user profile was attached to a workspace, so that inference requests served by the workspace must name that profile.

  - `"plugin_installation_preference_updated"`

    An org admin changed the installation preference for a plugin.

  - `"prepaid_auto_recharge_disabled"`

    Auto-recharge was disabled for API prepaid org.

  - `"prepaid_auto_recharge_updated"`

    Auto-recharge settings were updated for API prepaid org.

  - `"prepaid_extra_usage_auto_reload_disabled"`

    Prepaid usage credit auto-reload was disabled.

  - `"prepaid_extra_usage_auto_reload_enabled"`

    Prepaid usage credit auto-reload was enabled.

  - `"prepaid_extra_usage_auto_reload_settings_updated"`

    Prepaid usage credit auto-reload settings were updated.

  - `"primary_owner_transferred"`

    Primary owner role was transferred to another org member.

  - `"rbac_role_assigned"`

    Admin assigned an RBAC custom role to a principal.

  - `"rbac_role_created"`

    Admin created an RBAC custom role.

  - `"rbac_role_deleted"`

    Admin deleted an RBAC custom role.

  - `"rbac_role_grant_updated"`

    Admin requested a capability grant for an RBAC custom role, or removed it.

    Records the admin's change to the role. Whether the grant is currently in
    effect on the role is reported separately.

  - `"rbac_role_permission_added"`

    A permission was added to an RBAC custom role.

    A request records one activity per permission it asks to add, including any
    the role already had, so a retry still leaves a complete audit record.

  - `"rbac_role_permission_removed"`

    A permission was removed from an RBAC custom role.

    A request records one activity per permission it asks to remove, including
    any the role already lacked, so a retry still leaves a complete audit
    record.

  - `"rbac_role_unassigned"`

    Admin unassigned an RBAC custom role from a principal.

  - `"rbac_role_updated"`

    Admin updated an RBAC custom role.

  - `"role_assignment_granted"`

    Role assignment was granted.

  - `"role_assignment_revoked"`

    Role assignment was revoked.

  - `"scim_user_created"`

    A SCIM user was provisioned.

  - `"scim_user_deleted"`

    A SCIM user was deleted.

  - `"scim_user_updated"`

    A SCIM user was updated.

  - `"scoped_api_key_deleted"`

    A scoped API key was deleted.

  - `"scoped_api_key_updated"`

    A scoped API key was renamed or its activation state changed.

  - `"seat_tier_changes_cancelled"`

    Scheduled seat tier downgrades were cancelled.

  - `"seat_tiers_purchased"`

    Seat tiers were purchased or upgraded on a subscription.

  - `"service_created"`

    Activity logged when an org service is explicitly created.

  - `"service_deleted"`

    Activity logged when an org service is deleted.

  - `"service_key_created"`

    Activity logged when a new org service key is created.

  - `"service_key_revoked"`

    Activity logged when an org service key is revoked.

  - `"session_revoked"`

    User revoked a specific session.

  - `"session_share_accessed"`

    Session share was accessed.

  - `"session_share_created"`

    Session share was created.

  - `"session_share_revoked"`

    Session share was revoked.

  - `"slack_workspace_claim_revoked"`

    A Slack workspace or Enterprise Grid organization was disconnected from the organization for Claude in Slack.

  - `"slack_workspace_claimed"`

    A Slack workspace or Enterprise Grid organization was connected to the organization for Claude in Slack.

  - `"social_login_succeeded"`

    A user successfully signed in with a social identity provider (Google, Apple, or Microsoft).

  - `"sso_login_failed"`

    An SSO sign-in attempt failed.

  - `"sso_login_initiated"`

    A user started an SSO sign-in flow.

  - `"sso_login_succeeded"`

    A user successfully signed in with SSO.

  - `"sso_second_factor_magic_link"`

    SSO second factor magic link was used.

  - `"step_up_authentication_failed"`

    An additional identity check failed.

  - `"step_up_authentication_succeeded"`

    The user completed an additional identity check to confirm a sensitive action.

  - `"step_up_credential_enrolled"`

    A user enrolled a passkey for confirming sensitive actions on their account.

  - `"step_up_credential_revoked"`

    A passkey for confirming sensitive actions was removed from a user's account.

  - `"subscription_cancellation_scheduled"`

    Subscription cancellation was scheduled at end of billing period.

  - `"subscription_quantity_updated"`

    Contracted subscription seat quantity was updated.

  - `"subscription_renewed"`

    A subscription was renewed.

  - `"subscription_resumed"`

    A scheduled subscription cancellation was reversed.

  - `"subscription_started"`

    A new subscription was created (Team or Enterprise).

  - `"subscription_upgraded"`

    Subscription plan was upgraded (e.g. Team to Enterprise).

  - `"trusted_device_credential_rotated"`

    The identity-verification credential of a trusted device was rotated to a new key.

  - `"trusted_device_enrolled"`

    A device was enrolled as a trusted device for the user's account. Trusted devices can be used to confirm the user's identity for sensitive actions.

  - `"trusted_device_revoked"`

    A trusted device was removed from the user's account.

  - `"tunnel_archived"`

    An MCP tunnel was archived.

  - `"tunnel_certificate_added"`

    An inner-TLS CA certificate was added to a tunnel.

  - `"tunnel_certificate_revoked"`

    An inner-TLS CA certificate was revoked from a tunnel.

  - `"tunnel_created"`

    An MCP tunnel was created.

  - `"tunnel_token_minted"`

    An access token for MCP tunnels was created.

  - `"tunnel_token_revealed"`

    The Cloudflare connector secret for a tunnel was revealed to the caller.

  - `"tunnel_token_revoked"`

    An access token for MCP tunnels was revoked.

  - `"tunnel_token_rotated"`

    The Cloudflare connector secret for a tunnel was rotated.

    `tunnel_token_id` is the id of the *newly-issued* token. The previous
    token is invalidated by the rotation and its id is not recorded here.

  - `"two_step_verification_method_added"`

    A two-step verification method was added to a user's account.

  - `"two_step_verification_method_removed"`

    A two-step verification method was removed from a user's account.

  - `"user_consent_recorded"`

    User granted a consent for a specific entity (e.g. consumer health consent for an MCP server).

  - `"user_consent_revoked"`

    User revoked a previously granted consent for a specific entity.

  - `"user_logged_out"`

    A user signed out of one or all sessions.

  - `"verification_evidence_submitted"`

    Verification evidence was submitted for an organization's verification.

  - `"verification_portal_account_linked"`

    An account was linked to the organization in the Verification Portal.

  - `"verification_portal_account_unlinked"`

    An account that had been linked in the Verification Portal was unlinked from the organization.

  - `"verification_program_application_created"`

    An organization applied to a verification program.

  - `"verification_program_role_invite_sent"`

    A person was invited by email to hold a role in the organization's verification program.

  - `"workspace_member_spend_limit_created"`

    A per-member or workspace-default Claude Code spend limit was created.

  - `"workspace_member_spend_limit_deleted"`

    A per-member or workspace-default Claude Code spend limit was deleted.

  - `"workspace_member_spend_limit_updated"`

    A per-member Claude Code spend limit amount was updated.

  - `"workspace_spend_limit_alert_emails_updated"`

    Spend limit alert email recipients were updated for a workspace.

  - `"workspace_spend_limit_created"`

    A workspace-level API spend limit was created.

  - `"workspace_spend_limit_deleted"`

    A workspace-level API spend limit was deleted.

  - `"workspace_spend_limit_updated"`

    The amount of a workspace-level API spend limit was changed.

- `limit: optional number`

  Maximum results (default: 100, max: 5000)

  default: 100, minimum: 1, maximum: 5000

- `order: optional "asc" or "desc"`

  Sort direction by `created_at`. `desc` (default) returns newest-first; `asc` returns oldest-first for incremental sync. Activities become queryable after a short asynchronous ingestion delay. When using `asc` with `after_id` for incremental sync, late-arriving rows with timestamps behind the cursor will be skipped; consumers that need at-least-once delivery should periodically re-poll an overlap window via `created_at.gte` and deduplicate by `id`. `after_id` and `before_id` are relative to this order.

  default: desc

  - `"asc"`

  - `"desc"`

- `"organization_ids[]": optional array of string`

  Filter activities by organization IDs (accepts `org_...` or organization UUID, up to 20). Enumerate IDs via `GET /v1/compliance/organizations`.

- `"user_ids[]": optional array of string`

  Alias for `actor_ids[]`, for consistency with other compliance routes. If both are provided, the lists are merged.

## Headers

- `"anthropic-version": string`

  The version of the Claude API to use. Send an available version on every request. A request that sends any other value, including an empty one, returns a 400 error. This endpoint treats a request that omits this header as version `2023-06-01`; some other Compliance API endpoints return a 400 error instead.

  See [API versions](https://platform.claude.com/docs/en/api/versioning?sdk=http) for the available versions.

- `"x-api-key": optional string`

## Returns

- `data: optional array of AbuseDecisionReceived or AccountDeleted or AccountMigrationCompleted or 711 more`

  List of activity records. Each element's `type` field identifies which activity it is and which additional fields are present.

  - `AbuseDecisionReceived object`

    An external anti-abuse service reported a consequential decision about a sign-in or sign-up attempt.

    - `type: optional "abuse_decision_received"`

      default: abuse_decision_received

    - `actor: APIActor or UserActor or UnauthenticatedUserActor or 9 more`

      - `APIActor object`

        - `type: optional "api_actor"`

          default: api_actor

        - `api_key_id: string`

        - `ip_address: string`

        - `user_agent: string`

      - `UserActor object`

        - `type: optional "user_actor"`

          default: user_actor

        - `email_address: string`

          format: email

        - `ip_address: string`

        - `user_agent: string`

        - `user_id: string`

      - `UnauthenticatedUserActor object`

        - `type: optional "unauthenticated_user_actor"`

          default: unauthenticated_user_actor

        - `ip_address: string`

        - `user_agent: string`

        - `unauthenticated_email_address: optional string or null`

          format: email

      - `AnthropicActor object`

        - `type: optional "anthropic_actor"`

          default: anthropic_actor

        - `email_address: optional string or null`

          format: email

      - `SystemActor object`

        Automated background processing performed by Anthropic systems, acting
        without a user or customer credential.

        - `type: optional "system_actor"`

          default: system_actor

        - `service: optional string or null`

          Name of the automated process that performed the action, when known.

      - `AgentActor object`

        An agent acting under its own identity rather than a user's.

        - `type: optional "agent_actor"`

          default: agent_actor

        - `agent_id: string`

          The agent's ID, such as "cagt_01HX...".

      - `AdminAPIKeyActor object`

        - `type: optional "admin_api_key_actor"`

          default: admin_api_key_actor

        - `admin_api_key_id: string`

        - `ip_address: string`

        - `user_agent: string`

      - `ServiceAccountActor object`

        - `type: optional "service_account_actor"`

          default: service_account_actor

        - `ip_address: string`

        - `service_account_id: string`

        - `user_agent: string`

      - `ScimDirectorySyncActor object`

        - `type: optional "scim_directory_sync_actor"`

          default: scim_directory_sync_actor

        - `directory_id: string`

        - `workos_event_id: string`

        - `idp_connection_type: optional string or null`

      - `FederatedIdentityActor object`

        A federated external workload authenticated via a verified OIDC token.

        Carries the verified issuer, subject, and audience claims from the
        presented JWT.

        - `type: optional "federated_identity_actor"`

          default: federated_identity_actor

        - `issuer: string`

        - `subject: string`

        - `audience: optional array of string`

        - `ip_address: optional string or null`

        - `user_agent: optional string or null`

      - `FederatedActor object`

        An external identity asserted by a trusted provider — a cloud-provider
        gateway or a customer-registered federation issuer — acting without an
        Anthropic-provisioned account or service account.

        - `type: optional "federated_actor"`

          default: federated_actor

        - `provider: Aws or Azure or Gcp or Oidc`

          - `Aws object`

            Asserting party: the AWS account the organization is bound to.

            - `type: optional "aws"`

              default: aws

            - `account_id: string`

            - `signed_principal: string`

              The AWS-signed ARN of the IAM principal that requested the token.

          - `Azure object`

            Asserting party: the Azure subscription the organization is bound to.

            - `type: optional "azure"`

              default: azure

            - `subscription_id: string`

          - `Gcp object`

            Asserting party: the GCP project the organization is bound to.

            - `type: optional "gcp"`

              default: gcp

            - `project_number: string`

          - `Oidc object`

            Asserting party: a customer-registered OIDC federation issuer.

            - `type: optional "oidc"`

              default: oidc

            - `issuer: optional string or null`

              The federation issuer's URL. Null when the presented credential failed verification.

        - `ip_address: optional string or null`

        - `subject: optional string or null`

          The provider's verified identifier for the caller; its form depends on the provider.

        - `user_agent: optional string or null`

      - `AttestedDeviceActor object`

        An attested mobile device authenticated via Apple App Attest.

        - `type: optional "attested_device_actor"`

          default: attested_device_actor

        - `external_client_id: string`

        - `kid_hash: string`

        - `ip_address: optional string or null`

        - `user_agent: optional string or null`

    - `decision: "blocked" or "unspecified"`

      The decision applied to the session.

      - `"blocked"`

      - `"unspecified"`

    - `id: optional string`

      Unique identifier for the activity e.g. 'activity_abcd1234'

    - `abuse_session_id: optional string or null`

      The anti-abuse service's opaque session identifier for correlation.

    - `created_at: optional string`

      When this activity occurred.

      format: date-time

    - `organization_id: optional string or null`

      Organization ID this activity is associated with

    - `organization_uuid: optional string or null`

      Organization UUID where the activity occurred. Null when the activity is not tied to an organization (for example, login and logout events or calls to the Compliance API).

  - `AccountDeleted object`

    User-initiated self-service account deletion.

    - `type: optional "account_deleted"`

      default: account_deleted

    - `actor: APIActor or UserActor or UnauthenticatedUserActor or 9 more`

      - `APIActor object`

        - `type: optional "api_actor"`

          default: api_actor

        - `api_key_id: string`

        - `ip_address: string`

        - `user_agent: string`

      - `UserActor object`

        - `type: optional "user_actor"`

          default: user_actor

        - `email_address: string`

          format: email

        - `ip_address: string`

        - `user_agent: string`

        - `user_id: string`

      - `UnauthenticatedUserActor object`

        - `type: optional "unauthenticated_user_actor"`

          default: unauthenticated_user_actor

        - `ip_address: string`

        - `user_agent: string`

        - `unauthenticated_email_address: optional string or null`

          format: email

      - `AnthropicActor object`

        - `type: optional "anthropic_actor"`

          default: anthropic_actor

        - `email_address: optional string or null`

          format: email

      - `SystemActor object`

        Automated background processing performed by Anthropic systems, acting
        without a user or customer credential.

        - `type: optional "system_actor"`

          default: system_actor

        - `service: optional string or null`

          Name of the automated process that performed the action, when known.

      - `AgentActor object`

        An agent acting under its own identity rather than a user's.

        - `type: optional "agent_actor"`

          default: agent_actor

        - `agent_id: string`

          The agent's ID, such as "cagt_01HX...".

      - `AdminAPIKeyActor object`

        - `type: optional "admin_api_key_actor"`

          default: admin_api_key_actor

        - `admin_api_key_id: string`

        - `ip_address: string`

        - `user_agent: string`

      - `ServiceAccountActor object`

        - `type: optional "service_account_actor"`

          default: service_account_actor

        - `ip_address: string`

        - `service_account_id: string`

        - `user_agent: string`

      - `ScimDirectorySyncActor object`

        - `type: optional "scim_directory_sync_actor"`

          default: scim_directory_sync_actor

        - `directory_id: string`

        - `workos_event_id: string`

        - `idp_connection_type: optional string or null`

      - `FederatedIdentityActor object`

        A federated external workload authenticated via a verified OIDC token.

        Carries the verified issuer, subject, and audience claims from the
        presented JWT.

        - `type: optional "federated_identity_actor"`

          default: federated_identity_actor

        - `issuer: string`

        - `subject: string`

        - `audience: optional array of string`

        - `ip_address: optional string or null`

        - `user_agent: optional string or null`

      - `FederatedActor object`

        An external identity asserted by a trusted provider — a cloud-provider
        gateway or a customer-registered federation issuer — acting without an
        Anthropic-provisioned account or service account.

        - `type: optional "federated_actor"`

          default: federated_actor

        - `provider: Aws or Azure or Gcp or Oidc`

          - `Aws object`

            Asserting party: the AWS account the organization is bound to.

            - `type: optional "aws"`

              default: aws

            - `account_id: string`

            - `signed_principal: string`

              The AWS-signed ARN of the IAM principal that requested the token.

          - `Azure object`

            Asserting party: the Azure subscription the organization is bound to.

            - `type: optional "azure"`

              default: azure

            - `subscription_id: string`

          - `Gcp object`

            Asserting party: the GCP project the organization is bound to.

            - `type: optional "gcp"`

              default: gcp

            - `project_number: string`

          - `Oidc object`

            Asserting party: a customer-registered OIDC federation issuer.

            - `type: optional "oidc"`

              default: oidc

            - `issuer: optional string or null`

              The federation issuer's URL. Null when the presented credential failed verification.

        - `ip_address: optional string or null`

        - `subject: optional string or null`

          The provider's verified identifier for the caller; its form depends on the provider.

        - `user_agent: optional string or null`

      - `AttestedDeviceActor object`

        An attested mobile device authenticated via Apple App Attest.

        - `type: optional "attested_device_actor"`

          default: attested_device_actor

        - `external_client_id: string`

        - `kid_hash: string`

        - `ip_address: optional string or null`

        - `user_agent: optional string or null`

    - `id: optional string`

      Unique identifier for the activity e.g. 'activity_abcd1234'

    - `created_at: optional string`

      When this activity occurred.

      format: date-time

    - `organization_id: optional string or null`

      Organization ID this activity is associated with

    - `organization_uuid: optional string or null`

      Organization UUID where the activity occurred. Null when the activity is not tied to an organization (for example, login and logout events or calls to the Compliance API).

  - `AccountMigrationCompleted object`

    A personal Claude account's migration into the organization finished: the migrated data is now part of the organization.

    - `type: optional "account_migration_completed"`

      default: account_migration_completed

    - `account_migration_id: string`

      Tagged ID of the migration, e.g. "amig_...", matching the account_migration_started activity that opened it.

    - `actor: APIActor or UserActor or UnauthenticatedUserActor or 9 more`

      - `APIActor object`

        - `type: optional "api_actor"`

          default: api_actor

        - `api_key_id: string`

        - `ip_address: string`

        - `user_agent: string`

      - `UserActor object`

        - `type: optional "user_actor"`

          default: user_actor

        - `email_address: string`

          format: email

        - `ip_address: string`

        - `user_agent: string`

        - `user_id: string`

      - `UnauthenticatedUserActor object`

        - `type: optional "unauthenticated_user_actor"`

          default: unauthenticated_user_actor

        - `ip_address: string`

        - `user_agent: string`

        - `unauthenticated_email_address: optional string or null`

          format: email

      - `AnthropicActor object`

        - `type: optional "anthropic_actor"`

          default: anthropic_actor

        - `email_address: optional string or null`

          format: email

      - `SystemActor object`

        Automated background processing performed by Anthropic systems, acting
        without a user or customer credential.

        - `type: optional "system_actor"`

          default: system_actor

        - `service: optional string or null`

          Name of the automated process that performed the action, when known.

      - `AgentActor object`

        An agent acting under its own identity rather than a user's.

        - `type: optional "agent_actor"`

          default: agent_actor

        - `agent_id: string`

          The agent's ID, such as "cagt_01HX...".

      - `AdminAPIKeyActor object`

        - `type: optional "admin_api_key_actor"`

          default: admin_api_key_actor

        - `admin_api_key_id: string`

        - `ip_address: string`

        - `user_agent: string`

      - `ServiceAccountActor object`

        - `type: optional "service_account_actor"`

          default: service_account_actor

        - `ip_address: string`

        - `service_account_id: string`

        - `user_agent: string`

      - `ScimDirectorySyncActor object`

        - `type: optional "scim_directory_sync_actor"`

          default: scim_directory_sync_actor

        - `directory_id: string`

        - `workos_event_id: string`

        - `idp_connection_type: optional string or null`

      - `FederatedIdentityActor object`

        A federated external workload authenticated via a verified OIDC token.

        Carries the verified issuer, subject, and audience claims from the
        presented JWT.

        - `type: optional "federated_identity_actor"`

          default: federated_identity_actor

        - `issuer: string`

        - `subject: string`

        - `audience: optional array of string`

        - `ip_address: optional string or null`

        - `user_agent: optional string or null`

      - `FederatedActor object`

        An external identity asserted by a trusted provider — a cloud-provider
        gateway or a customer-registered federation issuer — acting without an
        Anthropic-provisioned account or service account.

        - `type: optional "federated_actor"`

          default: federated_actor

        - `provider: Aws or Azure or Gcp or Oidc`

          - `Aws object`

            Asserting party: the AWS account the organization is bound to.

            - `type: optional "aws"`

              default: aws

            - `account_id: string`

            - `signed_principal: string`

              The AWS-signed ARN of the IAM principal that requested the token.

          - `Azure object`

            Asserting party: the Azure subscription the organization is bound to.

            - `type: optional "azure"`

              default: azure

            - `subscription_id: string`

          - `Gcp object`

            Asserting party: the GCP project the organization is bound to.

            - `type: optional "gcp"`

              default: gcp

            - `project_number: string`

          - `Oidc object`

            Asserting party: a customer-registered OIDC federation issuer.

            - `type: optional "oidc"`

              default: oidc

            - `issuer: optional string or null`

              The federation issuer's URL. Null when the presented credential failed verification.

        - `ip_address: optional string or null`

        - `subject: optional string or null`

          The provider's verified identifier for the caller; its form depends on the provider.

        - `user_agent: optional string or null`

      - `AttestedDeviceActor object`

        An attested mobile device authenticated via Apple App Attest.

        - `type: optional "attested_device_actor"`

          default: attested_device_actor

        - `external_client_id: string`

        - `kid_hash: string`

        - `ip_address: optional string or null`

        - `user_agent: optional string or null`

    - `id: optional string`

      Unique identifier for the activity e.g. 'activity_abcd1234'

    - `created_at: optional string`

      When this activity occurred.

      format: date-time

    - `migrated_user_email: optional string or null`

      Email address of the user whose personal account was migrated, when known.

    - `migrated_user_id: optional string or null`

      Tagged ID of the user whose personal account was migrated, e.g. "user_...", when known.

    - `organization_id: optional string or null`

      Organization ID this activity is associated with

    - `organization_uuid: optional string or null`

      Organization UUID where the activity occurred. Null when the activity is not tied to an organization (for example, login and logout events or calls to the Compliance API).

  - `AccountMigrationFailed object`

    A personal Claude account's migration into the organization did not complete.

    - `type: optional "account_migration_failed"`

      default: account_migration_failed

    - `account_migration_id: string`

      Tagged ID of the migration, e.g. "amig_...", matching the account_migration_started activity that opened it, if one was recorded; a later retry is a new migration with its own ID.

    - `actor: APIActor or UserActor or UnauthenticatedUserActor or 9 more`

      - `APIActor object`

        - `type: optional "api_actor"`

          default: api_actor

        - `api_key_id: string`

        - `ip_address: string`

        - `user_agent: string`

      - `UserActor object`

        - `type: optional "user_actor"`

          default: user_actor

        - `email_address: string`

          format: email

        - `ip_address: string`

        - `user_agent: string`

        - `user_id: string`

      - `UnauthenticatedUserActor object`

        - `type: optional "unauthenticated_user_actor"`

          default: unauthenticated_user_actor

        - `ip_address: string`

        - `user_agent: string`

        - `unauthenticated_email_address: optional string or null`

          format: email

      - `AnthropicActor object`

        - `type: optional "anthropic_actor"`

          default: anthropic_actor

        - `email_address: optional string or null`

          format: email

      - `SystemActor object`

        Automated background processing performed by Anthropic systems, acting
        without a user or customer credential.

        - `type: optional "system_actor"`

          default: system_actor

        - `service: optional string or null`

          Name of the automated process that performed the action, when known.

      - `AgentActor object`

        An agent acting under its own identity rather than a user's.

        - `type: optional "agent_actor"`

          default: agent_actor

        - `agent_id: string`

          The agent's ID, such as "cagt_01HX...".

      - `AdminAPIKeyActor object`

        - `type: optional "admin_api_key_actor"`

          default: admin_api_key_actor

        - `admin_api_key_id: string`

        - `ip_address: string`

        - `user_agent: string`

      - `ServiceAccountActor object`

        - `type: optional "service_account_actor"`

          default: service_account_actor

        - `ip_address: string`

        - `service_account_id: string`

        - `user_agent: string`

      - `ScimDirectorySyncActor object`

        - `type: optional "scim_directory_sync_actor"`

          default: scim_directory_sync_actor

        - `directory_id: string`

        - `workos_event_id: string`

        - `idp_connection_type: optional string or null`

      - `FederatedIdentityActor object`

        A federated external workload authenticated via a verified OIDC token.

        Carries the verified issuer, subject, and audience claims from the
        presented JWT.

        - `type: optional "federated_identity_actor"`

          default: federated_identity_actor

        - `issuer: string`

        - `subject: string`

        - `audience: optional array of string`

        - `ip_address: optional string or null`

        - `user_agent: optional string or null`

      - `FederatedActor object`

        An external identity asserted by a trusted provider — a cloud-provider
        gateway or a customer-registered federation issuer — acting without an
        Anthropic-provisioned account or service account.

        - `type: optional "federated_actor"`

          default: federated_actor

        - `provider: Aws or Azure or Gcp or Oidc`

          - `Aws object`

            Asserting party: the AWS account the organization is bound to.

            - `type: optional "aws"`

              default: aws

            - `account_id: string`

            - `signed_principal: string`

              The AWS-signed ARN of the IAM principal that requested the token.

          - `Azure object`

            Asserting party: the Azure subscription the organization is bound to.

            - `type: optional "azure"`

              default: azure

            - `subscription_id: string`

          - `Gcp object`

            Asserting party: the GCP project the organization is bound to.

            - `type: optional "gcp"`

              default: gcp

            - `project_number: string`

          - `Oidc object`

            Asserting party: a customer-registered OIDC federation issuer.

            - `type: optional "oidc"`

              default: oidc

            - `issuer: optional string or null`

              The federation issuer's URL. Null when the presented credential failed verification.

        - `ip_address: optional string or null`

        - `subject: optional string or null`

          The provider's verified identifier for the caller; its form depends on the provider.

        - `user_agent: optional string or null`

      - `AttestedDeviceActor object`

        An attested mobile device authenticated via Apple App Attest.

        - `type: optional "attested_device_actor"`

          default: attested_device_actor

        - `external_client_id: string`

        - `kid_hash: string`

        - `ip_address: optional string or null`

        - `user_agent: optional string or null`

    - `id: optional string`

      Unique identifier for the activity e.g. 'activity_abcd1234'

    - `created_at: optional string`

      When this activity occurred.

      format: date-time

    - `failure_reasons: optional array of "already_member_of_target" or "already_migrating" or "anthropic_staff_action" or 12 more`

      Why the migration did not complete, each reason listed once. In these values "source" is the member's personal account and "target" is this organization. "source_equals_target", "source_not_personal_org", "user_not_member_of_source" and "user_not_sole_member_of_source": the account is not a single-member personal account that can be migrated. "target_not_enterprise_org": this organization's plan does not accept the migration. "already_member_of_target": the migration already happened. "target_membership_not_provisioned" and "target_membership_unassigned_no_seats": the member has no usable seat in this organization. "already_migrating": another migration of the same account is in progress. "source_too_large": the personal account holds more data than a migration can move. "target_became_inactive": this organization became inactive before the migration finished. "migration_failed": an error stopped the migration. "anthropic_staff_action": Anthropic staff stopped the migration. "migration_blocked_redacted": stands in for every reason that is not shared with the organization. Values may be added over time; treat an unrecognized value as a generic failure. "unspecified" is never emitted.

      - `"already_member_of_target"`

      - `"already_migrating"`

      - `"anthropic_staff_action"`

      - `"migration_blocked_redacted"`

      - `"migration_failed"`

      - `"source_equals_target"`

      - `"source_not_personal_org"`

      - `"source_too_large"`

      - `"target_became_inactive"`

      - `"target_membership_not_provisioned"`

      - `"target_membership_unassigned_no_seats"`

      - `"target_not_enterprise_org"`

      - `"unspecified"`

      - `"user_not_member_of_source"`

      - `"user_not_sole_member_of_source"`

    - `migrated_user_email: optional string or null`

      Email address of the user whose personal account was being migrated, when known.

    - `migrated_user_id: optional string or null`

      Tagged ID of the user whose personal account was being migrated, e.g. "user_...", when known.

    - `organization_id: optional string or null`

      Organization ID this activity is associated with

    - `organization_uuid: optional string or null`

      Organization UUID where the activity occurred. Null when the activity is not tied to an organization (for example, login and logout events or calls to the Compliance API).

  - `AccountMigrationStarted object`

    A personal Claude account began migrating into the organization: its data, including conversations, projects and files, is being moved from the member's personal account into this organization.

    - `type: optional "account_migration_started"`

      default: account_migration_started

    - `account_migration_id: string`

      Tagged ID of the migration, e.g. "amig_...". The same ID appears on the completed or failed activity that closes the migration, when one is recorded.

    - `actor: APIActor or UserActor or UnauthenticatedUserActor or 9 more`

      - `APIActor object`

        - `type: optional "api_actor"`

          default: api_actor

        - `api_key_id: string`

        - `ip_address: string`

        - `user_agent: string`

      - `UserActor object`

        - `type: optional "user_actor"`

          default: user_actor

        - `email_address: string`

          format: email

        - `ip_address: string`

        - `user_agent: string`

        - `user_id: string`

      - `UnauthenticatedUserActor object`

        - `type: optional "unauthenticated_user_actor"`

          default: unauthenticated_user_actor

        - `ip_address: string`

        - `user_agent: string`

        - `unauthenticated_email_address: optional string or null`

          format: email

      - `AnthropicActor object`

        - `type: optional "anthropic_actor"`

          default: anthropic_actor

        - `email_address: optional string or null`

          format: email

      - `SystemActor object`

        Automated background processing performed by Anthropic systems, acting
        without a user or customer credential.

        - `type: optional "system_actor"`

          default: system_actor

        - `service: optional string or null`

          Name of the automated process that performed the action, when known.

      - `AgentActor object`

        An agent acting under its own identity rather than a user's.

        - `type: optional "agent_actor"`

          default: agent_actor

        - `agent_id: string`

          The agent's ID, such as "cagt_01HX...".

      - `AdminAPIKeyActor object`

        - `type: optional "admin_api_key_actor"`

          default: admin_api_key_actor

        - `admin_api_key_id: string`

        - `ip_address: string`

        - `user_agent: string`

      - `ServiceAccountActor object`

        - `type: optional "service_account_actor"`

          default: service_account_actor

        - `ip_address: string`

        - `service_account_id: string`

        - `user_agent: string`

      - `ScimDirectorySyncActor object`

        - `type: optional "scim_directory_sync_actor"`

          default: scim_directory_sync_actor

        - `directory_id: string`

        - `workos_event_id: string`

        - `idp_connection_type: optional string or null`

      - `FederatedIdentityActor object`

        A federated external workload authenticated via a verified OIDC token.

        Carries the verified issuer, subject, and audience claims from the
        presented JWT.

        - `type: optional "federated_identity_actor"`

          default: federated_identity_actor

        - `issuer: string`

        - `subject: string`

        - `audience: optional array of string`

        - `ip_address: optional string or null`

        - `user_agent: optional string or null`

      - `FederatedActor object`

        An external identity asserted by a trusted provider — a cloud-provider
        gateway or a customer-registered federation issuer — acting without an
        Anthropic-provisioned account or service account.

        - `type: optional "federated_actor"`

          default: federated_actor

        - `provider: Aws or Azure or Gcp or Oidc`

          - `Aws object`

            Asserting party: the AWS account the organization is bound to.

            - `type: optional "aws"`

              default: aws

            - `account_id: string`

            - `signed_principal: string`

              The AWS-signed ARN of the IAM principal that requested the token.

          - `Azure object`

            Asserting party: the Azure subscription the organization is bound to.

            - `type: optional "azure"`

              default: azure

            - `subscription_id: string`

          - `Gcp object`

            Asserting party: the GCP project the organization is bound to.

            - `type: optional "gcp"`

              default: gcp

            - `project_number: string`

          - `Oidc object`

            Asserting party: a customer-registered OIDC federation issuer.

            - `type: optional "oidc"`

              default: oidc

            - `issuer: optional string or null`

              The federation issuer's URL. Null when the presented credential failed verification.

        - `ip_address: optional string or null`

        - `subject: optional string or null`

          The provider's verified identifier for the caller; its form depends on the provider.

        - `user_agent: optional string or null`

      - `AttestedDeviceActor object`

        An attested mobile device authenticated via Apple App Attest.

        - `type: optional "attested_device_actor"`

          default: attested_device_actor

        - `external_client_id: string`

        - `kid_hash: string`

        - `ip_address: optional string or null`

        - `user_agent: optional string or null`

    - `migrated_user_email: string`

      Email address of the user whose personal account is being migrated.

    - `migrated_user_id: string`

      Tagged ID of the user whose personal account is being migrated, e.g. "user_...".

    - `id: optional string`

      Unique identifier for the activity e.g. 'activity_abcd1234'

    - `created_at: optional string`

      When this activity occurred.

      format: date-time

    - `organization_id: optional string or null`

      Organization ID this activity is associated with

    - `organization_uuid: optional string or null`

      Organization UUID where the activity occurred. Null when the activity is not tied to an organization (for example, login and logout events or calls to the Compliance API).

  - `AdminAPIKeyCreated object`

    An admin API key was created.

    - `type: optional "admin_api_key_created"`

      default: admin_api_key_created

    - `actor: APIActor or UserActor or UnauthenticatedUserActor or 9 more`

      - `APIActor object`

        - `type: optional "api_actor"`

          default: api_actor

        - `api_key_id: string`

        - `ip_address: string`

        - `user_agent: string`

      - `UserActor object`

        - `type: optional "user_actor"`

          default: user_actor

        - `email_address: string`

          format: email

        - `ip_address: string`

        - `user_agent: string`

        - `user_id: string`

      - `UnauthenticatedUserActor object`

        - `type: optional "unauthenticated_user_actor"`

          default: unauthenticated_user_actor

        - `ip_address: string`

        - `user_agent: string`

        - `unauthenticated_email_address: optional string or null`

          format: email

      - `AnthropicActor object`

        - `type: optional "anthropic_actor"`

          default: anthropic_actor

        - `email_address: optional string or null`

          format: email

      - `SystemActor object`

        Automated background processing performed by Anthropic systems, acting
        without a user or customer credential.

        - `type: optional "system_actor"`

          default: system_actor

        - `service: optional string or null`

          Name of the automated process that performed the action, when known.

      - `AgentActor object`

        An agent acting under its own identity rather than a user's.

        - `type: optional "agent_actor"`

          default: agent_actor

        - `agent_id: string`

          The agent's ID, such as "cagt_01HX...".

      - `AdminAPIKeyActor object`

        - `type: optional "admin_api_key_actor"`

          default: admin_api_key_actor

        - `admin_api_key_id: string`

        - `ip_address: string`

        - `user_agent: string`

      - `ServiceAccountActor object`

        - `type: optional "service_account_actor"`

          default: service_account_actor

        - `ip_address: string`

        - `service_account_id: string`

        - `user_agent: string`

      - `ScimDirectorySyncActor object`

        - `type: optional "scim_directory_sync_actor"`

          default: scim_directory_sync_actor

        - `directory_id: string`

        - `workos_event_id: string`

        - `idp_connection_type: optional string or null`

      - `FederatedIdentityActor object`

        A federated external workload authenticated via a verified OIDC token.

        Carries the verified issuer, subject, and audience claims from the
        presented JWT.

        - `type: optional "federated_identity_actor"`

          default: federated_identity_actor

        - `issuer: string`

        - `subject: string`

        - `audience: optional array of string`

        - `ip_address: optional string or null`

        - `user_agent: optional string or null`

      - `FederatedActor object`

        An external identity asserted by a trusted provider — a cloud-provider
        gateway or a customer-registered federation issuer — acting without an
        Anthropic-provisioned account or service account.

        - `type: optional "federated_actor"`

          default: federated_actor

        - `provider: Aws or Azure or Gcp or Oidc`

          - `Aws object`

            Asserting party: the AWS account the organization is bound to.

            - `type: optional "aws"`

              default: aws

            - `account_id: string`

            - `signed_principal: string`

              The AWS-signed ARN of the IAM principal that requested the token.

          - `Azure object`

            Asserting party: the Azure subscription the organization is bound to.

            - `type: optional "azure"`

              default: azure

            - `subscription_id: string`

          - `Gcp object`

            Asserting party: the GCP project the organization is bound to.

            - `type: optional "gcp"`

              default: gcp

            - `project_number: string`

          - `Oidc object`

            Asserting party: a customer-registered OIDC federation issuer.

            - `type: optional "oidc"`

              default: oidc

            - `issuer: optional string or null`

              The federation issuer's URL. Null when the presented credential failed verification.

        - `ip_address: optional string or null`

        - `subject: optional string or null`

          The provider's verified identifier for the caller; its form depends on the provider.

        - `user_agent: optional string or null`

      - `AttestedDeviceActor object`

        An attested mobile device authenticated via Apple App Attest.

        - `type: optional "attested_device_actor"`

          default: attested_device_actor

        - `external_client_id: string`

        - `kid_hash: string`

        - `ip_address: optional string or null`

        - `user_agent: optional string or null`

    - `admin_api_key_id: string`

      Tagged ID of the created admin API key

    - `id: optional string`

      Unique identifier for the activity e.g. 'activity_abcd1234'

    - `created_at: optional string`

      When this activity occurred.

      format: date-time

    - `organization_id: optional string or null`

      Organization ID this activity is associated with

    - `organization_uuid: optional string or null`

      Organization UUID where the activity occurred. Null when the activity is not tied to an organization (for example, login and logout events or calls to the Compliance API).

    - `scopes: optional array of string`

      Scopes granted to the key (empty for legacy non-scoped admin keys)

  - `AdminAPIKeyDeleted object`

    An admin API key was deleted.

    - `type: optional "admin_api_key_deleted"`

      default: admin_api_key_deleted

    - `actor: APIActor or UserActor or UnauthenticatedUserActor or 9 more`

      - `APIActor object`

        - `type: optional "api_actor"`

          default: api_actor

        - `api_key_id: string`

        - `ip_address: string`

        - `user_agent: string`

      - `UserActor object`

        - `type: optional "user_actor"`

          default: user_actor

        - `email_address: string`

          format: email

        - `ip_address: string`

        - `user_agent: string`

        - `user_id: string`

      - `UnauthenticatedUserActor object`

        - `type: optional "unauthenticated_user_actor"`

          default: unauthenticated_user_actor

        - `ip_address: string`

        - `user_agent: string`

        - `unauthenticated_email_address: optional string or null`

          format: email

      - `AnthropicActor object`

        - `type: optional "anthropic_actor"`

          default: anthropic_actor

        - `email_address: optional string or null`

          format: email

      - `SystemActor object`

        Automated background processing performed by Anthropic systems, acting
        without a user or customer credential.

        - `type: optional "system_actor"`

          default: system_actor

        - `service: optional string or null`

          Name of the automated process that performed the action, when known.

      - `AgentActor object`

        An agent acting under its own identity rather than a user's.

        - `type: optional "agent_actor"`

          default: agent_actor

        - `agent_id: string`

          The agent's ID, such as "cagt_01HX...".

      - `AdminAPIKeyActor object`

        - `type: optional "admin_api_key_actor"`

          default: admin_api_key_actor

        - `admin_api_key_id: string`

        - `ip_address: string`

        - `user_agent: string`

      - `ServiceAccountActor object`

        - `type: optional "service_account_actor"`

          default: service_account_actor

        - `ip_address: string`

        - `service_account_id: string`

        - `user_agent: string`

      - `ScimDirectorySyncActor object`

        - `type: optional "scim_directory_sync_actor"`

          default: scim_directory_sync_actor

        - `directory_id: string`

        - `workos_event_id: string`

        - `idp_connection_type: optional string or null`

      - `FederatedIdentityActor object`

        A federated external workload authenticated via a verified OIDC token.

        Carries the verified issuer, subject, and audience claims from the
        presented JWT.

        - `type: optional "federated_identity_actor"`

          default: federated_identity_actor

        - `issuer: string`

        - `subject: string`

        - `audience: optional array of string`

        - `ip_address: optional string or null`

        - `user_agent: optional string or null`

      - `FederatedActor object`

        An external identity asserted by a trusted provider — a cloud-provider
        gateway or a customer-registered federation issuer — acting without an
        Anthropic-provisioned account or service account.

        - `type: optional "federated_actor"`

          default: federated_actor

        - `provider: Aws or Azure or Gcp or Oidc`

          - `Aws object`

            Asserting party: the AWS account the organization is bound to.

            - `type: optional "aws"`

              default: aws

            - `account_id: string`

            - `signed_principal: string`

              The AWS-signed ARN of the IAM principal that requested the token.

          - `Azure object`

            Asserting party: the Azure subscription the organization is bound to.

            - `type: optional "azure"`

              default: azure

            - `subscription_id: string`

          - `Gcp object`

            Asserting party: the GCP project the organization is bound to.

            - `type: optional "gcp"`

              default: gcp

            - `project_number: string`

          - `Oidc object`

            Asserting party: a customer-registered OIDC federation issuer.

            - `type: optional "oidc"`

              default: oidc

            - `issuer: optional string or null`

              The federation issuer's URL. Null when the presented credential failed verification.

        - `ip_address: optional string or null`

        - `subject: optional string or null`

          The provider's verified identifier for the caller; its form depends on the provider.

        - `user_agent: optional string or null`

      - `AttestedDeviceActor object`

        An attested mobile device authenticated via Apple App Attest.

        - `type: optional "attested_device_actor"`

          default: attested_device_actor

        - `external_client_id: string`

        - `kid_hash: string`

        - `ip_address: optional string or null`

        - `user_agent: optional string or null`

    - `admin_api_key_id: string`

      Tagged ID of the deleted admin API key

    - `id: optional string`

      Unique identifier for the activity e.g. 'activity_abcd1234'

    - `created_at: optional string`

      When this activity occurred.

      format: date-time

    - `organization_id: optional string or null`

      Organization ID this activity is associated with

    - `organization_uuid: optional string or null`

      Organization UUID where the activity occurred. Null when the activity is not tied to an organization (for example, login and logout events or calls to the Compliance API).

  - `AdminAPIKeyUpdated object`

    An admin API key was updated (renamed or activated/deactivated).

    - `type: optional "admin_api_key_updated"`

      default: admin_api_key_updated

    - `actor: APIActor or UserActor or UnauthenticatedUserActor or 9 more`

      - `APIActor object`

        - `type: optional "api_actor"`

          default: api_actor

        - `api_key_id: string`

        - `ip_address: string`

        - `user_agent: string`

      - `UserActor object`

        - `type: optional "user_actor"`

          default: user_actor

        - `email_address: string`

          format: email

        - `ip_address: string`

        - `user_agent: string`

        - `user_id: string`

      - `UnauthenticatedUserActor object`

        - `type: optional "unauthenticated_user_actor"`

          default: unauthenticated_user_actor

        - `ip_address: string`

        - `user_agent: string`

        - `unauthenticated_email_address: optional string or null`

          format: email

      - `AnthropicActor object`

        - `type: optional "anthropic_actor"`

          default: anthropic_actor

        - `email_address: optional string or null`

          format: email

      - `SystemActor object`

        Automated background processing performed by Anthropic systems, acting
        without a user or customer credential.

        - `type: optional "system_actor"`

          default: system_actor

        - `service: optional string or null`

          Name of the automated process that performed the action, when known.

      - `AgentActor object`

        An agent acting under its own identity rather than a user's.

        - `type: optional "agent_actor"`

          default: agent_actor

        - `agent_id: string`

          The agent's ID, such as "cagt_01HX...".

      - `AdminAPIKeyActor object`

        - `type: optional "admin_api_key_actor"`

          default: admin_api_key_actor

        - `admin_api_key_id: string`

        - `ip_address: string`

        - `user_agent: string`

      - `ServiceAccountActor object`

        - `type: optional "service_account_actor"`

          default: service_account_actor

        - `ip_address: string`

        - `service_account_id: string`

        - `user_agent: string`

      - `ScimDirectorySyncActor object`

        - `type: optional "scim_directory_sync_actor"`

          default: scim_directory_sync_actor

        - `directory_id: string`

        - `workos_event_id: string`

        - `idp_connection_type: optional string or null`

      - `FederatedIdentityActor object`

        A federated external workload authenticated via a verified OIDC token.

        Carries the verified issuer, subject, and audience claims from the
        presented JWT.

        - `type: optional "federated_identity_actor"`

          default: federated_identity_actor

        - `issuer: string`

        - `subject: string`

        - `audience: optional array of string`

        - `ip_address: optional string or null`

        - `user_agent: optional string or null`

      - `FederatedActor object`

        An external identity asserted by a trusted provider — a cloud-provider
        gateway or a customer-registered federation issuer — acting without an
        Anthropic-provisioned account or service account.

        - `type: optional "federated_actor"`

          default: federated_actor

        - `provider: Aws or Azure or Gcp or Oidc`

          - `Aws object`

            Asserting party: the AWS account the organization is bound to.

            - `type: optional "aws"`

              default: aws

            - `account_id: string`

            - `signed_principal: string`

              The AWS-signed ARN of the IAM principal that requested the token.

          - `Azure object`

            Asserting party: the Azure subscription the organization is bound to.

            - `type: optional "azure"`

              default: azure

            - `subscription_id: string`

          - `Gcp object`

            Asserting party: the GCP project the organization is bound to.

            - `type: optional "gcp"`

              default: gcp

            - `project_number: string`

          - `Oidc object`

            Asserting party: a customer-registered OIDC federation issuer.

            - `type: optional "oidc"`

              default: oidc

            - `issuer: optional string or null`

              The federation issuer's URL. Null when the presented credential failed verification.

        - `ip_address: optional string or null`

        - `subject: optional string or null`

          The provider's verified identifier for the caller; its form depends on the provider.

        - `user_agent: optional string or null`

      - `AttestedDeviceActor object`

        An attested mobile device authenticated via Apple App Attest.

        - `type: optional "attested_device_actor"`

          default: attested_device_actor

        - `external_client_id: string`

        - `kid_hash: string`

        - `ip_address: optional string or null`

        - `user_agent: optional string or null`

    - `admin_api_key_id: string`

      Tagged ID of the updated admin API key

    - `id: optional string`

      Unique identifier for the activity e.g. 'activity_abcd1234'

    - `created_at: optional string`

      When this activity occurred.

      format: date-time

    - `organization_id: optional string or null`

      Organization ID this activity is associated with

    - `organization_uuid: optional string or null`

      Organization UUID where the activity occurred. Null when the activity is not tied to an organization (for example, login and logout events or calls to the Compliance API).

    - `updates: optional array of object`

      The field-level changes applied in this update

      - `type: "name" or "status" or "unspecified"`

        The admin API key field that changed

        - `"name"`

        - `"status"`

        - `"unspecified"`

      - `current_value: string`

        Field value immediately after this change

      - `previous_value: string`

        Field value immediately before this change

  - `AdminConnectorRequestResolved object`

    Admin approved or dismissed pending member requests to enable an MCP connector.

    - `type: optional "admin_connector_request_resolved"`

      default: admin_connector_request_resolved

    - `actor: APIActor or UserActor or UnauthenticatedUserActor or 9 more`

      - `APIActor object`

        - `type: optional "api_actor"`

          default: api_actor

        - `api_key_id: string`

        - `ip_address: string`

        - `user_agent: string`

      - `UserActor object`

        - `type: optional "user_actor"`

          default: user_actor

        - `email_address: string`

          format: email

        - `ip_address: string`

        - `user_agent: string`

        - `user_id: string`

      - `UnauthenticatedUserActor object`

        - `type: optional "unauthenticated_user_actor"`

          default: unauthenticated_user_actor

        - `ip_address: string`

        - `user_agent: string`

        - `unauthenticated_email_address: optional string or null`

          format: email

      - `AnthropicActor object`

        - `type: optional "anthropic_actor"`

          default: anthropic_actor

        - `email_address: optional string or null`

          format: email

      - `SystemActor object`

        Automated background processing performed by Anthropic systems, acting
        without a user or customer credential.

        - `type: optional "system_actor"`

          default: system_actor

        - `service: optional string or null`

          Name of the automated process that performed the action, when known.

      - `AgentActor object`

        An agent acting under its own identity rather than a user's.

        - `type: optional "agent_actor"`

          default: agent_actor

        - `agent_id: string`

          The agent's ID, such as "cagt_01HX...".

      - `AdminAPIKeyActor object`

        - `type: optional "admin_api_key_actor"`

          default: admin_api_key_actor

        - `admin_api_key_id: string`

        - `ip_address: string`

        - `user_agent: string`

      - `ServiceAccountActor object`

        - `type: optional "service_account_actor"`

          default: service_account_actor

        - `ip_address: string`

        - `service_account_id: string`

        - `user_agent: string`

      - `ScimDirectorySyncActor object`

        - `type: optional "scim_directory_sync_actor"`

          default: scim_directory_sync_actor

        - `directory_id: string`

        - `workos_event_id: string`

        - `idp_connection_type: optional string or null`

      - `FederatedIdentityActor object`

        A federated external workload authenticated via a verified OIDC token.

        Carries the verified issuer, subject, and audience claims from the
        presented JWT.

        - `type: optional "federated_identity_actor"`

          default: federated_identity_actor

        - `issuer: string`

        - `subject: string`

        - `audience: optional array of string`

        - `ip_address: optional string or null`

        - `user_agent: optional string or null`

      - `FederatedActor object`

        An external identity asserted by a trusted provider — a cloud-provider
        gateway or a customer-registered federation issuer — acting without an
        Anthropic-provisioned account or service account.

        - `type: optional "federated_actor"`

          default: federated_actor

        - `provider: Aws or Azure or Gcp or Oidc`

          - `Aws object`

            Asserting party: the AWS account the organization is bound to.

            - `type: optional "aws"`

              default: aws

            - `account_id: string`

            - `signed_principal: string`

              The AWS-signed ARN of the IAM principal that requested the token.

          - `Azure object`

            Asserting party: the Azure subscription the organization is bound to.

            - `type: optional "azure"`

              default: azure

            - `subscription_id: string`

          - `Gcp object`

            Asserting party: the GCP project the organization is bound to.

            - `type: optional "gcp"`

              default: gcp

            - `project_number: string`

          - `Oidc object`

            Asserting party: a customer-registered OIDC federation issuer.

            - `type: optional "oidc"`

              default: oidc

            - `issuer: optional string or null`

              The federation issuer's URL. Null when the presented credential failed verification.

        - `ip_address: optional string or null`

        - `subject: optional string or null`

          The provider's verified identifier for the caller; its form depends on the provider.

        - `user_agent: optional string or null`

      - `AttestedDeviceActor object`

        An attested mobile device authenticated via Apple App Attest.

        - `type: optional "attested_device_actor"`

          default: attested_device_actor

        - `external_client_id: string`

        - `kid_hash: string`

        - `ip_address: optional string or null`

        - `user_agent: optional string or null`

    - `decision: "approved" or "dismissed" or "unspecified"`

      - `"approved"`

      - `"dismissed"`

      - `"unspecified"`

    - `mcp_server_id: string`

    - `resolved_count: number`

    - `id: optional string`

      Unique identifier for the activity e.g. 'activity_abcd1234'

    - `created_at: optional string`

      When this activity occurred.

      format: date-time

    - `organization_id: optional string or null`

      Organization ID this activity is associated with

    - `organization_uuid: optional string or null`

      Organization UUID where the activity occurred. Null when the activity is not tied to an organization (for example, login and logout events or calls to the Compliance API).

  - `AdminRequestCreated object`

    Admin request created by an org member (seat upgrade, role upgrade, limit increase, join org, end-user invite).

    - `type: optional "admin_request_created"`

      default: admin_request_created

    - `actor: APIActor or UserActor or UnauthenticatedUserActor or 9 more`

      - `APIActor object`

        - `type: optional "api_actor"`

          default: api_actor

        - `api_key_id: string`

        - `ip_address: string`

        - `user_agent: string`

      - `UserActor object`

        - `type: optional "user_actor"`

          default: user_actor

        - `email_address: string`

          format: email

        - `ip_address: string`

        - `user_agent: string`

        - `user_id: string`

      - `UnauthenticatedUserActor object`

        - `type: optional "unauthenticated_user_actor"`

          default: unauthenticated_user_actor

        - `ip_address: string`

        - `user_agent: string`

        - `unauthenticated_email_address: optional string or null`

          format: email

      - `AnthropicActor object`

        - `type: optional "anthropic_actor"`

          default: anthropic_actor

        - `email_address: optional string or null`

          format: email

      - `SystemActor object`

        Automated background processing performed by Anthropic systems, acting
        without a user or customer credential.

        - `type: optional "system_actor"`

          default: system_actor

        - `service: optional string or null`

          Name of the automated process that performed the action, when known.

      - `AgentActor object`

        An agent acting under its own identity rather than a user's.

        - `type: optional "agent_actor"`

          default: agent_actor

        - `agent_id: string`

          The agent's ID, such as "cagt_01HX...".

      - `AdminAPIKeyActor object`

        - `type: optional "admin_api_key_actor"`

          default: admin_api_key_actor

        - `admin_api_key_id: string`

        - `ip_address: string`

        - `user_agent: string`

      - `ServiceAccountActor object`

        - `type: optional "service_account_actor"`

          default: service_account_actor

        - `ip_address: string`

        - `service_account_id: string`

        - `user_agent: string`

      - `ScimDirectorySyncActor object`

        - `type: optional "scim_directory_sync_actor"`

          default: scim_directory_sync_actor

        - `directory_id: string`

        - `workos_event_id: string`

        - `idp_connection_type: optional string or null`

      - `FederatedIdentityActor object`

        A federated external workload authenticated via a verified OIDC token.

        Carries the verified issuer, subject, and audience claims from the
        presented JWT.

        - `type: optional "federated_identity_actor"`

          default: federated_identity_actor

        - `issuer: string`

        - `subject: string`

        - `audience: optional array of string`

        - `ip_address: optional string or null`

        - `user_agent: optional string or null`

      - `FederatedActor object`

        An external identity asserted by a trusted provider — a cloud-provider
        gateway or a customer-registered federation issuer — acting without an
        Anthropic-provisioned account or service account.

        - `type: optional "federated_actor"`

          default: federated_actor

        - `provider: Aws or Azure or Gcp or Oidc`

          - `Aws object`

            Asserting party: the AWS account the organization is bound to.

            - `type: optional "aws"`

              default: aws

            - `account_id: string`

            - `signed_principal: string`

              The AWS-signed ARN of the IAM principal that requested the token.

          - `Azure object`

            Asserting party: the Azure subscription the organization is bound to.

            - `type: optional "azure"`

              default: azure

            - `subscription_id: string`

          - `Gcp object`

            Asserting party: the GCP project the organization is bound to.

            - `type: optional "gcp"`

              default: gcp

            - `project_number: string`

          - `Oidc object`

            Asserting party: a customer-registered OIDC federation issuer.

            - `type: optional "oidc"`

              default: oidc

            - `issuer: optional string or null`

              The federation issuer's URL. Null when the presented credential failed verification.

        - `ip_address: optional string or null`

        - `subject: optional string or null`

          The provider's verified identifier for the caller; its form depends on the provider.

        - `user_agent: optional string or null`

      - `AttestedDeviceActor object`

        An attested mobile device authenticated via Apple App Attest.

        - `type: optional "attested_device_actor"`

          default: attested_device_actor

        - `external_client_id: string`

        - `kid_hash: string`

        - `ip_address: optional string or null`

        - `user_agent: optional string or null`

    - `request_type: string`

    - `id: optional string`

      Unique identifier for the activity e.g. 'activity_abcd1234'

    - `created_at: optional string`

      When this activity occurred.

      format: date-time

    - `organization_id: optional string or null`

      Organization ID this activity is associated with

    - `organization_uuid: optional string or null`

      Organization UUID where the activity occurred. Null when the activity is not tied to an organization (for example, login and logout events or calls to the Compliance API).

  - `AdminRequestResolved object`

    A member's request for admin action, such as a request for the Developer role, was approved or dismissed. Recorded even when the decision changed nothing else about the member.

    - `type: optional "admin_request_resolved"`

      default: admin_request_resolved

    - `actor: APIActor or UserActor or UnauthenticatedUserActor or 9 more`

      - `APIActor object`

        - `type: optional "api_actor"`

          default: api_actor

        - `api_key_id: string`

        - `ip_address: string`

        - `user_agent: string`

      - `UserActor object`

        - `type: optional "user_actor"`

          default: user_actor

        - `email_address: string`

          format: email

        - `ip_address: string`

        - `user_agent: string`

        - `user_id: string`

      - `UnauthenticatedUserActor object`

        - `type: optional "unauthenticated_user_actor"`

          default: unauthenticated_user_actor

        - `ip_address: string`

        - `user_agent: string`

        - `unauthenticated_email_address: optional string or null`

          format: email

      - `AnthropicActor object`

        - `type: optional "anthropic_actor"`

          default: anthropic_actor

        - `email_address: optional string or null`

          format: email

      - `SystemActor object`

        Automated background processing performed by Anthropic systems, acting
        without a user or customer credential.

        - `type: optional "system_actor"`

          default: system_actor

        - `service: optional string or null`

          Name of the automated process that performed the action, when known.

      - `AgentActor object`

        An agent acting under its own identity rather than a user's.

        - `type: optional "agent_actor"`

          default: agent_actor

        - `agent_id: string`

          The agent's ID, such as "cagt_01HX...".

      - `AdminAPIKeyActor object`

        - `type: optional "admin_api_key_actor"`

          default: admin_api_key_actor

        - `admin_api_key_id: string`

        - `ip_address: string`

        - `user_agent: string`

      - `ServiceAccountActor object`

        - `type: optional "service_account_actor"`

          default: service_account_actor

        - `ip_address: string`

        - `service_account_id: string`

        - `user_agent: string`

      - `ScimDirectorySyncActor object`

        - `type: optional "scim_directory_sync_actor"`

          default: scim_directory_sync_actor

        - `directory_id: string`

        - `workos_event_id: string`

        - `idp_connection_type: optional string or null`

      - `FederatedIdentityActor object`

        A federated external workload authenticated via a verified OIDC token.

        Carries the verified issuer, subject, and audience claims from the
        presented JWT.

        - `type: optional "federated_identity_actor"`

          default: federated_identity_actor

        - `issuer: string`

        - `subject: string`

        - `audience: optional array of string`

        - `ip_address: optional string or null`

        - `user_agent: optional string or null`

      - `FederatedActor object`

        An external identity asserted by a trusted provider — a cloud-provider
        gateway or a customer-registered federation issuer — acting without an
        Anthropic-provisioned account or service account.

        - `type: optional "federated_actor"`

          default: federated_actor

        - `provider: Aws or Azure or Gcp or Oidc`

          - `Aws object`

            Asserting party: the AWS account the organization is bound to.

            - `type: optional "aws"`

              default: aws

            - `account_id: string`

            - `signed_principal: string`

              The AWS-signed ARN of the IAM principal that requested the token.

          - `Azure object`

            Asserting party: the Azure subscription the organization is bound to.

            - `type: optional "azure"`

              default: azure

            - `subscription_id: string`

          - `Gcp object`

            Asserting party: the GCP project the organization is bound to.

            - `type: optional "gcp"`

              default: gcp

            - `project_number: string`

          - `Oidc object`

            Asserting party: a customer-registered OIDC federation issuer.

            - `type: optional "oidc"`

              default: oidc

            - `issuer: optional string or null`

              The federation issuer's URL. Null when the presented credential failed verification.

        - `ip_address: optional string or null`

        - `subject: optional string or null`

          The provider's verified identifier for the caller; its form depends on the provider.

        - `user_agent: optional string or null`

      - `AttestedDeviceActor object`

        An attested mobile device authenticated via Apple App Attest.

        - `type: optional "attested_device_actor"`

          default: attested_device_actor

        - `external_client_id: string`

        - `kid_hash: string`

        - `ip_address: optional string or null`

        - `user_agent: optional string or null`

    - `admin_request_id: string`

      Tagged ID (adrq_...) of the request that was answered.

    - `decision: "approved" or "dismissed" or "unspecified"`

      Whether the request was approved or dismissed.

      - `"approved"`

      - `"dismissed"`

      - `"unspecified"`

    - `request_type: string`

      The kind of request that was answered, for example "role_upgrade".

    - `id: optional string`

      Unique identifier for the activity e.g. 'activity_abcd1234'

    - `created_at: optional string`

      When this activity occurred.

      format: date-time

    - `organization_id: optional string or null`

      Organization ID this activity is associated with

    - `organization_uuid: optional string or null`

      Organization UUID where the activity occurred. Null when the activity is not tied to an organization (for example, login and logout events or calls to the Compliance API).

    - `requested_role: optional string or null`

      The role the member asked for, when the request was for a role.

    - `requester_user_id: optional string or null`

      The member who filed the request; unset for request types filed by no member account.

    - `resolution: optional "decision" or "unspecified" or null`

      How the request was resolved. `decision`: an admin of the organization approved or dismissed it. Omitted on records stored before this field existed. Values may be added over time.

      - `"decision"`

      - `"unspecified"`

  - `AdminSetupChecklistStepDelegated object`

    A step of the Claude Enterprise admin setup checklist was delegated to a teammate — an organization member, or an email address that has not joined the organization yet — replacing any earlier delegation of that step.

    - `type: optional "admin_setup_checklist_step_delegated"`

      default: admin_setup_checklist_step_delegated

    - `actor: APIActor or UserActor or UnauthenticatedUserActor or 9 more`

      - `APIActor object`

        - `type: optional "api_actor"`

          default: api_actor

        - `api_key_id: string`

        - `ip_address: string`

        - `user_agent: string`

      - `UserActor object`

        - `type: optional "user_actor"`

          default: user_actor

        - `email_address: string`

          format: email

        - `ip_address: string`

        - `user_agent: string`

        - `user_id: string`

      - `UnauthenticatedUserActor object`

        - `type: optional "unauthenticated_user_actor"`

          default: unauthenticated_user_actor

        - `ip_address: string`

        - `user_agent: string`

        - `unauthenticated_email_address: optional string or null`

          format: email

      - `AnthropicActor object`

        - `type: optional "anthropic_actor"`

          default: anthropic_actor

        - `email_address: optional string or null`

          format: email

      - `SystemActor object`

        Automated background processing performed by Anthropic systems, acting
        without a user or customer credential.

        - `type: optional "system_actor"`

          default: system_actor

        - `service: optional string or null`

          Name of the automated process that performed the action, when known.

      - `AgentActor object`

        An agent acting under its own identity rather than a user's.

        - `type: optional "agent_actor"`

          default: agent_actor

        - `agent_id: string`

          The agent's ID, such as "cagt_01HX...".

      - `AdminAPIKeyActor object`

        - `type: optional "admin_api_key_actor"`

          default: admin_api_key_actor

        - `admin_api_key_id: string`

        - `ip_address: string`

        - `user_agent: string`

      - `ServiceAccountActor object`

        - `type: optional "service_account_actor"`

          default: service_account_actor

        - `ip_address: string`

        - `service_account_id: string`

        - `user_agent: string`

      - `ScimDirectorySyncActor object`

        - `type: optional "scim_directory_sync_actor"`

          default: scim_directory_sync_actor

        - `directory_id: string`

        - `workos_event_id: string`

        - `idp_connection_type: optional string or null`

      - `FederatedIdentityActor object`

        A federated external workload authenticated via a verified OIDC token.

        Carries the verified issuer, subject, and audience claims from the
        presented JWT.

        - `type: optional "federated_identity_actor"`

          default: federated_identity_actor

        - `issuer: string`

        - `subject: string`

        - `audience: optional array of string`

        - `ip_address: optional string or null`

        - `user_agent: optional string or null`

      - `FederatedActor object`

        An external identity asserted by a trusted provider — a cloud-provider
        gateway or a customer-registered federation issuer — acting without an
        Anthropic-provisioned account or service account.

        - `type: optional "federated_actor"`

          default: federated_actor

        - `provider: Aws or Azure or Gcp or Oidc`

          - `Aws object`

            Asserting party: the AWS account the organization is bound to.

            - `type: optional "aws"`

              default: aws

            - `account_id: string`

            - `signed_principal: string`

              The AWS-signed ARN of the IAM principal that requested the token.

          - `Azure object`

            Asserting party: the Azure subscription the organization is bound to.

            - `type: optional "azure"`

              default: azure

            - `subscription_id: string`

          - `Gcp object`

            Asserting party: the GCP project the organization is bound to.

            - `type: optional "gcp"`

              default: gcp

            - `project_number: string`

          - `Oidc object`

            Asserting party: a customer-registered OIDC federation issuer.

            - `type: optional "oidc"`

              default: oidc

            - `issuer: optional string or null`

              The federation issuer's URL. Null when the presented credential failed verification.

        - `ip_address: optional string or null`

        - `subject: optional string or null`

          The provider's verified identifier for the caller; its form depends on the provider.

        - `user_agent: optional string or null`

      - `AttestedDeviceActor object`

        An attested mobile device authenticated via Apple App Attest.

        - `type: optional "attested_device_actor"`

          default: attested_device_actor

        - `external_client_id: string`

        - `kid_hash: string`

        - `ip_address: optional string or null`

        - `user_agent: optional string or null`

    - `step: string`

      The checklist step that was delegated, for example `enable_sso` or `verify_domain`.

    - `id: optional string`

      Unique identifier for the activity e.g. 'activity_abcd1234'

    - `created_at: optional string`

      When this activity occurred.

      format: date-time

    - `delegate_email: optional string or null`

      Email address the step was delegated to; present only when the delegate is not yet an organization member.

    - `delegate_user_id: optional string or null`

      Tagged ID of the organization member the step was delegated to; absent when the step was delegated to an email address that has not joined the organization.

    - `organization_id: optional string or null`

      Organization ID this activity is associated with

    - `organization_uuid: optional string or null`

      Organization UUID where the activity occurred. Null when the activity is not tied to an organization (for example, login and logout events or calls to the Compliance API).

  - `AdminSetupChecklistStepDelegationCancelled object`

    The delegation of a Claude Enterprise admin setup checklist step was cancelled.

    - `type: optional "admin_setup_checklist_step_delegation_cancelled"`

      default: admin_setup_checklist_step_delegation_cancelled

    - `actor: APIActor or UserActor or UnauthenticatedUserActor or 9 more`

      - `APIActor object`

        - `type: optional "api_actor"`

          default: api_actor

        - `api_key_id: string`

        - `ip_address: string`

        - `user_agent: string`

      - `UserActor object`

        - `type: optional "user_actor"`

          default: user_actor

        - `email_address: string`

          format: email

        - `ip_address: string`

        - `user_agent: string`

        - `user_id: string`

      - `UnauthenticatedUserActor object`

        - `type: optional "unauthenticated_user_actor"`

          default: unauthenticated_user_actor

        - `ip_address: string`

        - `user_agent: string`

        - `unauthenticated_email_address: optional string or null`

          format: email

      - `AnthropicActor object`

        - `type: optional "anthropic_actor"`

          default: anthropic_actor

        - `email_address: optional string or null`

          format: email

      - `SystemActor object`

        Automated background processing performed by Anthropic systems, acting
        without a user or customer credential.

        - `type: optional "system_actor"`

          default: system_actor

        - `service: optional string or null`

          Name of the automated process that performed the action, when known.

      - `AgentActor object`

        An agent acting under its own identity rather than a user's.

        - `type: optional "agent_actor"`

          default: agent_actor

        - `agent_id: string`

          The agent's ID, such as "cagt_01HX...".

      - `AdminAPIKeyActor object`

        - `type: optional "admin_api_key_actor"`

          default: admin_api_key_actor

        - `admin_api_key_id: string`

        - `ip_address: string`

        - `user_agent: string`

      - `ServiceAccountActor object`

        - `type: optional "service_account_actor"`

          default: service_account_actor

        - `ip_address: string`

        - `service_account_id: string`

        - `user_agent: string`

      - `ScimDirectorySyncActor object`

        - `type: optional "scim_directory_sync_actor"`

          default: scim_directory_sync_actor

        - `directory_id: string`

        - `workos_event_id: string`

        - `idp_connection_type: optional string or null`

      - `FederatedIdentityActor object`

        A federated external workload authenticated via a verified OIDC token.

        Carries the verified issuer, subject, and audience claims from the
        presented JWT.

        - `type: optional "federated_identity_actor"`

          default: federated_identity_actor

        - `issuer: string`

        - `subject: string`

        - `audience: optional array of string`

        - `ip_address: optional string or null`

        - `user_agent: optional string or null`

      - `FederatedActor object`

        An external identity asserted by a trusted provider — a cloud-provider
        gateway or a customer-registered federation issuer — acting without an
        Anthropic-provisioned account or service account.

        - `type: optional "federated_actor"`

          default: federated_actor

        - `provider: Aws or Azure or Gcp or Oidc`

          - `Aws object`

            Asserting party: the AWS account the organization is bound to.

            - `type: optional "aws"`

              default: aws

            - `account_id: string`

            - `signed_principal: string`

              The AWS-signed ARN of the IAM principal that requested the token.

          - `Azure object`

            Asserting party: the Azure subscription the organization is bound to.

            - `type: optional "azure"`

              default: azure

            - `subscription_id: string`

          - `Gcp object`

            Asserting party: the GCP project the organization is bound to.

            - `type: optional "gcp"`

              default: gcp

            - `project_number: string`

          - `Oidc object`

            Asserting party: a customer-registered OIDC federation issuer.

            - `type: optional "oidc"`

              default: oidc

            - `issuer: optional string or null`

              The federation issuer's URL. Null when the presented credential failed verification.

        - `ip_address: optional string or null`

        - `subject: optional string or null`

          The provider's verified identifier for the caller; its form depends on the provider.

        - `user_agent: optional string or null`

      - `AttestedDeviceActor object`

        An attested mobile device authenticated via Apple App Attest.

        - `type: optional "attested_device_actor"`

          default: attested_device_actor

        - `external_client_id: string`

        - `kid_hash: string`

        - `ip_address: optional string or null`

        - `user_agent: optional string or null`

    - `step: string`

      The checklist step whose delegation was cancelled.

    - `id: optional string`

      Unique identifier for the activity e.g. 'activity_abcd1234'

    - `created_at: optional string`

      When this activity occurred.

      format: date-time

    - `organization_id: optional string or null`

      Organization ID this activity is associated with

    - `organization_uuid: optional string or null`

      Organization UUID where the activity occurred. Null when the activity is not tied to an organization (for example, login and logout events or calls to the Compliance API).

  - `AgeVerified object`

    User age was verified.

    This activity type is retired: this feed no longer records age
    verifications. Activities of this type recorded earlier are still returned.

    - `type: optional "age_verified"`

      default: age_verified

    - `actor: APIActor or UserActor or UnauthenticatedUserActor or 9 more`

      - `APIActor object`

        - `type: optional "api_actor"`

          default: api_actor

        - `api_key_id: string`

        - `ip_address: string`

        - `user_agent: string`

      - `UserActor object`

        - `type: optional "user_actor"`

          default: user_actor

        - `email_address: string`

          format: email

        - `ip_address: string`

        - `user_agent: string`

        - `user_id: string`

      - `UnauthenticatedUserActor object`

        - `type: optional "unauthenticated_user_actor"`

          default: unauthenticated_user_actor

        - `ip_address: string`

        - `user_agent: string`

        - `unauthenticated_email_address: optional string or null`

          format: email

      - `AnthropicActor object`

        - `type: optional "anthropic_actor"`

          default: anthropic_actor

        - `email_address: optional string or null`

          format: email

      - `SystemActor object`

        Automated background processing performed by Anthropic systems, acting
        without a user or customer credential.

        - `type: optional "system_actor"`

          default: system_actor

        - `service: optional string or null`

          Name of the automated process that performed the action, when known.

      - `AgentActor object`

        An agent acting under its own identity rather than a user's.

        - `type: optional "agent_actor"`

          default: agent_actor

        - `agent_id: string`

          The agent's ID, such as "cagt_01HX...".

      - `AdminAPIKeyActor object`

        - `type: optional "admin_api_key_actor"`

          default: admin_api_key_actor

        - `admin_api_key_id: string`

        - `ip_address: string`

        - `user_agent: string`

      - `ServiceAccountActor object`

        - `type: optional "service_account_actor"`

          default: service_account_actor

        - `ip_address: string`

        - `service_account_id: string`

        - `user_agent: string`

      - `ScimDirectorySyncActor object`

        - `type: optional "scim_directory_sync_actor"`

          default: scim_directory_sync_actor

        - `directory_id: string`

        - `workos_event_id: string`

        - `idp_connection_type: optional string or null`

      - `FederatedIdentityActor object`

        A federated external workload authenticated via a verified OIDC token.

        Carries the verified issuer, subject, and audience claims from the
        presented JWT.

        - `type: optional "federated_identity_actor"`

          default: federated_identity_actor

        - `issuer: string`

        - `subject: string`

        - `audience: optional array of string`

        - `ip_address: optional string or null`

        - `user_agent: optional string or null`

      - `FederatedActor object`

        An external identity asserted by a trusted provider — a cloud-provider
        gateway or a customer-registered federation issuer — acting without an
        Anthropic-provisioned account or service account.

        - `type: optional "federated_actor"`

          default: federated_actor

        - `provider: Aws or Azure or Gcp or Oidc`

          - `Aws object`

            Asserting party: the AWS account the organization is bound to.

            - `type: optional "aws"`

              default: aws

            - `account_id: string`

            - `signed_principal: string`

              The AWS-signed ARN of the IAM principal that requested the token.

          - `Azure object`

            Asserting party: the Azure subscription the organization is bound to.

            - `type: optional "azure"`

              default: azure

            - `subscription_id: string`

          - `Gcp object`

            Asserting party: the GCP project the organization is bound to.

            - `type: optional "gcp"`

              default: gcp

            - `project_number: string`

          - `Oidc object`

            Asserting party: a customer-registered OIDC federation issuer.

            - `type: optional "oidc"`

              default: oidc

            - `issuer: optional string or null`

              The federation issuer's URL. Null when the presented credential failed verification.

        - `ip_address: optional string or null`

        - `subject: optional string or null`

          The provider's verified identifier for the caller; its form depends on the provider.

        - `user_agent: optional string or null`

      - `AttestedDeviceActor object`

        An attested mobile device authenticated via Apple App Attest.

        - `type: optional "attested_device_actor"`

          default: attested_device_actor

        - `external_client_id: string`

        - `kid_hash: string`

        - `ip_address: optional string or null`

        - `user_agent: optional string or null`

    - `id: optional string`

      Unique identifier for the activity e.g. 'activity_abcd1234'

    - `created_at: optional string`

      When this activity occurred.

      format: date-time

    - `organization_id: optional string or null`

      Organization ID this activity is associated with

    - `organization_uuid: optional string or null`

      Organization UUID where the activity occurred. Null when the activity is not tied to an organization (for example, login and logout events or calls to the Compliance API).

  - `AnonymousMobileLoginAttempted object`

    Anonymous mobile login was attempted.

    - `type: optional "anonymous_mobile_login_attempted"`

      default: anonymous_mobile_login_attempted

    - `actor: APIActor or UserActor or UnauthenticatedUserActor or 9 more`

      - `APIActor object`

        - `type: optional "api_actor"`

          default: api_actor

        - `api_key_id: string`

        - `ip_address: string`

        - `user_agent: string`

      - `UserActor object`

        - `type: optional "user_actor"`

          default: user_actor

        - `email_address: string`

          format: email

        - `ip_address: string`

        - `user_agent: string`

        - `user_id: string`

      - `UnauthenticatedUserActor object`

        - `type: optional "unauthenticated_user_actor"`

          default: unauthenticated_user_actor

        - `ip_address: string`

        - `user_agent: string`

        - `unauthenticated_email_address: optional string or null`

          format: email

      - `AnthropicActor object`

        - `type: optional "anthropic_actor"`

          default: anthropic_actor

        - `email_address: optional string or null`

          format: email

      - `SystemActor object`

        Automated background processing performed by Anthropic systems, acting
        without a user or customer credential.

        - `type: optional "system_actor"`

          default: system_actor

        - `service: optional string or null`

          Name of the automated process that performed the action, when known.

      - `AgentActor object`

        An agent acting under its own identity rather than a user's.

        - `type: optional "agent_actor"`

          default: agent_actor

        - `agent_id: string`

          The agent's ID, such as "cagt_01HX...".

      - `AdminAPIKeyActor object`

        - `type: optional "admin_api_key_actor"`

          default: admin_api_key_actor

        - `admin_api_key_id: string`

        - `ip_address: string`

        - `user_agent: string`

      - `ServiceAccountActor object`

        - `type: optional "service_account_actor"`

          default: service_account_actor

        - `ip_address: string`

        - `service_account_id: string`

        - `user_agent: string`

      - `ScimDirectorySyncActor object`

        - `type: optional "scim_directory_sync_actor"`

          default: scim_directory_sync_actor

        - `directory_id: string`

        - `workos_event_id: string`

        - `idp_connection_type: optional string or null`

      - `FederatedIdentityActor object`

        A federated external workload authenticated via a verified OIDC token.

        Carries the verified issuer, subject, and audience claims from the
        presented JWT.

        - `type: optional "federated_identity_actor"`

          default: federated_identity_actor

        - `issuer: string`

        - `subject: string`

        - `audience: optional array of string`

        - `ip_address: optional string or null`

        - `user_agent: optional string or null`

      - `FederatedActor object`

        An external identity asserted by a trusted provider — a cloud-provider
        gateway or a customer-registered federation issuer — acting without an
        Anthropic-provisioned account or service account.

        - `type: optional "federated_actor"`

          default: federated_actor

        - `provider: Aws or Azure or Gcp or Oidc`

          - `Aws object`

            Asserting party: the AWS account the organization is bound to.

            - `type: optional "aws"`

              default: aws

            - `account_id: string`

            - `signed_principal: string`

              The AWS-signed ARN of the IAM principal that requested the token.

          - `Azure object`

            Asserting party: the Azure subscription the organization is bound to.

            - `type: optional "azure"`

              default: azure

            - `subscription_id: string`

          - `Gcp object`

            Asserting party: the GCP project the organization is bound to.

            - `type: optional "gcp"`

              default: gcp

            - `project_number: string`

          - `Oidc object`

            Asserting party: a customer-registered OIDC federation issuer.

            - `type: optional "oidc"`

              default: oidc

            - `issuer: optional string or null`

              The federation issuer's URL. Null when the presented credential failed verification.

        - `ip_address: optional string or null`

        - `subject: optional string or null`

          The provider's verified identifier for the caller; its form depends on the provider.

        - `user_agent: optional string or null`

      - `AttestedDeviceActor object`

        An attested mobile device authenticated via Apple App Attest.

        - `type: optional "attested_device_actor"`

          default: attested_device_actor

        - `external_client_id: string`

        - `kid_hash: string`

        - `ip_address: optional string or null`

        - `user_agent: optional string or null`

    - `id: optional string`

      Unique identifier for the activity e.g. 'activity_abcd1234'

    - `created_at: optional string`

      When this activity occurred.

      format: date-time

    - `organization_id: optional string or null`

      Organization ID this activity is associated with

    - `organization_uuid: optional string or null`

      Organization UUID where the activity occurred. Null when the activity is not tied to an organization (for example, login and logout events or calls to the Compliance API).

  - `AnthropicAccess object`

    An Anthropic employee accessed customer data under a permitted access reason.

    - `type: optional "anthropic_access"`

      default: anthropic_access

    - `actor: APIActor or UserActor or UnauthenticatedUserActor or 9 more`

      - `APIActor object`

        - `type: optional "api_actor"`

          default: api_actor

        - `api_key_id: string`

        - `ip_address: string`

        - `user_agent: string`

      - `UserActor object`

        - `type: optional "user_actor"`

          default: user_actor

        - `email_address: string`

          format: email

        - `ip_address: string`

        - `user_agent: string`

        - `user_id: string`

      - `UnauthenticatedUserActor object`

        - `type: optional "unauthenticated_user_actor"`

          default: unauthenticated_user_actor

        - `ip_address: string`

        - `user_agent: string`

        - `unauthenticated_email_address: optional string or null`

          format: email

      - `AnthropicActor object`

        - `type: optional "anthropic_actor"`

          default: anthropic_actor

        - `email_address: optional string or null`

          format: email

      - `SystemActor object`

        Automated background processing performed by Anthropic systems, acting
        without a user or customer credential.

        - `type: optional "system_actor"`

          default: system_actor

        - `service: optional string or null`

          Name of the automated process that performed the action, when known.

      - `AgentActor object`

        An agent acting under its own identity rather than a user's.

        - `type: optional "agent_actor"`

          default: agent_actor

        - `agent_id: string`

          The agent's ID, such as "cagt_01HX...".

      - `AdminAPIKeyActor object`

        - `type: optional "admin_api_key_actor"`

          default: admin_api_key_actor

        - `admin_api_key_id: string`

        - `ip_address: string`

        - `user_agent: string`

      - `ServiceAccountActor object`

        - `type: optional "service_account_actor"`

          default: service_account_actor

        - `ip_address: string`

        - `service_account_id: string`

        - `user_agent: string`

      - `ScimDirectorySyncActor object`

        - `type: optional "scim_directory_sync_actor"`

          default: scim_directory_sync_actor

        - `directory_id: string`

        - `workos_event_id: string`

        - `idp_connection_type: optional string or null`

      - `FederatedIdentityActor object`

        A federated external workload authenticated via a verified OIDC token.

        Carries the verified issuer, subject, and audience claims from the
        presented JWT.

        - `type: optional "federated_identity_actor"`

          default: federated_identity_actor

        - `issuer: string`

        - `subject: string`

        - `audience: optional array of string`

        - `ip_address: optional string or null`

        - `user_agent: optional string or null`

      - `FederatedActor object`

        An external identity asserted by a trusted provider — a cloud-provider
        gateway or a customer-registered federation issuer — acting without an
        Anthropic-provisioned account or service account.

        - `type: optional "federated_actor"`

          default: federated_actor

        - `provider: Aws or Azure or Gcp or Oidc`

          - `Aws object`

            Asserting party: the AWS account the organization is bound to.

            - `type: optional "aws"`

              default: aws

            - `account_id: string`

            - `signed_principal: string`

              The AWS-signed ARN of the IAM principal that requested the token.

          - `Azure object`

            Asserting party: the Azure subscription the organization is bound to.

            - `type: optional "azure"`

              default: azure

            - `subscription_id: string`

          - `Gcp object`

            Asserting party: the GCP project the organization is bound to.

            - `type: optional "gcp"`

              default: gcp

            - `project_number: string`

          - `Oidc object`

            Asserting party: a customer-registered OIDC federation issuer.

            - `type: optional "oidc"`

              default: oidc

            - `issuer: optional string or null`

              The federation issuer's URL. Null when the presented credential failed verification.

        - `ip_address: optional string or null`

        - `subject: optional string or null`

          The provider's verified identifier for the caller; its form depends on the provider.

        - `user_agent: optional string or null`

      - `AttestedDeviceActor object`

        An attested mobile device authenticated via Apple App Attest.

        - `type: optional "attested_device_actor"`

          default: attested_device_actor

        - `external_client_id: string`

        - `kid_hash: string`

        - `ip_address: optional string or null`

        - `user_agent: optional string or null`

    - `reason_code: "incident_response" or "safety_review" or "unspecified"`

      The permitted access reason under which the data was accessed.

      - `"incident_response"`

      - `"safety_review"`

      - `"unspecified"`

    - `id: optional string`

      Unique identifier for the activity e.g. 'activity_abcd1234'

    - `accessed_at: optional string or null`

      When the data was accessed.

      format: date-time

    - `accessor_department: optional string or null`

      The team or department of the Anthropic employee who accessed the data.

    - `created_at: optional string`

      When this activity occurred.

      format: date-time

    - `organization_id: optional string or null`

      Organization ID this activity is associated with

    - `organization_uuid: optional string or null`

      Organization UUID where the activity occurred. Null when the activity is not tied to an organization (for example, login and logout events or calls to the Compliance API).

    - `resource_details: optional object or null`

      The resource that was accessed. Some records do not name one.

      - `type: string`

        The kind of resource, for example "message" (a Messages API request). More kinds will be added, so clients should accept any value.

      - `id: string`

        The resource's identifier as the organization knows it, e.g. the tagged ID "msg_01HX...".

    - `transparency_log_leaf_index: optional number or null`

      The transparency log's org-scoped leaf index for this activity, when it was ingested through the tamper-evident log. An UNVERIFIED lookup hint: presence is never evidence of log inclusion — verify via the log's inclusion proof before treating the activity as tamper-logged. Absent for activities recorded before transparency-log coverage or outside it.

    - `user_profile_id: optional string or null`

      Tagged ID of the user profile the accessed data was created under, e.g. "uprof_01HX...". Present only when the data was created under a user profile.

    - `workspace_id: optional string or null`

      Tagged workspace ID, e.g. "wrkspc_01HX...". Not set when the data is not attributed to a workspace.

    - `workspace_uuid: optional string or null`

      **Deprecated**

      The workspace's ID as a UUID. Deprecated: use workspace_id instead.

  - `APIKeyCreated object`

    Activity logged when a new API key is created.

    - `type: optional "api_key_created"`

      default: api_key_created

    - `actor: APIActor or UserActor or UnauthenticatedUserActor or 9 more`

      - `APIActor object`

        - `type: optional "api_actor"`

          default: api_actor

        - `api_key_id: string`

        - `ip_address: string`

        - `user_agent: string`

      - `UserActor object`

        - `type: optional "user_actor"`

          default: user_actor

        - `email_address: string`

          format: email

        - `ip_address: string`

        - `user_agent: string`

        - `user_id: string`

      - `UnauthenticatedUserActor object`

        - `type: optional "unauthenticated_user_actor"`

          default: unauthenticated_user_actor

        - `ip_address: string`

        - `user_agent: string`

        - `unauthenticated_email_address: optional string or null`

          format: email

      - `AnthropicActor object`

        - `type: optional "anthropic_actor"`

          default: anthropic_actor

        - `email_address: optional string or null`

          format: email

      - `SystemActor object`

        Automated background processing performed by Anthropic systems, acting
        without a user or customer credential.

        - `type: optional "system_actor"`

          default: system_actor

        - `service: optional string or null`

          Name of the automated process that performed the action, when known.

      - `AgentActor object`

        An agent acting under its own identity rather than a user's.

        - `type: optional "agent_actor"`

          default: agent_actor

        - `agent_id: string`

          The agent's ID, such as "cagt_01HX...".

      - `AdminAPIKeyActor object`

        - `type: optional "admin_api_key_actor"`

          default: admin_api_key_actor

        - `admin_api_key_id: string`

        - `ip_address: string`

        - `user_agent: string`

      - `ServiceAccountActor object`

        - `type: optional "service_account_actor"`

          default: service_account_actor

        - `ip_address: string`

        - `service_account_id: string`

        - `user_agent: string`

      - `ScimDirectorySyncActor object`

        - `type: optional "scim_directory_sync_actor"`

          default: scim_directory_sync_actor

        - `directory_id: string`

        - `workos_event_id: string`

        - `idp_connection_type: optional string or null`

      - `FederatedIdentityActor object`

        A federated external workload authenticated via a verified OIDC token.

        Carries the verified issuer, subject, and audience claims from the
        presented JWT.

        - `type: optional "federated_identity_actor"`

          default: federated_identity_actor

        - `issuer: string`

        - `subject: string`

        - `audience: optional array of string`

        - `ip_address: optional string or null`

        - `user_agent: optional string or null`

      - `FederatedActor object`

        An external identity asserted by a trusted provider — a cloud-provider
        gateway or a customer-registered federation issuer — acting without an
        Anthropic-provisioned account or service account.

        - `type: optional "federated_actor"`

          default: federated_actor

        - `provider: Aws or Azure or Gcp or Oidc`

          - `Aws object`

            Asserting party: the AWS account the organization is bound to.

            - `type: optional "aws"`

              default: aws

            - `account_id: string`

            - `signed_principal: string`

              The AWS-signed ARN of the IAM principal that requested the token.

          - `Azure object`

            Asserting party: the Azure subscription the organization is bound to.

            - `type: optional "azure"`

              default: azure

            - `subscription_id: string`

          - `Gcp object`

            Asserting party: the GCP project the organization is bound to.

            - `type: optional "gcp"`

              default: gcp

            - `project_number: string`

          - `Oidc object`

            Asserting party: a customer-registered OIDC federation issuer.

            - `type: optional "oidc"`

              default: oidc

            - `issuer: optional string or null`

              The federation issuer's URL. Null when the presented credential failed verification.

        - `ip_address: optional string or null`

        - `subject: optional string or null`

          The provider's verified identifier for the caller; its form depends on the provider.

        - `user_agent: optional string or null`

      - `AttestedDeviceActor object`

        An attested mobile device authenticated via Apple App Attest.

        - `type: optional "attested_device_actor"`

          default: attested_device_actor

        - `external_client_id: string`

        - `kid_hash: string`

        - `ip_address: optional string or null`

        - `user_agent: optional string or null`

    - `api_key_id: string`

      The tagged ID of the created API key

    - `id: optional string`

      Unique identifier for the activity e.g. 'activity_abcd1234'

    - `created_at: optional string`

      When this activity occurred.

      format: date-time

    - `organization_id: optional string or null`

      Organization ID this activity is associated with

    - `organization_uuid: optional string or null`

      Organization UUID where the activity occurred. Null when the activity is not tied to an organization (for example, login and logout events or calls to the Compliance API).

    - `restricted_to_organization: optional boolean or null`

      Whether the key was restricted to the creating organization, rather than granted access across the whole parent organization

    - `scopes: optional array of string`

      The scopes for this API key

  - `AppleWatchLoginSucceeded object`

    A user's Apple Watch was signed in to Claude through the Claude app on their iPhone.

    - `type: optional "apple_watch_login_succeeded"`

      default: apple_watch_login_succeeded

    - `actor: APIActor or UserActor or UnauthenticatedUserActor or 9 more`

      - `APIActor object`

        - `type: optional "api_actor"`

          default: api_actor

        - `api_key_id: string`

        - `ip_address: string`

        - `user_agent: string`

      - `UserActor object`

        - `type: optional "user_actor"`

          default: user_actor

        - `email_address: string`

          format: email

        - `ip_address: string`

        - `user_agent: string`

        - `user_id: string`

      - `UnauthenticatedUserActor object`

        - `type: optional "unauthenticated_user_actor"`

          default: unauthenticated_user_actor

        - `ip_address: string`

        - `user_agent: string`

        - `unauthenticated_email_address: optional string or null`

          format: email

      - `AnthropicActor object`

        - `type: optional "anthropic_actor"`

          default: anthropic_actor

        - `email_address: optional string or null`

          format: email

      - `SystemActor object`

        Automated background processing performed by Anthropic systems, acting
        without a user or customer credential.

        - `type: optional "system_actor"`

          default: system_actor

        - `service: optional string or null`

          Name of the automated process that performed the action, when known.

      - `AgentActor object`

        An agent acting under its own identity rather than a user's.

        - `type: optional "agent_actor"`

          default: agent_actor

        - `agent_id: string`

          The agent's ID, such as "cagt_01HX...".

      - `AdminAPIKeyActor object`

        - `type: optional "admin_api_key_actor"`

          default: admin_api_key_actor

        - `admin_api_key_id: string`

        - `ip_address: string`

        - `user_agent: string`

      - `ServiceAccountActor object`

        - `type: optional "service_account_actor"`

          default: service_account_actor

        - `ip_address: string`

        - `service_account_id: string`

        - `user_agent: string`

      - `ScimDirectorySyncActor object`

        - `type: optional "scim_directory_sync_actor"`

          default: scim_directory_sync_actor

        - `directory_id: string`

        - `workos_event_id: string`

        - `idp_connection_type: optional string or null`

      - `FederatedIdentityActor object`

        A federated external workload authenticated via a verified OIDC token.

        Carries the verified issuer, subject, and audience claims from the
        presented JWT.

        - `type: optional "federated_identity_actor"`

          default: federated_identity_actor

        - `issuer: string`

        - `subject: string`

        - `audience: optional array of string`

        - `ip_address: optional string or null`

        - `user_agent: optional string or null`

      - `FederatedActor object`

        An external identity asserted by a trusted provider — a cloud-provider
        gateway or a customer-registered federation issuer — acting without an
        Anthropic-provisioned account or service account.

        - `type: optional "federated_actor"`

          default: federated_actor

        - `provider: Aws or Azure or Gcp or Oidc`

          - `Aws object`

            Asserting party: the AWS account the organization is bound to.

            - `type: optional "aws"`

              default: aws

            - `account_id: string`

            - `signed_principal: string`

              The AWS-signed ARN of the IAM principal that requested the token.

          - `Azure object`

            Asserting party: the Azure subscription the organization is bound to.

            - `type: optional "azure"`

              default: azure

            - `subscription_id: string`

          - `Gcp object`

            Asserting party: the GCP project the organization is bound to.

            - `type: optional "gcp"`

              default: gcp

            - `project_number: string`

          - `Oidc object`

            Asserting party: a customer-registered OIDC federation issuer.

            - `type: optional "oidc"`

              default: oidc

            - `issuer: optional string or null`

              The federation issuer's URL. Null when the presented credential failed verification.

        - `ip_address: optional string or null`

        - `subject: optional string or null`

          The provider's verified identifier for the caller; its form depends on the provider.

        - `user_agent: optional string or null`

      - `AttestedDeviceActor object`

        An attested mobile device authenticated via Apple App Attest.

        - `type: optional "attested_device_actor"`

          default: attested_device_actor

        - `external_client_id: string`

        - `kid_hash: string`

        - `ip_address: optional string or null`

        - `user_agent: optional string or null`

    - `id: optional string`

      Unique identifier for the activity e.g. 'activity_abcd1234'

    - `created_at: optional string`

      When this activity occurred.

      format: date-time

    - `organization_id: optional string or null`

      Organization ID this activity is associated with

    - `organization_uuid: optional string or null`

      Organization UUID where the activity occurred. Null when the activity is not tied to an organization (for example, login and logout events or calls to the Compliance API).

  - `ClaudeArtifactAccessFailed object`

    An attempt to access an artifact failed.

    - `type: optional "claude_artifact_access_failed"`

      default: claude_artifact_access_failed

    - `actor: APIActor or UserActor or UnauthenticatedUserActor or 9 more`

      - `APIActor object`

        - `type: optional "api_actor"`

          default: api_actor

        - `api_key_id: string`

        - `ip_address: string`

        - `user_agent: string`

      - `UserActor object`

        - `type: optional "user_actor"`

          default: user_actor

        - `email_address: string`

          format: email

        - `ip_address: string`

        - `user_agent: string`

        - `user_id: string`

      - `UnauthenticatedUserActor object`

        - `type: optional "unauthenticated_user_actor"`

          default: unauthenticated_user_actor

        - `ip_address: string`

        - `user_agent: string`

        - `unauthenticated_email_address: optional string or null`

          format: email

      - `AnthropicActor object`

        - `type: optional "anthropic_actor"`

          default: anthropic_actor

        - `email_address: optional string or null`

          format: email

      - `SystemActor object`

        Automated background processing performed by Anthropic systems, acting
        without a user or customer credential.

        - `type: optional "system_actor"`

          default: system_actor

        - `service: optional string or null`

          Name of the automated process that performed the action, when known.

      - `AgentActor object`

        An agent acting under its own identity rather than a user's.

        - `type: optional "agent_actor"`

          default: agent_actor

        - `agent_id: string`

          The agent's ID, such as "cagt_01HX...".

      - `AdminAPIKeyActor object`

        - `type: optional "admin_api_key_actor"`

          default: admin_api_key_actor

        - `admin_api_key_id: string`

        - `ip_address: string`

        - `user_agent: string`

      - `ServiceAccountActor object`

        - `type: optional "service_account_actor"`

          default: service_account_actor

        - `ip_address: string`

        - `service_account_id: string`

        - `user_agent: string`

      - `ScimDirectorySyncActor object`

        - `type: optional "scim_directory_sync_actor"`

          default: scim_directory_sync_actor

        - `directory_id: string`

        - `workos_event_id: string`

        - `idp_connection_type: optional string or null`

      - `FederatedIdentityActor object`

        A federated external workload authenticated via a verified OIDC token.

        Carries the verified issuer, subject, and audience claims from the
        presented JWT.

        - `type: optional "federated_identity_actor"`

          default: federated_identity_actor

        - `issuer: string`

        - `subject: string`

        - `audience: optional array of string`

        - `ip_address: optional string or null`

        - `user_agent: optional string or null`

      - `FederatedActor object`

        An external identity asserted by a trusted provider — a cloud-provider
        gateway or a customer-registered federation issuer — acting without an
        Anthropic-provisioned account or service account.

        - `type: optional "federated_actor"`

          default: federated_actor

        - `provider: Aws or Azure or Gcp or Oidc`

          - `Aws object`

            Asserting party: the AWS account the organization is bound to.

            - `type: optional "aws"`

              default: aws

            - `account_id: string`

            - `signed_principal: string`

              The AWS-signed ARN of the IAM principal that requested the token.

          - `Azure object`

            Asserting party: the Azure subscription the organization is bound to.

            - `type: optional "azure"`

              default: azure

            - `subscription_id: string`

          - `Gcp object`

            Asserting party: the GCP project the organization is bound to.

            - `type: optional "gcp"`

              default: gcp

            - `project_number: string`

          - `Oidc object`

            Asserting party: a customer-registered OIDC federation issuer.

            - `type: optional "oidc"`

              default: oidc

            - `issuer: optional string or null`

              The federation issuer's URL. Null when the presented credential failed verification.

        - `ip_address: optional string or null`

        - `subject: optional string or null`

          The provider's verified identifier for the caller; its form depends on the provider.

        - `user_agent: optional string or null`

      - `AttestedDeviceActor object`

        An attested mobile device authenticated via Apple App Attest.

        - `type: optional "attested_device_actor"`

          default: attested_device_actor

        - `external_client_id: string`

        - `kid_hash: string`

        - `ip_address: optional string or null`

        - `user_agent: optional string or null`

    - `id: optional string`

      Unique identifier for the activity e.g. 'activity_abcd1234'

    - `claude_artifact_id: optional string or null`

      The artifact's identifier, when known.

    - `claude_artifact_version_id: optional string or null`

      The version of the artifact the user attempted to access, when known.

    - `created_at: optional string`

      When this activity occurred.

      format: date-time

    - `organization_id: optional string or null`

      Organization ID this activity is associated with

    - `organization_uuid: optional string or null`

      Organization UUID where the activity occurred. Null when the activity is not tied to an organization (for example, login and logout events or calls to the Compliance API).

    - `reason: optional string or null`

      The reason access was denied, when recorded.

  - `ClaudeArtifactCommented object`

    Comment activity on a published artifact: a comment was added, a thread's resolved state was changed, or a thread was deleted. The actor is the user who performed the action; the comment text itself is stored with the artifact and is not part of this record.

    - `type: optional "claude_artifact_commented"`

      default: claude_artifact_commented

    - `actor: APIActor or UserActor or UnauthenticatedUserActor or 9 more`

      - `APIActor object`

        - `type: optional "api_actor"`

          default: api_actor

        - `api_key_id: string`

        - `ip_address: string`

        - `user_agent: string`

      - `UserActor object`

        - `type: optional "user_actor"`

          default: user_actor

        - `email_address: string`

          format: email

        - `ip_address: string`

        - `user_agent: string`

        - `user_id: string`

      - `UnauthenticatedUserActor object`

        - `type: optional "unauthenticated_user_actor"`

          default: unauthenticated_user_actor

        - `ip_address: string`

        - `user_agent: string`

        - `unauthenticated_email_address: optional string or null`

          format: email

      - `AnthropicActor object`

        - `type: optional "anthropic_actor"`

          default: anthropic_actor

        - `email_address: optional string or null`

          format: email

      - `SystemActor object`

        Automated background processing performed by Anthropic systems, acting
        without a user or customer credential.

        - `type: optional "system_actor"`

          default: system_actor

        - `service: optional string or null`

          Name of the automated process that performed the action, when known.

      - `AgentActor object`

        An agent acting under its own identity rather than a user's.

        - `type: optional "agent_actor"`

          default: agent_actor

        - `agent_id: string`

          The agent's ID, such as "cagt_01HX...".

      - `AdminAPIKeyActor object`

        - `type: optional "admin_api_key_actor"`

          default: admin_api_key_actor

        - `admin_api_key_id: string`

        - `ip_address: string`

        - `user_agent: string`

      - `ServiceAccountActor object`

        - `type: optional "service_account_actor"`

          default: service_account_actor

        - `ip_address: string`

        - `service_account_id: string`

        - `user_agent: string`

      - `ScimDirectorySyncActor object`

        - `type: optional "scim_directory_sync_actor"`

          default: scim_directory_sync_actor

        - `directory_id: string`

        - `workos_event_id: string`

        - `idp_connection_type: optional string or null`

      - `FederatedIdentityActor object`

        A federated external workload authenticated via a verified OIDC token.

        Carries the verified issuer, subject, and audience claims from the
        presented JWT.

        - `type: optional "federated_identity_actor"`

          default: federated_identity_actor

        - `issuer: string`

        - `subject: string`

        - `audience: optional array of string`

        - `ip_address: optional string or null`

        - `user_agent: optional string or null`

      - `FederatedActor object`

        An external identity asserted by a trusted provider — a cloud-provider
        gateway or a customer-registered federation issuer — acting without an
        Anthropic-provisioned account or service account.

        - `type: optional "federated_actor"`

          default: federated_actor

        - `provider: Aws or Azure or Gcp or Oidc`

          - `Aws object`

            Asserting party: the AWS account the organization is bound to.

            - `type: optional "aws"`

              default: aws

            - `account_id: string`

            - `signed_principal: string`

              The AWS-signed ARN of the IAM principal that requested the token.

          - `Azure object`

            Asserting party: the Azure subscription the organization is bound to.

            - `type: optional "azure"`

              default: azure

            - `subscription_id: string`

          - `Gcp object`

            Asserting party: the GCP project the organization is bound to.

            - `type: optional "gcp"`

              default: gcp

            - `project_number: string`

          - `Oidc object`

            Asserting party: a customer-registered OIDC federation issuer.

            - `type: optional "oidc"`

              default: oidc

            - `issuer: optional string or null`

              The federation issuer's URL. Null when the presented credential failed verification.

        - `ip_address: optional string or null`

        - `subject: optional string or null`

          The provider's verified identifier for the caller; its form depends on the provider.

        - `user_agent: optional string or null`

      - `AttestedDeviceActor object`

        An attested mobile device authenticated via Apple App Attest.

        - `type: optional "attested_device_actor"`

          default: attested_device_actor

        - `external_client_id: string`

        - `kid_hash: string`

        - `ip_address: optional string or null`

        - `user_agent: optional string or null`

    - `claude_artifact_id: string`

      The artifact's identifier.

    - `comment_action: "activate_thread" or "asked_resolve" or "create_thread" or 12 more`

      The action recorded: for example a new comment thread, a reply to an existing thread, a thread resolved, reopened, or deleted, a thread's Claude activation granted or revoked, a comment's text rewritten by its author, an existing comment sent to Claude or withdrawn from Claude, or a thread resolved by a Claude session.

      - `"activate_thread"`

      - `"asked_resolve"`

      - `"create_thread"`

      - `"deactivate_thread"`

      - `"delete_comment"`

      - `"delete_thread"`

      - `"edit_comment"`

      - `"move_thread"`

      - `"reopen"`

      - `"reply"`

      - `"resolve"`

      - `"send_to_claude"`

      - `"session_resolve"`

      - `"unsend_to_claude"`

      - `"unspecified"`

    - `id: optional string`

      Unique identifier for the activity e.g. 'activity_abcd1234'

    - `actor_outside_organization: optional boolean or null`

      True when the person who acted belongs to a different organization than the artifact's owner organization, such as someone invited by email who accepted commenter or editor access. Absent on older events; treat absence as false.

    - `claude_artifact_comment_id: optional string or null`

      The comment's identifier. Present when the activity relates to a specific comment, for example a new comment, an author's edit of one, or an existing comment sent to Claude or withdrawn from Claude; absent for thread-level actions performed without a comment, such as resolve, reopen, deletion, an activation change, or a resolve by a Claude session.

    - `claude_artifact_comment_thread_id: optional string or null`

      The comment thread's identifier.

    - `claude_artifact_version_id: optional string or null`

      The artifact version the comment activity applied to, when known.

    - `created_at: optional string`

      When this activity occurred.

      format: date-time

    - `organization_id: optional string or null`

      Organization ID this activity is associated with

    - `organization_uuid: optional string or null`

      Organization UUID where the activity occurred. Null when the activity is not tied to an organization (for example, login and logout events or calls to the Compliance API).

  - `ClaudeArtifactCommentsViewed object`

    An artifact's comments were viewed.

    - `type: optional "claude_artifact_comments_viewed"`

      default: claude_artifact_comments_viewed

    - `actor: APIActor or UserActor or UnauthenticatedUserActor or 9 more`

      - `APIActor object`

        - `type: optional "api_actor"`

          default: api_actor

        - `api_key_id: string`

        - `ip_address: string`

        - `user_agent: string`

      - `UserActor object`

        - `type: optional "user_actor"`

          default: user_actor

        - `email_address: string`

          format: email

        - `ip_address: string`

        - `user_agent: string`

        - `user_id: string`

      - `UnauthenticatedUserActor object`

        - `type: optional "unauthenticated_user_actor"`

          default: unauthenticated_user_actor

        - `ip_address: string`

        - `user_agent: string`

        - `unauthenticated_email_address: optional string or null`

          format: email

      - `AnthropicActor object`

        - `type: optional "anthropic_actor"`

          default: anthropic_actor

        - `email_address: optional string or null`

          format: email

      - `SystemActor object`

        Automated background processing performed by Anthropic systems, acting
        without a user or customer credential.

        - `type: optional "system_actor"`

          default: system_actor

        - `service: optional string or null`

          Name of the automated process that performed the action, when known.

      - `AgentActor object`

        An agent acting under its own identity rather than a user's.

        - `type: optional "agent_actor"`

          default: agent_actor

        - `agent_id: string`

          The agent's ID, such as "cagt_01HX...".

      - `AdminAPIKeyActor object`

        - `type: optional "admin_api_key_actor"`

          default: admin_api_key_actor

        - `admin_api_key_id: string`

        - `ip_address: string`

        - `user_agent: string`

      - `ServiceAccountActor object`

        - `type: optional "service_account_actor"`

          default: service_account_actor

        - `ip_address: string`

        - `service_account_id: string`

        - `user_agent: string`

      - `ScimDirectorySyncActor object`

        - `type: optional "scim_directory_sync_actor"`

          default: scim_directory_sync_actor

        - `directory_id: string`

        - `workos_event_id: string`

        - `idp_connection_type: optional string or null`

      - `FederatedIdentityActor object`

        A federated external workload authenticated via a verified OIDC token.

        Carries the verified issuer, subject, and audience claims from the
        presented JWT.

        - `type: optional "federated_identity_actor"`

          default: federated_identity_actor

        - `issuer: string`

        - `subject: string`

        - `audience: optional array of string`

        - `ip_address: optional string or null`

        - `user_agent: optional string or null`

      - `FederatedActor object`

        An external identity asserted by a trusted provider — a cloud-provider
        gateway or a customer-registered federation issuer — acting without an
        Anthropic-provisioned account or service account.

        - `type: optional "federated_actor"`

          default: federated_actor

        - `provider: Aws or Azure or Gcp or Oidc`

          - `Aws object`

            Asserting party: the AWS account the organization is bound to.

            - `type: optional "aws"`

              default: aws

            - `account_id: string`

            - `signed_principal: string`

              The AWS-signed ARN of the IAM principal that requested the token.

          - `Azure object`

            Asserting party: the Azure subscription the organization is bound to.

            - `type: optional "azure"`

              default: azure

            - `subscription_id: string`

          - `Gcp object`

            Asserting party: the GCP project the organization is bound to.

            - `type: optional "gcp"`

              default: gcp

            - `project_number: string`

          - `Oidc object`

            Asserting party: a customer-registered OIDC federation issuer.

            - `type: optional "oidc"`

              default: oidc

            - `issuer: optional string or null`

              The federation issuer's URL. Null when the presented credential failed verification.

        - `ip_address: optional string or null`

        - `subject: optional string or null`

          The provider's verified identifier for the caller; its form depends on the provider.

        - `user_agent: optional string or null`

      - `AttestedDeviceActor object`

        An attested mobile device authenticated via Apple App Attest.

        - `type: optional "attested_device_actor"`

          default: attested_device_actor

        - `external_client_id: string`

        - `kid_hash: string`

        - `ip_address: optional string or null`

        - `user_agent: optional string or null`

    - `claude_artifact_id: string`

      The artifact's identifier.

    - `id: optional string`

      Unique identifier for the activity e.g. 'activity_abcd1234'

    - `claude_artifact_version_id: optional string or null`

      The version of the artifact whose comments were served, when known.

    - `created_at: optional string`

      When this activity occurred.

      format: date-time

    - `organization_id: optional string or null`

      Organization ID this activity is associated with

    - `organization_uuid: optional string or null`

      Organization UUID where the activity occurred. Null when the activity is not tied to an organization (for example, login and logout events or calls to the Compliance API).

  - `ClaudeArtifactCreated object`

    An artifact was created.

    - `type: optional "claude_artifact_created"`

      default: claude_artifact_created

    - `actor: APIActor or UserActor or UnauthenticatedUserActor or 9 more`

      - `APIActor object`

        - `type: optional "api_actor"`

          default: api_actor

        - `api_key_id: string`

        - `ip_address: string`

        - `user_agent: string`

      - `UserActor object`

        - `type: optional "user_actor"`

          default: user_actor

        - `email_address: string`

          format: email

        - `ip_address: string`

        - `user_agent: string`

        - `user_id: string`

      - `UnauthenticatedUserActor object`

        - `type: optional "unauthenticated_user_actor"`

          default: unauthenticated_user_actor

        - `ip_address: string`

        - `user_agent: string`

        - `unauthenticated_email_address: optional string or null`

          format: email

      - `AnthropicActor object`

        - `type: optional "anthropic_actor"`

          default: anthropic_actor

        - `email_address: optional string or null`

          format: email

      - `SystemActor object`

        Automated background processing performed by Anthropic systems, acting
        without a user or customer credential.

        - `type: optional "system_actor"`

          default: system_actor

        - `service: optional string or null`

          Name of the automated process that performed the action, when known.

      - `AgentActor object`

        An agent acting under its own identity rather than a user's.

        - `type: optional "agent_actor"`

          default: agent_actor

        - `agent_id: string`

          The agent's ID, such as "cagt_01HX...".

      - `AdminAPIKeyActor object`

        - `type: optional "admin_api_key_actor"`

          default: admin_api_key_actor

        - `admin_api_key_id: string`

        - `ip_address: string`

        - `user_agent: string`

      - `ServiceAccountActor object`

        - `type: optional "service_account_actor"`

          default: service_account_actor

        - `ip_address: string`

        - `service_account_id: string`

        - `user_agent: string`

      - `ScimDirectorySyncActor object`

        - `type: optional "scim_directory_sync_actor"`

          default: scim_directory_sync_actor

        - `directory_id: string`

        - `workos_event_id: string`

        - `idp_connection_type: optional string or null`

      - `FederatedIdentityActor object`

        A federated external workload authenticated via a verified OIDC token.

        Carries the verified issuer, subject, and audience claims from the
        presented JWT.

        - `type: optional "federated_identity_actor"`

          default: federated_identity_actor

        - `issuer: string`

        - `subject: string`

        - `audience: optional array of string`

        - `ip_address: optional string or null`

        - `user_agent: optional string or null`

      - `FederatedActor object`

        An external identity asserted by a trusted provider — a cloud-provider
        gateway or a customer-registered federation issuer — acting without an
        Anthropic-provisioned account or service account.

        - `type: optional "federated_actor"`

          default: federated_actor

        - `provider: Aws or Azure or Gcp or Oidc`

          - `Aws object`

            Asserting party: the AWS account the organization is bound to.

            - `type: optional "aws"`

              default: aws

            - `account_id: string`

            - `signed_principal: string`

              The AWS-signed ARN of the IAM principal that requested the token.

          - `Azure object`

            Asserting party: the Azure subscription the organization is bound to.

            - `type: optional "azure"`

              default: azure

            - `subscription_id: string`

          - `Gcp object`

            Asserting party: the GCP project the organization is bound to.

            - `type: optional "gcp"`

              default: gcp

            - `project_number: string`

          - `Oidc object`

            Asserting party: a customer-registered OIDC federation issuer.

            - `type: optional "oidc"`

              default: oidc

            - `issuer: optional string or null`

              The federation issuer's URL. Null when the presented credential failed verification.

        - `ip_address: optional string or null`

        - `subject: optional string or null`

          The provider's verified identifier for the caller; its form depends on the provider.

        - `user_agent: optional string or null`

      - `AttestedDeviceActor object`

        An attested mobile device authenticated via Apple App Attest.

        - `type: optional "attested_device_actor"`

          default: attested_device_actor

        - `external_client_id: string`

        - `kid_hash: string`

        - `ip_address: optional string or null`

        - `user_agent: optional string or null`

    - `claude_artifact_id: string`

      Tagged ID of the artifact that was created, e.g. "claude_artifact_01HX...".

    - `id: optional string`

      Unique identifier for the activity e.g. 'activity_abcd1234'

    - `created_at: optional string`

      When this activity occurred.

      format: date-time

    - `organization_id: optional string or null`

      Organization ID this activity is associated with

    - `organization_uuid: optional string or null`

      Organization UUID where the activity occurred. Null when the activity is not tied to an organization (for example, login and logout events or calls to the Compliance API).

  - `ClaudePublishedArtifactDeleted object`

    A published artifact was deleted or unpublished — by its creator, by an organization admin, through the Compliance API, or by Anthropic (for example, when it was removed for a policy violation); one artifact can have more than one of these activities, such as when its deletion is retried.

    - `type: optional "claude_published_artifact_deleted"`

      default: claude_published_artifact_deleted

    - `actor: APIActor or UserActor or UnauthenticatedUserActor or 9 more`

      - `APIActor object`

        - `type: optional "api_actor"`

          default: api_actor

        - `api_key_id: string`

        - `ip_address: string`

        - `user_agent: string`

      - `UserActor object`

        - `type: optional "user_actor"`

          default: user_actor

        - `email_address: string`

          format: email

        - `ip_address: string`

        - `user_agent: string`

        - `user_id: string`

      - `UnauthenticatedUserActor object`

        - `type: optional "unauthenticated_user_actor"`

          default: unauthenticated_user_actor

        - `ip_address: string`

        - `user_agent: string`

        - `unauthenticated_email_address: optional string or null`

          format: email

      - `AnthropicActor object`

        - `type: optional "anthropic_actor"`

          default: anthropic_actor

        - `email_address: optional string or null`

          format: email

      - `SystemActor object`

        Automated background processing performed by Anthropic systems, acting
        without a user or customer credential.

        - `type: optional "system_actor"`

          default: system_actor

        - `service: optional string or null`

          Name of the automated process that performed the action, when known.

      - `AgentActor object`

        An agent acting under its own identity rather than a user's.

        - `type: optional "agent_actor"`

          default: agent_actor

        - `agent_id: string`

          The agent's ID, such as "cagt_01HX...".

      - `AdminAPIKeyActor object`

        - `type: optional "admin_api_key_actor"`

          default: admin_api_key_actor

        - `admin_api_key_id: string`

        - `ip_address: string`

        - `user_agent: string`

      - `ServiceAccountActor object`

        - `type: optional "service_account_actor"`

          default: service_account_actor

        - `ip_address: string`

        - `service_account_id: string`

        - `user_agent: string`

      - `ScimDirectorySyncActor object`

        - `type: optional "scim_directory_sync_actor"`

          default: scim_directory_sync_actor

        - `directory_id: string`

        - `workos_event_id: string`

        - `idp_connection_type: optional string or null`

      - `FederatedIdentityActor object`

        A federated external workload authenticated via a verified OIDC token.

        Carries the verified issuer, subject, and audience claims from the
        presented JWT.

        - `type: optional "federated_identity_actor"`

          default: federated_identity_actor

        - `issuer: string`

        - `subject: string`

        - `audience: optional array of string`

        - `ip_address: optional string or null`

        - `user_agent: optional string or null`

      - `FederatedActor object`

        An external identity asserted by a trusted provider — a cloud-provider
        gateway or a customer-registered federation issuer — acting without an
        Anthropic-provisioned account or service account.

        - `type: optional "federated_actor"`

          default: federated_actor

        - `provider: Aws or Azure or Gcp or Oidc`

          - `Aws object`

            Asserting party: the AWS account the organization is bound to.

            - `type: optional "aws"`

              default: aws

            - `account_id: string`

            - `signed_principal: string`

              The AWS-signed ARN of the IAM principal that requested the token.

          - `Azure object`

            Asserting party: the Azure subscription the organization is bound to.

            - `type: optional "azure"`

              default: azure

            - `subscription_id: string`

          - `Gcp object`

            Asserting party: the GCP project the organization is bound to.

            - `type: optional "gcp"`

              default: gcp

            - `project_number: string`

          - `Oidc object`

            Asserting party: a customer-registered OIDC federation issuer.

            - `type: optional "oidc"`

              default: oidc

            - `issuer: optional string or null`

              The federation issuer's URL. Null when the presented credential failed verification.

        - `ip_address: optional string or null`

        - `subject: optional string or null`

          The provider's verified identifier for the caller; its form depends on the provider.

        - `user_agent: optional string or null`

      - `AttestedDeviceActor object`

        An attested mobile device authenticated via Apple App Attest.

        - `type: optional "attested_device_actor"`

          default: attested_device_actor

        - `external_client_id: string`

        - `kid_hash: string`

        - `ip_address: optional string or null`

        - `user_agent: optional string or null`

    - `claude_published_artifact_id: string`

      The published artifact's identifier.

    - `id: optional string`

      Unique identifier for the activity e.g. 'activity_abcd1234'

    - `created_at: optional string`

      When this activity occurred.

      format: date-time

    - `organization_id: optional string or null`

      Organization ID this activity is associated with

    - `organization_uuid: optional string or null`

      Organization UUID where the activity occurred. Null when the activity is not tied to an organization (for example, login and logout events or calls to the Compliance API).

  - `ClaudeArtifactPublished object`

    A new version of an artifact was published — for an artifact created in a chat this is the action that made it publicly viewable; for an artifact created outside a chat it is recorded when the artifact is saved, including saves of private artifacts and, for some artifacts, edits to stored content that make no new version, except that such edits, and automatic saves made while a person keeps editing, may be recorded periodically for that person rather than once per save; changes to who can access the artifact are recorded separately as claude_artifact_sharing_updated.

    - `type: optional "claude_artifact_published"`

      default: claude_artifact_published

    - `actor: APIActor or UserActor or UnauthenticatedUserActor or 9 more`

      - `APIActor object`

        - `type: optional "api_actor"`

          default: api_actor

        - `api_key_id: string`

        - `ip_address: string`

        - `user_agent: string`

      - `UserActor object`

        - `type: optional "user_actor"`

          default: user_actor

        - `email_address: string`

          format: email

        - `ip_address: string`

        - `user_agent: string`

        - `user_id: string`

      - `UnauthenticatedUserActor object`

        - `type: optional "unauthenticated_user_actor"`

          default: unauthenticated_user_actor

        - `ip_address: string`

        - `user_agent: string`

        - `unauthenticated_email_address: optional string or null`

          format: email

      - `AnthropicActor object`

        - `type: optional "anthropic_actor"`

          default: anthropic_actor

        - `email_address: optional string or null`

          format: email

      - `SystemActor object`

        Automated background processing performed by Anthropic systems, acting
        without a user or customer credential.

        - `type: optional "system_actor"`

          default: system_actor

        - `service: optional string or null`

          Name of the automated process that performed the action, when known.

      - `AgentActor object`

        An agent acting under its own identity rather than a user's.

        - `type: optional "agent_actor"`

          default: agent_actor

        - `agent_id: string`

          The agent's ID, such as "cagt_01HX...".

      - `AdminAPIKeyActor object`

        - `type: optional "admin_api_key_actor"`

          default: admin_api_key_actor

        - `admin_api_key_id: string`

        - `ip_address: string`

        - `user_agent: string`

      - `ServiceAccountActor object`

        - `type: optional "service_account_actor"`

          default: service_account_actor

        - `ip_address: string`

        - `service_account_id: string`

        - `user_agent: string`

      - `ScimDirectorySyncActor object`

        - `type: optional "scim_directory_sync_actor"`

          default: scim_directory_sync_actor

        - `directory_id: string`

        - `workos_event_id: string`

        - `idp_connection_type: optional string or null`

      - `FederatedIdentityActor object`

        A federated external workload authenticated via a verified OIDC token.

        Carries the verified issuer, subject, and audience claims from the
        presented JWT.

        - `type: optional "federated_identity_actor"`

          default: federated_identity_actor

        - `issuer: string`

        - `subject: string`

        - `audience: optional array of string`

        - `ip_address: optional string or null`

        - `user_agent: optional string or null`

      - `FederatedActor object`

        An external identity asserted by a trusted provider — a cloud-provider
        gateway or a customer-registered federation issuer — acting without an
        Anthropic-provisioned account or service account.

        - `type: optional "federated_actor"`

          default: federated_actor

        - `provider: Aws or Azure or Gcp or Oidc`

          - `Aws object`

            Asserting party: the AWS account the organization is bound to.

            - `type: optional "aws"`

              default: aws

            - `account_id: string`

            - `signed_principal: string`

              The AWS-signed ARN of the IAM principal that requested the token.

          - `Azure object`

            Asserting party: the Azure subscription the organization is bound to.

            - `type: optional "azure"`

              default: azure

            - `subscription_id: string`

          - `Gcp object`

            Asserting party: the GCP project the organization is bound to.

            - `type: optional "gcp"`

              default: gcp

            - `project_number: string`

          - `Oidc object`

            Asserting party: a customer-registered OIDC federation issuer.

            - `type: optional "oidc"`

              default: oidc

            - `issuer: optional string or null`

              The federation issuer's URL. Null when the presented credential failed verification.

        - `ip_address: optional string or null`

        - `subject: optional string or null`

          The provider's verified identifier for the caller; its form depends on the provider.

        - `user_agent: optional string or null`

      - `AttestedDeviceActor object`

        An attested mobile device authenticated via Apple App Attest.

        - `type: optional "attested_device_actor"`

          default: attested_device_actor

        - `external_client_id: string`

        - `kid_hash: string`

        - `ip_address: optional string or null`

        - `user_agent: optional string or null`

    - `artifact_type: string`

      Artifact type (code, html, react, etc.)

    - `claude_published_artifact_id: string`

      The published artifact's identifier.

    - `id: optional string`

      Unique identifier for the activity e.g. 'activity_abcd1234'

    - `actor_outside_organization: optional boolean or null`

      True when the person who published belongs to a different organization than the artifact's owner organization, such as someone invited by email who accepted editor access. Absent on older events; treat absence as false.

    - `claude_artifact_version_id: optional string or null`

      The version identifier recorded as live by this publish.

    - `created_at: optional string`

      When this activity occurred.

      format: date-time

    - `description: optional string or null`

      No longer populated: the gallery-card description supplied at publish time is intentionally omitted from this feed.

    - `is_redeploy: optional boolean or null`

      True when the publish updated an existing artifact; false when the publish created the artifact.

    - `organization_id: optional string or null`

      Organization ID this activity is associated with

    - `organization_uuid: optional string or null`

      Organization UUID where the activity occurred. Null when the activity is not tied to an organization (for example, login and logout events or calls to the Compliance API).

    - `title: string`

      **Deprecated**

      No longer populated. For Code Artifacts (`claude_published_artifact_id` starts with `cart_`), find that artifact in List Code Artifacts: the title is the `name` of its `versions` entry whose `id` equals `claude_artifact_version_id`, while that version is still retained (a `name` equal to the version id means the title is no longer kept). For other artifacts, look up `claude_artifact_version_id` with Get artifact metadata. That id is absent when the publish isn't linked to an artifact version, and neither lookup works once the artifact is deleted.

  - `ClaudeArtifactSharingUpdated object`

    An artifact's sharing settings were updated.

    - `type: optional "claude_artifact_sharing_updated"`

      default: claude_artifact_sharing_updated

    - `actor: APIActor or UserActor or UnauthenticatedUserActor or 9 more`

      - `APIActor object`

        - `type: optional "api_actor"`

          default: api_actor

        - `api_key_id: string`

        - `ip_address: string`

        - `user_agent: string`

      - `UserActor object`

        - `type: optional "user_actor"`

          default: user_actor

        - `email_address: string`

          format: email

        - `ip_address: string`

        - `user_agent: string`

        - `user_id: string`

      - `UnauthenticatedUserActor object`

        - `type: optional "unauthenticated_user_actor"`

          default: unauthenticated_user_actor

        - `ip_address: string`

        - `user_agent: string`

        - `unauthenticated_email_address: optional string or null`

          format: email

      - `AnthropicActor object`

        - `type: optional "anthropic_actor"`

          default: anthropic_actor

        - `email_address: optional string or null`

          format: email

      - `SystemActor object`

        Automated background processing performed by Anthropic systems, acting
        without a user or customer credential.

        - `type: optional "system_actor"`

          default: system_actor

        - `service: optional string or null`

          Name of the automated process that performed the action, when known.

      - `AgentActor object`

        An agent acting under its own identity rather than a user's.

        - `type: optional "agent_actor"`

          default: agent_actor

        - `agent_id: string`

          The agent's ID, such as "cagt_01HX...".

      - `AdminAPIKeyActor object`

        - `type: optional "admin_api_key_actor"`

          default: admin_api_key_actor

        - `admin_api_key_id: string`

        - `ip_address: string`

        - `user_agent: string`

      - `ServiceAccountActor object`

        - `type: optional "service_account_actor"`

          default: service_account_actor

        - `ip_address: string`

        - `service_account_id: string`

        - `user_agent: string`

      - `ScimDirectorySyncActor object`

        - `type: optional "scim_directory_sync_actor"`

          default: scim_directory_sync_actor

        - `directory_id: string`

        - `workos_event_id: string`

        - `idp_connection_type: optional string or null`

      - `FederatedIdentityActor object`

        A federated external workload authenticated via a verified OIDC token.

        Carries the verified issuer, subject, and audience claims from the
        presented JWT.

        - `type: optional "federated_identity_actor"`

          default: federated_identity_actor

        - `issuer: string`

        - `subject: string`

        - `audience: optional array of string`

        - `ip_address: optional string or null`

        - `user_agent: optional string or null`

      - `FederatedActor object`

        An external identity asserted by a trusted provider — a cloud-provider
        gateway or a customer-registered federation issuer — acting without an
        Anthropic-provisioned account or service account.

        - `type: optional "federated_actor"`

          default: federated_actor

        - `provider: Aws or Azure or Gcp or Oidc`

          - `Aws object`

            Asserting party: the AWS account the organization is bound to.

            - `type: optional "aws"`

              default: aws

            - `account_id: string`

            - `signed_principal: string`

              The AWS-signed ARN of the IAM principal that requested the token.

          - `Azure object`

            Asserting party: the Azure subscription the organization is bound to.

            - `type: optional "azure"`

              default: azure

            - `subscription_id: string`

          - `Gcp object`

            Asserting party: the GCP project the organization is bound to.

            - `type: optional "gcp"`

              default: gcp

            - `project_number: string`

          - `Oidc object`

            Asserting party: a customer-registered OIDC federation issuer.

            - `type: optional "oidc"`

              default: oidc

            - `issuer: optional string or null`

              The federation issuer's URL. Null when the presented credential failed verification.

        - `ip_address: optional string or null`

        - `subject: optional string or null`

          The provider's verified identifier for the caller; its form depends on the provider.

        - `user_agent: optional string or null`

      - `AttestedDeviceActor object`

        An attested mobile device authenticated via Apple App Attest.

        - `type: optional "attested_device_actor"`

          default: attested_device_actor

        - `external_client_id: string`

        - `kid_hash: string`

        - `ip_address: optional string or null`

        - `user_agent: optional string or null`

    - `audience: array of Organization or Users or AnyoneWithLink`

      The artifact's own sharing audience after the change. If empty, the artifact itself is not shared with named users, its organization or anyone with the link, but people can still have access in other ways, such as through a folder it is in or a folder above that one. Changes people make to a folder's sharing are recorded as `role_assignment_granted` and `role_assignment_revoked` activities on the folder, and moves as `claude_artifact_moved` and `claude_artifact_folder_moved`.

      - `Organization object`

        Sharing audience: visible to the owning organization.

        - `type: optional "organization"`

          default: organization

      - `Users object`

        Sharing audience: visible to an explicit allowlist of users.

        - `type: optional "users"`

          default: users

      - `AnyoneWithLink object`

        Sharing audience: anyone with the link, including anonymous viewers (an artifact shared to the open internet).

        - `type: optional "anyone_with_link"`

          default: anyone_with_link

    - `claude_artifact_id: string`

      The artifact's identifier.

    - `claude_artifact_version_id: string`

      The artifact version's identifier.

    - `id: optional string`

      Unique identifier for the activity e.g. 'activity_abcd1234'

    - `created_at: optional string`

      When this activity occurred.

      format: date-time

    - `new_mode: optional string or null`

      The read-axis sharing mode after the change: `owner`, `users`, `org`, or `public` (anyone on the internet).

    - `new_user_count: optional number or null`

      The number of accounts on the explicit read allowlist after the change. Only meaningful when `new_mode` is `users`.

    - `new_write_mode: optional string or null`

      The write-axis sharing mode after the change: `owner`, `users`, or `org`.

    - `new_write_user_count: optional number or null`

      The number of accounts on the explicit write allowlist after the change. Only meaningful when `new_write_mode` is `users`.

    - `organization_id: optional string or null`

      Organization ID this activity is associated with

    - `organization_uuid: optional string or null`

      Organization UUID where the activity occurred. Null when the activity is not tied to an organization (for example, login and logout events or calls to the Compliance API).

    - `previous_mode: optional string or null`

      The read-axis sharing mode before the change: `owner`, `users`, `org`, or `public` (anyone on the internet).

    - `previous_read_agent_ids: optional array of string`

      The Claude agents (`cagt_…` identifiers) whose channel held view access to the artifact before the change. Empty when none.

    - `previous_read_group_ids: optional array of string`

      The admin-managed groups (`rbac_group_…` identifiers) whose members held view access to the artifact before the change. Edit access implies view access, so every `previous_write_group_ids` entry also appears here. Empty when none.

    - `previous_user_count: optional number or null`

      The number of accounts on the explicit read allowlist before the change. Only meaningful when `previous_mode` is `users`.

    - `previous_write_agent_ids: optional array of string`

      The Claude agents (`cagt_…` identifiers) whose channel held edit access to the artifact before the change. Empty when none.

    - `previous_write_group_ids: optional array of string`

      The admin-managed groups (`rbac_group_…` identifiers) whose members held edit access to the artifact before the change. Empty when none.

    - `previous_write_mode: optional string or null`

      The write-axis sharing mode before the change: `owner`, `users`, or `org`.

    - `previous_write_user_count: optional number or null`

      The number of accounts on the explicit write allowlist before the change. Only meaningful when `previous_write_mode` is `users`.

    - `read_agent_ids: optional array of string`

      The Claude agents (`cagt_…` identifiers) whose channel holds view access to the artifact after the change. Reflects the standing grants, so it is populated on every sharing update for an artifact shared with agents, not only when an agent grant changed. Empty when none.

    - `read_group_ids: optional array of string`

      The admin-managed groups (`rbac_group_…` identifiers) whose members hold view access to the artifact after the change (including every `write_group_ids` entry). Reflects the standing grants, so it is populated on every sharing update for an artifact shared with groups, not only when a group grant changed. Empty when none.

    - `write_agent_ids: optional array of string`

      The Claude agents (`cagt_…` identifiers) whose channel holds edit access to the artifact after the change. Reflects the standing grants, so it is populated on every sharing update for an artifact shared with agents, not only when an agent grant changed. Empty when none.

    - `write_group_ids: optional array of string`

      The admin-managed groups (`rbac_group_…` identifiers) whose members hold edit access to the artifact after the change. Reflects the standing grants, like `read_group_ids`. Empty when none.

  - `ClaudeArtifactViewed object`

    An artifact was viewed.

    - `type: optional "claude_artifact_viewed"`

      default: claude_artifact_viewed

    - `actor: APIActor or UserActor or UnauthenticatedUserActor or 9 more`

      - `APIActor object`

        - `type: optional "api_actor"`

          default: api_actor

        - `api_key_id: string`

        - `ip_address: string`

        - `user_agent: string`

      - `UserActor object`

        - `type: optional "user_actor"`

          default: user_actor

        - `email_address: string`

          format: email

        - `ip_address: string`

        - `user_agent: string`

        - `user_id: string`

      - `UnauthenticatedUserActor object`

        - `type: optional "unauthenticated_user_actor"`

          default: unauthenticated_user_actor

        - `ip_address: string`

        - `user_agent: string`

        - `unauthenticated_email_address: optional string or null`

          format: email

      - `AnthropicActor object`

        - `type: optional "anthropic_actor"`

          default: anthropic_actor

        - `email_address: optional string or null`

          format: email

      - `SystemActor object`

        Automated background processing performed by Anthropic systems, acting
        without a user or customer credential.

        - `type: optional "system_actor"`

          default: system_actor

        - `service: optional string or null`

          Name of the automated process that performed the action, when known.

      - `AgentActor object`

        An agent acting under its own identity rather than a user's.

        - `type: optional "agent_actor"`

          default: agent_actor

        - `agent_id: string`

          The agent's ID, such as "cagt_01HX...".

      - `AdminAPIKeyActor object`

        - `type: optional "admin_api_key_actor"`

          default: admin_api_key_actor

        - `admin_api_key_id: string`

        - `ip_address: string`

        - `user_agent: string`

      - `ServiceAccountActor object`

        - `type: optional "service_account_actor"`

          default: service_account_actor

        - `ip_address: string`

        - `service_account_id: string`

        - `user_agent: string`

      - `ScimDirectorySyncActor object`

        - `type: optional "scim_directory_sync_actor"`

          default: scim_directory_sync_actor

        - `directory_id: string`

        - `workos_event_id: string`

        - `idp_connection_type: optional string or null`

      - `FederatedIdentityActor object`

        A federated external workload authenticated via a verified OIDC token.

        Carries the verified issuer, subject, and audience claims from the
        presented JWT.

        - `type: optional "federated_identity_actor"`

          default: federated_identity_actor

        - `issuer: string`

        - `subject: string`

        - `audience: optional array of string`

        - `ip_address: optional string or null`

        - `user_agent: optional string or null`

      - `FederatedActor object`

        An external identity asserted by a trusted provider — a cloud-provider
        gateway or a customer-registered federation issuer — acting without an
        Anthropic-provisioned account or service account.

        - `type: optional "federated_actor"`

          default: federated_actor

        - `provider: Aws or Azure or Gcp or Oidc`

          - `Aws object`

            Asserting party: the AWS account the organization is bound to.

            - `type: optional "aws"`

              default: aws

            - `account_id: string`

            - `signed_principal: string`

              The AWS-signed ARN of the IAM principal that requested the token.

          - `Azure object`

            Asserting party: the Azure subscription the organization is bound to.

            - `type: optional "azure"`

              default: azure

            - `subscription_id: string`

          - `Gcp object`

            Asserting party: the GCP project the organization is bound to.

            - `type: optional "gcp"`

              default: gcp

            - `project_number: string`

          - `Oidc object`

            Asserting party: a customer-registered OIDC federation issuer.

            - `type: optional "oidc"`

              default: oidc

            - `issuer: optional string or null`

              The federation issuer's URL. Null when the presented credential failed verification.

        - `ip_address: optional string or null`

        - `subject: optional string or null`

          The provider's verified identifier for the caller; its form depends on the provider.

        - `user_agent: optional string or null`

      - `AttestedDeviceActor object`

        An attested mobile device authenticated via Apple App Attest.

        - `type: optional "attested_device_actor"`

          default: attested_device_actor

        - `external_client_id: string`

        - `kid_hash: string`

        - `ip_address: optional string or null`

        - `user_agent: optional string or null`

    - `claude_artifact_id: string`

      The artifact's identifier.

    - `id: optional string`

      Unique identifier for the activity e.g. 'activity_abcd1234'

    - `claude_artifact_version_id: optional string or null`

      The version of the artifact the user was served, when known.

    - `created_at: optional string`

      When this activity occurred.

      format: date-time

    - `organization_id: optional string or null`

      Organization ID this activity is associated with

    - `organization_uuid: optional string or null`

      Organization UUID where the activity occurred. Null when the activity is not tied to an organization (for example, login and logout events or calls to the Compliance API).

  - `AuditLogExportAccessed object`

    Audit log export file was accessed/downloaded via signed URL.

    - `type: optional "audit_log_export_accessed"`

      default: audit_log_export_accessed

    - `actor: APIActor or UserActor or UnauthenticatedUserActor or 9 more`

      - `APIActor object`

        - `type: optional "api_actor"`

          default: api_actor

        - `api_key_id: string`

        - `ip_address: string`

        - `user_agent: string`

      - `UserActor object`

        - `type: optional "user_actor"`

          default: user_actor

        - `email_address: string`

          format: email

        - `ip_address: string`

        - `user_agent: string`

        - `user_id: string`

      - `UnauthenticatedUserActor object`

        - `type: optional "unauthenticated_user_actor"`

          default: unauthenticated_user_actor

        - `ip_address: string`

        - `user_agent: string`

        - `unauthenticated_email_address: optional string or null`

          format: email

      - `AnthropicActor object`

        - `type: optional "anthropic_actor"`

          default: anthropic_actor

        - `email_address: optional string or null`

          format: email

      - `SystemActor object`

        Automated background processing performed by Anthropic systems, acting
        without a user or customer credential.

        - `type: optional "system_actor"`

          default: system_actor

        - `service: optional string or null`

          Name of the automated process that performed the action, when known.

      - `AgentActor object`

        An agent acting under its own identity rather than a user's.

        - `type: optional "agent_actor"`

          default: agent_actor

        - `agent_id: string`

          The agent's ID, such as "cagt_01HX...".

      - `AdminAPIKeyActor object`

        - `type: optional "admin_api_key_actor"`

          default: admin_api_key_actor

        - `admin_api_key_id: string`

        - `ip_address: string`

        - `user_agent: string`

      - `ServiceAccountActor object`

        - `type: optional "service_account_actor"`

          default: service_account_actor

        - `ip_address: string`

        - `service_account_id: string`

        - `user_agent: string`

      - `ScimDirectorySyncActor object`

        - `type: optional "scim_directory_sync_actor"`

          default: scim_directory_sync_actor

        - `directory_id: string`

        - `workos_event_id: string`

        - `idp_connection_type: optional string or null`

      - `FederatedIdentityActor object`

        A federated external workload authenticated via a verified OIDC token.

        Carries the verified issuer, subject, and audience claims from the
        presented JWT.

        - `type: optional "federated_identity_actor"`

          default: federated_identity_actor

        - `issuer: string`

        - `subject: string`

        - `audience: optional array of string`

        - `ip_address: optional string or null`

        - `user_agent: optional string or null`

      - `FederatedActor object`

        An external identity asserted by a trusted provider — a cloud-provider
        gateway or a customer-registered federation issuer — acting without an
        Anthropic-provisioned account or service account.

        - `type: optional "federated_actor"`

          default: federated_actor

        - `provider: Aws or Azure or Gcp or Oidc`

          - `Aws object`

            Asserting party: the AWS account the organization is bound to.

            - `type: optional "aws"`

              default: aws

            - `account_id: string`

            - `signed_principal: string`

              The AWS-signed ARN of the IAM principal that requested the token.

          - `Azure object`

            Asserting party: the Azure subscription the organization is bound to.

            - `type: optional "azure"`

              default: azure

            - `subscription_id: string`

          - `Gcp object`

            Asserting party: the GCP project the organization is bound to.

            - `type: optional "gcp"`

              default: gcp

            - `project_number: string`

          - `Oidc object`

            Asserting party: a customer-registered OIDC federation issuer.

            - `type: optional "oidc"`

              default: oidc

            - `issuer: optional string or null`

              The federation issuer's URL. Null when the presented credential failed verification.

        - `ip_address: optional string or null`

        - `subject: optional string or null`

          The provider's verified identifier for the caller; its form depends on the provider.

        - `user_agent: optional string or null`

      - `AttestedDeviceActor object`

        An attested mobile device authenticated via Apple App Attest.

        - `type: optional "attested_device_actor"`

          default: attested_device_actor

        - `external_client_id: string`

        - `kid_hash: string`

        - `ip_address: optional string or null`

        - `user_agent: optional string or null`

    - `id: optional string`

      Unique identifier for the activity e.g. 'activity_abcd1234'

    - `created_at: optional string`

      When this activity occurred.

      format: date-time

    - `organization_id: optional string or null`

      Organization ID this activity is associated with

    - `organization_uuid: optional string or null`

      Organization UUID where the activity occurred. Null when the activity is not tied to an organization (for example, login and logout events or calls to the Compliance API).

  - `AuditLogExportStarted object`

    Audit log export was initiated.

    - `type: optional "audit_log_export_started"`

      default: audit_log_export_started

    - `actor: APIActor or UserActor or UnauthenticatedUserActor or 9 more`

      - `APIActor object`

        - `type: optional "api_actor"`

          default: api_actor

        - `api_key_id: string`

        - `ip_address: string`

        - `user_agent: string`

      - `UserActor object`

        - `type: optional "user_actor"`

          default: user_actor

        - `email_address: string`

          format: email

        - `ip_address: string`

        - `user_agent: string`

        - `user_id: string`

      - `UnauthenticatedUserActor object`

        - `type: optional "unauthenticated_user_actor"`

          default: unauthenticated_user_actor

        - `ip_address: string`

        - `user_agent: string`

        - `unauthenticated_email_address: optional string or null`

          format: email

      - `AnthropicActor object`

        - `type: optional "anthropic_actor"`

          default: anthropic_actor

        - `email_address: optional string or null`

          format: email

      - `SystemActor object`

        Automated background processing performed by Anthropic systems, acting
        without a user or customer credential.

        - `type: optional "system_actor"`

          default: system_actor

        - `service: optional string or null`

          Name of the automated process that performed the action, when known.

      - `AgentActor object`

        An agent acting under its own identity rather than a user's.

        - `type: optional "agent_actor"`

          default: agent_actor

        - `agent_id: string`

          The agent's ID, such as "cagt_01HX...".

      - `AdminAPIKeyActor object`

        - `type: optional "admin_api_key_actor"`

          default: admin_api_key_actor

        - `admin_api_key_id: string`

        - `ip_address: string`

        - `user_agent: string`

      - `ServiceAccountActor object`

        - `type: optional "service_account_actor"`

          default: service_account_actor

        - `ip_address: string`

        - `service_account_id: string`

        - `user_agent: string`

      - `ScimDirectorySyncActor object`

        - `type: optional "scim_directory_sync_actor"`

          default: scim_directory_sync_actor

        - `directory_id: string`

        - `workos_event_id: string`

        - `idp_connection_type: optional string or null`

      - `FederatedIdentityActor object`

        A federated external workload authenticated via a verified OIDC token.

        Carries the verified issuer, subject, and audience claims from the
        presented JWT.

        - `type: optional "federated_identity_actor"`

          default: federated_identity_actor

        - `issuer: string`

        - `subject: string`

        - `audience: optional array of string`

        - `ip_address: optional string or null`

        - `user_agent: optional string or null`

      - `FederatedActor object`

        An external identity asserted by a trusted provider — a cloud-provider
        gateway or a customer-registered federation issuer — acting without an
        Anthropic-provisioned account or service account.

        - `type: optional "federated_actor"`

          default: federated_actor

        - `provider: Aws or Azure or Gcp or Oidc`

          - `Aws object`

            Asserting party: the AWS account the organization is bound to.

            - `type: optional "aws"`

              default: aws

            - `account_id: string`

            - `signed_principal: string`

              The AWS-signed ARN of the IAM principal that requested the token.

          - `Azure object`

            Asserting party: the Azure subscription the organization is bound to.

            - `type: optional "azure"`

              default: azure

            - `subscription_id: string`

          - `Gcp object`

            Asserting party: the GCP project the organization is bound to.

            - `type: optional "gcp"`

              default: gcp

            - `project_number: string`

          - `Oidc object`

            Asserting party: a customer-registered OIDC federation issuer.

            - `type: optional "oidc"`

              default: oidc

            - `issuer: optional string or null`

              The federation issuer's URL. Null when the presented credential failed verification.

        - `ip_address: optional string or null`

        - `subject: optional string or null`

          The provider's verified identifier for the caller; its form depends on the provider.

        - `user_agent: optional string or null`

      - `AttestedDeviceActor object`

        An attested mobile device authenticated via Apple App Attest.

        - `type: optional "attested_device_actor"`

          default: attested_device_actor

        - `external_client_id: string`

        - `kid_hash: string`

        - `ip_address: optional string or null`

        - `user_agent: optional string or null`

    - `id: optional string`

      Unique identifier for the activity e.g. 'activity_abcd1234'

    - `created_at: optional string`

      When this activity occurred.

      format: date-time

    - `from_date: optional string or null`

      Start date of the export range

    - `organization_id: optional string or null`

      Organization ID this activity is associated with

    - `organization_uuid: optional string or null`

      Organization UUID where the activity occurred. Null when the activity is not tied to an organization (for example, login and logout events or calls to the Compliance API).

    - `to_date: optional string or null`

      End date of the export range

  - `BillingDetailUpdated object`

    One of the organization's billing details was changed (a value was set or removed, or a change Anthropic proposed was accepted or declined); the value itself is not included.

    - `type: optional "billing_detail_updated"`

      default: billing_detail_updated

    - `action: "proposal_accepted" or "proposal_declined" or "removed" or 2 more`

      What the member did to it.

      - `"proposal_accepted"`

      - `"proposal_declined"`

      - `"removed"`

      - `"set"`

      - `"unspecified"`

    - `actor: APIActor or UserActor or UnauthenticatedUserActor or 9 more`

      - `APIActor object`

        - `type: optional "api_actor"`

          default: api_actor

        - `api_key_id: string`

        - `ip_address: string`

        - `user_agent: string`

      - `UserActor object`

        - `type: optional "user_actor"`

          default: user_actor

        - `email_address: string`

          format: email

        - `ip_address: string`

        - `user_agent: string`

        - `user_id: string`

      - `UnauthenticatedUserActor object`

        - `type: optional "unauthenticated_user_actor"`

          default: unauthenticated_user_actor

        - `ip_address: string`

        - `user_agent: string`

        - `unauthenticated_email_address: optional string or null`

          format: email

      - `AnthropicActor object`

        - `type: optional "anthropic_actor"`

          default: anthropic_actor

        - `email_address: optional string or null`

          format: email

      - `SystemActor object`

        Automated background processing performed by Anthropic systems, acting
        without a user or customer credential.

        - `type: optional "system_actor"`

          default: system_actor

        - `service: optional string or null`

          Name of the automated process that performed the action, when known.

      - `AgentActor object`

        An agent acting under its own identity rather than a user's.

        - `type: optional "agent_actor"`

          default: agent_actor

        - `agent_id: string`

          The agent's ID, such as "cagt_01HX...".

      - `AdminAPIKeyActor object`

        - `type: optional "admin_api_key_actor"`

          default: admin_api_key_actor

        - `admin_api_key_id: string`

        - `ip_address: string`

        - `user_agent: string`

      - `ServiceAccountActor object`

        - `type: optional "service_account_actor"`

          default: service_account_actor

        - `ip_address: string`

        - `service_account_id: string`

        - `user_agent: string`

      - `ScimDirectorySyncActor object`

        - `type: optional "scim_directory_sync_actor"`

          default: scim_directory_sync_actor

        - `directory_id: string`

        - `workos_event_id: string`

        - `idp_connection_type: optional string or null`

      - `FederatedIdentityActor object`

        A federated external workload authenticated via a verified OIDC token.

        Carries the verified issuer, subject, and audience claims from the
        presented JWT.

        - `type: optional "federated_identity_actor"`

          default: federated_identity_actor

        - `issuer: string`

        - `subject: string`

        - `audience: optional array of string`

        - `ip_address: optional string or null`

        - `user_agent: optional string or null`

      - `FederatedActor object`

        An external identity asserted by a trusted provider — a cloud-provider
        gateway or a customer-registered federation issuer — acting without an
        Anthropic-provisioned account or service account.

        - `type: optional "federated_actor"`

          default: federated_actor

        - `provider: Aws or Azure or Gcp or Oidc`

          - `Aws object`

            Asserting party: the AWS account the organization is bound to.

            - `type: optional "aws"`

              default: aws

            - `account_id: string`

            - `signed_principal: string`

              The AWS-signed ARN of the IAM principal that requested the token.

          - `Azure object`

            Asserting party: the Azure subscription the organization is bound to.

            - `type: optional "azure"`

              default: azure

            - `subscription_id: string`

          - `Gcp object`

            Asserting party: the GCP project the organization is bound to.

            - `type: optional "gcp"`

              default: gcp

            - `project_number: string`

          - `Oidc object`

            Asserting party: a customer-registered OIDC federation issuer.

            - `type: optional "oidc"`

              default: oidc

            - `issuer: optional string or null`

              The federation issuer's URL. Null when the presented credential failed verification.

        - `ip_address: optional string or null`

        - `subject: optional string or null`

          The provider's verified identifier for the caller; its form depends on the provider.

        - `user_agent: optional string or null`

      - `AttestedDeviceActor object`

        An attested mobile device authenticated via Apple App Attest.

        - `type: optional "attested_device_actor"`

          default: attested_device_actor

        - `external_client_id: string`

        - `kid_hash: string`

        - `ip_address: optional string or null`

        - `user_agent: optional string or null`

    - `field: "billing_address" or "currency" or "invoice_emails" or 5 more`

      The billing detail that was changed.

      - `"billing_address"`

      - `"currency"`

      - `"invoice_emails"`

      - `"legal_name"`

      - `"payment_terms"`

      - `"purchase_order"`

      - `"tax_ids"`

      - `"unspecified"`

    - `id: optional string`

      Unique identifier for the activity e.g. 'activity_abcd1234'

    - `created_at: optional string`

      When this activity occurred.

      format: date-time

    - `organization_id: optional string or null`

      Organization ID this activity is associated with

    - `organization_uuid: optional string or null`

      Organization UUID where the activity occurred. Null when the activity is not tied to an organization (for example, login and logout events or calls to the Compliance API).

  - `BillingEmailsUpdated object`

    The organization's billing email recipients were updated.

    - `type: optional "billing_emails_updated"`

      default: billing_emails_updated

    - `actor: APIActor or UserActor or UnauthenticatedUserActor or 9 more`

      - `APIActor object`

        - `type: optional "api_actor"`

          default: api_actor

        - `api_key_id: string`

        - `ip_address: string`

        - `user_agent: string`

      - `UserActor object`

        - `type: optional "user_actor"`

          default: user_actor

        - `email_address: string`

          format: email

        - `ip_address: string`

        - `user_agent: string`

        - `user_id: string`

      - `UnauthenticatedUserActor object`

        - `type: optional "unauthenticated_user_actor"`

          default: unauthenticated_user_actor

        - `ip_address: string`

        - `user_agent: string`

        - `unauthenticated_email_address: optional string or null`

          format: email

      - `AnthropicActor object`

        - `type: optional "anthropic_actor"`

          default: anthropic_actor

        - `email_address: optional string or null`

          format: email

      - `SystemActor object`

        Automated background processing performed by Anthropic systems, acting
        without a user or customer credential.

        - `type: optional "system_actor"`

          default: system_actor

        - `service: optional string or null`

          Name of the automated process that performed the action, when known.

      - `AgentActor object`

        An agent acting under its own identity rather than a user's.

        - `type: optional "agent_actor"`

          default: agent_actor

        - `agent_id: string`

          The agent's ID, such as "cagt_01HX...".

      - `AdminAPIKeyActor object`

        - `type: optional "admin_api_key_actor"`

          default: admin_api_key_actor

        - `admin_api_key_id: string`

        - `ip_address: string`

        - `user_agent: string`

      - `ServiceAccountActor object`

        - `type: optional "service_account_actor"`

          default: service_account_actor

        - `ip_address: string`

        - `service_account_id: string`

        - `user_agent: string`

      - `ScimDirectorySyncActor object`

        - `type: optional "scim_directory_sync_actor"`

          default: scim_directory_sync_actor

        - `directory_id: string`

        - `workos_event_id: string`

        - `idp_connection_type: optional string or null`

      - `FederatedIdentityActor object`

        A federated external workload authenticated via a verified OIDC token.

        Carries the verified issuer, subject, and audience claims from the
        presented JWT.

        - `type: optional "federated_identity_actor"`

          default: federated_identity_actor

        - `issuer: string`

        - `subject: string`

        - `audience: optional array of string`

        - `ip_address: optional string or null`

        - `user_agent: optional string or null`

      - `FederatedActor object`

        An external identity asserted by a trusted provider — a cloud-provider
        gateway or a customer-registered federation issuer — acting without an
        Anthropic-provisioned account or service account.

        - `type: optional "federated_actor"`

          default: federated_actor

        - `provider: Aws or Azure or Gcp or Oidc`

          - `Aws object`

            Asserting party: the AWS account the organization is bound to.

            - `type: optional "aws"`

              default: aws

            - `account_id: string`

            - `signed_principal: string`

              The AWS-signed ARN of the IAM principal that requested the token.

          - `Azure object`

            Asserting party: the Azure subscription the organization is bound to.

            - `type: optional "azure"`

              default: azure

            - `subscription_id: string`

          - `Gcp object`

            Asserting party: the GCP project the organization is bound to.

            - `type: optional "gcp"`

              default: gcp

            - `project_number: string`

          - `Oidc object`

            Asserting party: a customer-registered OIDC federation issuer.

            - `type: optional "oidc"`

              default: oidc

            - `issuer: optional string or null`

              The federation issuer's URL. Null when the presented credential failed verification.

        - `ip_address: optional string or null`

        - `subject: optional string or null`

          The provider's verified identifier for the caller; its form depends on the provider.

        - `user_agent: optional string or null`

      - `AttestedDeviceActor object`

        An attested mobile device authenticated via Apple App Attest.

        - `type: optional "attested_device_actor"`

          default: attested_device_actor

        - `external_client_id: string`

        - `kid_hash: string`

        - `ip_address: optional string or null`

        - `user_agent: optional string or null`

    - `id: optional string`

      Unique identifier for the activity e.g. 'activity_abcd1234'

    - `cc_email_count: optional number or null`

      Number of 'cc' email recipients.

    - `created_at: optional string`

      When this activity occurred.

      format: date-time

    - `organization_id: optional string or null`

      Organization ID this activity is associated with

    - `organization_uuid: optional string or null`

      Organization UUID where the activity occurred. Null when the activity is not tied to an organization (for example, login and logout events or calls to the Compliance API).

    - `primary_email_set: optional boolean or null`

      Whether a primary billing email is configured.

    - `to_email_count: optional number or null`

      Number of 'to' email recipients.

  - `CcrAgentCreated object`

    A Claude Code agent was created.

    - `type: optional "ccr_agent_created"`

      default: ccr_agent_created

    - `actor: APIActor or UserActor or UnauthenticatedUserActor or 9 more`

      - `APIActor object`

        - `type: optional "api_actor"`

          default: api_actor

        - `api_key_id: string`

        - `ip_address: string`

        - `user_agent: string`

      - `UserActor object`

        - `type: optional "user_actor"`

          default: user_actor

        - `email_address: string`

          format: email

        - `ip_address: string`

        - `user_agent: string`

        - `user_id: string`

      - `UnauthenticatedUserActor object`

        - `type: optional "unauthenticated_user_actor"`

          default: unauthenticated_user_actor

        - `ip_address: string`

        - `user_agent: string`

        - `unauthenticated_email_address: optional string or null`

          format: email

      - `AnthropicActor object`

        - `type: optional "anthropic_actor"`

          default: anthropic_actor

        - `email_address: optional string or null`

          format: email

      - `SystemActor object`

        Automated background processing performed by Anthropic systems, acting
        without a user or customer credential.

        - `type: optional "system_actor"`

          default: system_actor

        - `service: optional string or null`

          Name of the automated process that performed the action, when known.

      - `AgentActor object`

        An agent acting under its own identity rather than a user's.

        - `type: optional "agent_actor"`

          default: agent_actor

        - `agent_id: string`

          The agent's ID, such as "cagt_01HX...".

      - `AdminAPIKeyActor object`

        - `type: optional "admin_api_key_actor"`

          default: admin_api_key_actor

        - `admin_api_key_id: string`

        - `ip_address: string`

        - `user_agent: string`

      - `ServiceAccountActor object`

        - `type: optional "service_account_actor"`

          default: service_account_actor

        - `ip_address: string`

        - `service_account_id: string`

        - `user_agent: string`

      - `ScimDirectorySyncActor object`

        - `type: optional "scim_directory_sync_actor"`

          default: scim_directory_sync_actor

        - `directory_id: string`

        - `workos_event_id: string`

        - `idp_connection_type: optional string or null`

      - `FederatedIdentityActor object`

        A federated external workload authenticated via a verified OIDC token.

        Carries the verified issuer, subject, and audience claims from the
        presented JWT.

        - `type: optional "federated_identity_actor"`

          default: federated_identity_actor

        - `issuer: string`

        - `subject: string`

        - `audience: optional array of string`

        - `ip_address: optional string or null`

        - `user_agent: optional string or null`

      - `FederatedActor object`

        An external identity asserted by a trusted provider — a cloud-provider
        gateway or a customer-registered federation issuer — acting without an
        Anthropic-provisioned account or service account.

        - `type: optional "federated_actor"`

          default: federated_actor

        - `provider: Aws or Azure or Gcp or Oidc`

          - `Aws object`

            Asserting party: the AWS account the organization is bound to.

            - `type: optional "aws"`

              default: aws

            - `account_id: string`

            - `signed_principal: string`

              The AWS-signed ARN of the IAM principal that requested the token.

          - `Azure object`

            Asserting party: the Azure subscription the organization is bound to.

            - `type: optional "azure"`

              default: azure

            - `subscription_id: string`

          - `Gcp object`

            Asserting party: the GCP project the organization is bound to.

            - `type: optional "gcp"`

              default: gcp

            - `project_number: string`

          - `Oidc object`

            Asserting party: a customer-registered OIDC federation issuer.

            - `type: optional "oidc"`

              default: oidc

            - `issuer: optional string or null`

              The federation issuer's URL. Null when the presented credential failed verification.

        - `ip_address: optional string or null`

        - `subject: optional string or null`

          The provider's verified identifier for the caller; its form depends on the provider.

        - `user_agent: optional string or null`

      - `AttestedDeviceActor object`

        An attested mobile device authenticated via Apple App Attest.

        - `type: optional "attested_device_actor"`

          default: attested_device_actor

        - `external_client_id: string`

        - `kid_hash: string`

        - `ip_address: optional string or null`

        - `user_agent: optional string or null`

    - `agent_id: string`

      The agent that was created, e.g. "cagt_01HX...".

    - `default_source_urls_truncated: boolean`

      Whether default_source_urls was capped and omits some of the granted repositories.

    - `display_name: string`

      The agent's display name at creation time.

    - `omitted_source_url_count: number`

      Number of default repository entries that could not be safely rendered as a credential-free URL and were omitted from default_source_urls. A non-zero value with an empty list means repositories were granted but could not be displayed — not that all repositories were removed.

    - `slug: string`

      The agent's URL-safe identifier, unique within the organization.

    - `id: optional string`

      Unique identifier for the activity e.g. 'activity_abcd1234'

    - `created_at: optional string`

      When this activity occurred.

      format: date-time

    - `default_source_urls: optional array of string`

      The repository URLs the agent works on by default, reduced to scheme, host, and path — credentials and query parameters are never included. Empty with a zero omitted_source_url_count means the agent was created without any default repositories; empty with a non-zero count means repositories were granted but could not be safely rendered. At most 100 entries are included; default_source_urls_truncated indicates when more were granted.

    - `delegation_result_policy: optional string or null`

      Whether members review results before Claude posts them, for Claude Tag tasks that use a member's personal connectors: "choice" (each member chooses), "review" (members review every result), or "direct" (reviewing every result is not offered). Owners set it for the whole organization, on the organization-level agent. A value stored earlier on a workspace's or channel's agent can still apply there. Takes effect only on the Enterprise plan. Omitted when the agent has no value of its own.

    - `guest_policy: optional string or null`

      Whether the agent responds in Slack channels that include guest users, and in Slack Connect channels shared with other organizations: "allow", "restrict", or "channel" (the agent responds, using only that channel's own content and configuration). In Slack Connect channels "allow" gives at most "channel" access. Omitted when the agent inherits the default policy.

    - `organization_id: optional string or null`

      Organization ID this activity is associated with

    - `organization_uuid: optional string or null`

      Organization UUID where the activity occurred. Null when the activity is not tied to an organization (for example, login and logout events or calls to the Compliance API).

    - `slack_alias: optional string or null`

      The Slack trigger word that routes mentions to this agent. An empty value means the agent responds to bare "@Claude" mentions. Omitted when the agent is not addressable from Slack.

  - `CcrAgentDeleted object`

    A Claude Code agent was deleted.

    - `type: optional "ccr_agent_deleted"`

      default: ccr_agent_deleted

    - `actor: APIActor or UserActor or UnauthenticatedUserActor or 9 more`

      - `APIActor object`

        - `type: optional "api_actor"`

          default: api_actor

        - `api_key_id: string`

        - `ip_address: string`

        - `user_agent: string`

      - `UserActor object`

        - `type: optional "user_actor"`

          default: user_actor

        - `email_address: string`

          format: email

        - `ip_address: string`

        - `user_agent: string`

        - `user_id: string`

      - `UnauthenticatedUserActor object`

        - `type: optional "unauthenticated_user_actor"`

          default: unauthenticated_user_actor

        - `ip_address: string`

        - `user_agent: string`

        - `unauthenticated_email_address: optional string or null`

          format: email

      - `AnthropicActor object`

        - `type: optional "anthropic_actor"`

          default: anthropic_actor

        - `email_address: optional string or null`

          format: email

      - `SystemActor object`

        Automated background processing performed by Anthropic systems, acting
        without a user or customer credential.

        - `type: optional "system_actor"`

          default: system_actor

        - `service: optional string or null`

          Name of the automated process that performed the action, when known.

      - `AgentActor object`

        An agent acting under its own identity rather than a user's.

        - `type: optional "agent_actor"`

          default: agent_actor

        - `agent_id: string`

          The agent's ID, such as "cagt_01HX...".

      - `AdminAPIKeyActor object`

        - `type: optional "admin_api_key_actor"`

          default: admin_api_key_actor

        - `admin_api_key_id: string`

        - `ip_address: string`

        - `user_agent: string`

      - `ServiceAccountActor object`

        - `type: optional "service_account_actor"`

          default: service_account_actor

        - `ip_address: string`

        - `service_account_id: string`

        - `user_agent: string`

      - `ScimDirectorySyncActor object`

        - `type: optional "scim_directory_sync_actor"`

          default: scim_directory_sync_actor

        - `directory_id: string`

        - `workos_event_id: string`

        - `idp_connection_type: optional string or null`

      - `FederatedIdentityActor object`

        A federated external workload authenticated via a verified OIDC token.

        Carries the verified issuer, subject, and audience claims from the
        presented JWT.

        - `type: optional "federated_identity_actor"`

          default: federated_identity_actor

        - `issuer: string`

        - `subject: string`

        - `audience: optional array of string`

        - `ip_address: optional string or null`

        - `user_agent: optional string or null`

      - `FederatedActor object`

        An external identity asserted by a trusted provider — a cloud-provider
        gateway or a customer-registered federation issuer — acting without an
        Anthropic-provisioned account or service account.

        - `type: optional "federated_actor"`

          default: federated_actor

        - `provider: Aws or Azure or Gcp or Oidc`

          - `Aws object`

            Asserting party: the AWS account the organization is bound to.

            - `type: optional "aws"`

              default: aws

            - `account_id: string`

            - `signed_principal: string`

              The AWS-signed ARN of the IAM principal that requested the token.

          - `Azure object`

            Asserting party: the Azure subscription the organization is bound to.

            - `type: optional "azure"`

              default: azure

            - `subscription_id: string`

          - `Gcp object`

            Asserting party: the GCP project the organization is bound to.

            - `type: optional "gcp"`

              default: gcp

            - `project_number: string`

          - `Oidc object`

            Asserting party: a customer-registered OIDC federation issuer.

            - `type: optional "oidc"`

              default: oidc

            - `issuer: optional string or null`

              The federation issuer's URL. Null when the presented credential failed verification.

        - `ip_address: optional string or null`

        - `subject: optional string or null`

          The provider's verified identifier for the caller; its form depends on the provider.

        - `user_agent: optional string or null`

      - `AttestedDeviceActor object`

        An attested mobile device authenticated via Apple App Attest.

        - `type: optional "attested_device_actor"`

          default: attested_device_actor

        - `external_client_id: string`

        - `kid_hash: string`

        - `ip_address: optional string or null`

        - `user_agent: optional string or null`

    - `agent_id: string`

      The agent that was deleted, e.g. "cagt_01HX...".

    - `cascaded_agent_ids_truncated: boolean`

      True when the request that deleted agent_id deleted more agents with it than cascaded_agent_ids lists, which is capped at 100. Always false on an event whose cascaded_from_agent_id is set.

    - `id: optional string`

      Unique identifier for the activity e.g. 'activity_abcd1234'

    - `cascaded_agent_ids: optional array of string`

      Agents assigned to individual Slack channels that the same request also deleted because agent_id was the agent assigned to their entire Slack workspace. Each of them normally also has an event of its own, whose cascaded_from_agent_id is this agent_id. That event can be dated later than this one. Earlier deletions may have no such events, and others may lack some. To count deleted agents without counting one twice, count distinct agent IDs across agent_id and this list. Empty when no such agents were deleted, and always empty on an event whose cascaded_from_agent_id is set. Capped at 100 entries; cascaded_agent_ids_truncated is set when more were deleted.

    - `cascaded_from_agent_id: optional string or null`

      When set, the Slack workspace's dedicated agent whose deletion attempt caused this agent to be deleted. The parent's own deletion may have failed after the cascade committed — check for a separate event with agent_id = cascaded_from_agent_id to confirm. Unset on a direct deletion.

    - `created_at: optional string`

      When this activity occurred.

      format: date-time

    - `organization_id: optional string or null`

      Organization ID this activity is associated with

    - `organization_uuid: optional string or null`

      Organization UUID where the activity occurred. Null when the activity is not tied to an organization (for example, login and logout events or calls to the Compliance API).

  - `CcrAgentProxyAnthropicOidcTokenExchanged object`

    The Claude Code agent proxy exchanged a minted identity token for short-lived credentials in the organization's own cloud. Recorded for exchange targets only (such as "aws" and "gcp"; the "direct" target has no exchange step). One event is recorded per exchange call; a request served from the proxy's exchanged-credential cache does not exchange again and is not recorded here. Per-request detail for traffic the credentials were injected into is available in the agent proxy network events.

    - `type: optional "ccr_agent_proxy_anthropic_oidc_token_exchanged"`

      default: ccr_agent_proxy_anthropic_oidc_token_exchanged

    - `actor: APIActor or UserActor or UnauthenticatedUserActor or 9 more`

      - `APIActor object`

        - `type: optional "api_actor"`

          default: api_actor

        - `api_key_id: string`

        - `ip_address: string`

        - `user_agent: string`

      - `UserActor object`

        - `type: optional "user_actor"`

          default: user_actor

        - `email_address: string`

          format: email

        - `ip_address: string`

        - `user_agent: string`

        - `user_id: string`

      - `UnauthenticatedUserActor object`

        - `type: optional "unauthenticated_user_actor"`

          default: unauthenticated_user_actor

        - `ip_address: string`

        - `user_agent: string`

        - `unauthenticated_email_address: optional string or null`

          format: email

      - `AnthropicActor object`

        - `type: optional "anthropic_actor"`

          default: anthropic_actor

        - `email_address: optional string or null`

          format: email

      - `SystemActor object`

        Automated background processing performed by Anthropic systems, acting
        without a user or customer credential.

        - `type: optional "system_actor"`

          default: system_actor

        - `service: optional string or null`

          Name of the automated process that performed the action, when known.

      - `AgentActor object`

        An agent acting under its own identity rather than a user's.

        - `type: optional "agent_actor"`

          default: agent_actor

        - `agent_id: string`

          The agent's ID, such as "cagt_01HX...".

      - `AdminAPIKeyActor object`

        - `type: optional "admin_api_key_actor"`

          default: admin_api_key_actor

        - `admin_api_key_id: string`

        - `ip_address: string`

        - `user_agent: string`

      - `ServiceAccountActor object`

        - `type: optional "service_account_actor"`

          default: service_account_actor

        - `ip_address: string`

        - `service_account_id: string`

        - `user_agent: string`

      - `ScimDirectorySyncActor object`

        - `type: optional "scim_directory_sync_actor"`

          default: scim_directory_sync_actor

        - `directory_id: string`

        - `workos_event_id: string`

        - `idp_connection_type: optional string or null`

      - `FederatedIdentityActor object`

        A federated external workload authenticated via a verified OIDC token.

        Carries the verified issuer, subject, and audience claims from the
        presented JWT.

        - `type: optional "federated_identity_actor"`

          default: federated_identity_actor

        - `issuer: string`

        - `subject: string`

        - `audience: optional array of string`

        - `ip_address: optional string or null`

        - `user_agent: optional string or null`

      - `FederatedActor object`

        An external identity asserted by a trusted provider — a cloud-provider
        gateway or a customer-registered federation issuer — acting without an
        Anthropic-provisioned account or service account.

        - `type: optional "federated_actor"`

          default: federated_actor

        - `provider: Aws or Azure or Gcp or Oidc`

          - `Aws object`

            Asserting party: the AWS account the organization is bound to.

            - `type: optional "aws"`

              default: aws

            - `account_id: string`

            - `signed_principal: string`

              The AWS-signed ARN of the IAM principal that requested the token.

          - `Azure object`

            Asserting party: the Azure subscription the organization is bound to.

            - `type: optional "azure"`

              default: azure

            - `subscription_id: string`

          - `Gcp object`

            Asserting party: the GCP project the organization is bound to.

            - `type: optional "gcp"`

              default: gcp

            - `project_number: string`

          - `Oidc object`

            Asserting party: a customer-registered OIDC federation issuer.

            - `type: optional "oidc"`

              default: oidc

            - `issuer: optional string or null`

              The federation issuer's URL. Null when the presented credential failed verification.

        - `ip_address: optional string or null`

        - `subject: optional string or null`

          The provider's verified identifier for the caller; its form depends on the provider.

        - `user_agent: optional string or null`

      - `AttestedDeviceActor object`

        An attested mobile device authenticated via Apple App Attest.

        - `type: optional "attested_device_actor"`

          default: attested_device_actor

        - `external_client_id: string`

        - `kid_hash: string`

        - `ip_address: optional string or null`

        - `user_agent: optional string or null`

    - `agent_id: string`

      The Claude Code agent that owns the session, e.g. "cagt_01HX...". Empty when the session is not owned by an agent.

    - `credential_id: string`

      The credential row the exchange ran for, e.g. "apc_01HX...".

    - `profile_id: string`

      The agent proxy profile the credential belongs to, e.g. "capp_01HX...".

    - `role_arn: string`

      The IAM role the token was exchanged for ("aws" target), e.g. "arn:aws:iam::123456789012:role/example-role". Empty for other targets.

    - `role_session_name: string`

      The role session name the temporary credentials were issued under ("aws" target), matching the session name recorded in the organization's own AWS CloudTrail log. Empty for other targets.

    - `service_account: string`

      The Google Cloud service account the federated token was exchanged into ("gcp" target), e.g. "example@example-project.iam.gserviceaccount.com". Empty when the federated token was used directly, and for other targets.

    - `session_id: string`

      The Claude Code session whose request triggered the exchange, e.g. "cse_01HX..." or "session_01HX..." (the session's ID is carried in whichever tagged form the session's credential presented).

    - `target: string`

      The credential's configured target, e.g. "aws" or "gcp".

    - `id: optional string`

      Unique identifier for the activity e.g. 'activity_abcd1234'

    - `created_at: optional string`

      When this activity occurred.

      format: date-time

    - `credentials_expire_at: optional string or null`

      When the exchanged cloud credentials expire. Unset when the cloud provider did not return a lifetime; such credentials were used for the single triggering request and not cached.

      format: date-time

    - `organization_id: optional string or null`

      Organization ID this activity is associated with

    - `organization_uuid: optional string or null`

      Organization UUID where the activity occurred. Null when the activity is not tied to an organization (for example, login and logout events or calls to the Compliance API).

    - `slack_threads: optional array of object`

      The Slack threads in the session's provenance, when the session originated from Slack. At most 64 entries are included.

      - `channel_id: string`

        The Slack channel ID, e.g. "C0123ABCDE".

      - `enterprise_id: string`

        The Slack Enterprise Grid organization ID, e.g. "E0123ABCDE". Empty for workspaces that are not part of an Enterprise Grid.

      - `team_id: string`

        The Slack workspace (team) ID, e.g. "T0123ABCDE".

      - `thread_ts: string`

        The Slack thread timestamp within the channel, e.g. "1714000000.123456". Empty when no thread is recorded, for example for a session bound to a whole channel, or one that began before its thread existed.

  - `CcrAgentProxyAnthropicOidcTokenMinted object`

    The Claude Code agent proxy minted a short-lived identity token for an anthropic_oidc credential. One event is recorded per fresh token issuance; a request served from the proxy's short-lived token cache does not mint a new token and is not recorded here. Per-request detail for traffic the credential was injected into is available in the agent proxy network events.

    - `type: optional "ccr_agent_proxy_anthropic_oidc_token_minted"`

      default: ccr_agent_proxy_anthropic_oidc_token_minted

    - `actor: APIActor or UserActor or UnauthenticatedUserActor or 9 more`

      - `APIActor object`

        - `type: optional "api_actor"`

          default: api_actor

        - `api_key_id: string`

        - `ip_address: string`

        - `user_agent: string`

      - `UserActor object`

        - `type: optional "user_actor"`

          default: user_actor

        - `email_address: string`

          format: email

        - `ip_address: string`

        - `user_agent: string`

        - `user_id: string`

      - `UnauthenticatedUserActor object`

        - `type: optional "unauthenticated_user_actor"`

          default: unauthenticated_user_actor

        - `ip_address: string`

        - `user_agent: string`

        - `unauthenticated_email_address: optional string or null`

          format: email

      - `AnthropicActor object`

        - `type: optional "anthropic_actor"`

          default: anthropic_actor

        - `email_address: optional string or null`

          format: email

      - `SystemActor object`

        Automated background processing performed by Anthropic systems, acting
        without a user or customer credential.

        - `type: optional "system_actor"`

          default: system_actor

        - `service: optional string or null`

          Name of the automated process that performed the action, when known.

      - `AgentActor object`

        An agent acting under its own identity rather than a user's.

        - `type: optional "agent_actor"`

          default: agent_actor

        - `agent_id: string`

          The agent's ID, such as "cagt_01HX...".

      - `AdminAPIKeyActor object`

        - `type: optional "admin_api_key_actor"`

          default: admin_api_key_actor

        - `admin_api_key_id: string`

        - `ip_address: string`

        - `user_agent: string`

      - `ServiceAccountActor object`

        - `type: optional "service_account_actor"`

          default: service_account_actor

        - `ip_address: string`

        - `service_account_id: string`

        - `user_agent: string`

      - `ScimDirectorySyncActor object`

        - `type: optional "scim_directory_sync_actor"`

          default: scim_directory_sync_actor

        - `directory_id: string`

        - `workos_event_id: string`

        - `idp_connection_type: optional string or null`

      - `FederatedIdentityActor object`

        A federated external workload authenticated via a verified OIDC token.

        Carries the verified issuer, subject, and audience claims from the
        presented JWT.

        - `type: optional "federated_identity_actor"`

          default: federated_identity_actor

        - `issuer: string`

        - `subject: string`

        - `audience: optional array of string`

        - `ip_address: optional string or null`

        - `user_agent: optional string or null`

      - `FederatedActor object`

        An external identity asserted by a trusted provider — a cloud-provider
        gateway or a customer-registered federation issuer — acting without an
        Anthropic-provisioned account or service account.

        - `type: optional "federated_actor"`

          default: federated_actor

        - `provider: Aws or Azure or Gcp or Oidc`

          - `Aws object`

            Asserting party: the AWS account the organization is bound to.

            - `type: optional "aws"`

              default: aws

            - `account_id: string`

            - `signed_principal: string`

              The AWS-signed ARN of the IAM principal that requested the token.

          - `Azure object`

            Asserting party: the Azure subscription the organization is bound to.

            - `type: optional "azure"`

              default: azure

            - `subscription_id: string`

          - `Gcp object`

            Asserting party: the GCP project the organization is bound to.

            - `type: optional "gcp"`

              default: gcp

            - `project_number: string`

          - `Oidc object`

            Asserting party: a customer-registered OIDC federation issuer.

            - `type: optional "oidc"`

              default: oidc

            - `issuer: optional string or null`

              The federation issuer's URL. Null when the presented credential failed verification.

        - `ip_address: optional string or null`

        - `subject: optional string or null`

          The provider's verified identifier for the caller; its form depends on the provider.

        - `user_agent: optional string or null`

      - `AttestedDeviceActor object`

        An attested mobile device authenticated via Apple App Attest.

        - `type: optional "attested_device_actor"`

          default: attested_device_actor

        - `external_client_id: string`

        - `kid_hash: string`

        - `ip_address: optional string or null`

        - `user_agent: optional string or null`

    - `agent_id: string`

      The Claude Code agent that owns the session, e.g. "cagt_01HX...". Empty when the session is not owned by an agent.

    - `audience: string`

      The minted token's audience: the fixed token-exchange audience for the "aws" target, the credential row's Google workload identity pool provider URL for the "gcp" target, or the row's configured audience for the "direct" target.

    - `credential_id: string`

      The credential row the token was minted for, e.g. "apc_01HX...".

    - `issuance_path: "broker_report" or "direct" or "proxy_record" or "unspecified"`

      Which record of the issuance this event is. Unspecified on events published before this field existed.

      - `"broker_report"`

      - `"direct"`

      - `"proxy_record"`

      - `"unspecified"`

    - `mint_jti: string`

      The identifier of the mint attempt, a bare UUID. One mint through the Claude Tag mint broker produces two minted events that carry the same value, the broker's own report and the agent proxy's record. A reader counts issuances from the broker's reports by distinct report_id. Each non-empty value belongs to at most one issued token. Empty on events for mints that did not travel through the broker.

    - `profile_id: string`

      The agent proxy profile the credential belongs to, e.g. "capp_01HX...".

    - `report_id: string`

      The identity of the mint broker's report itself, a bare UUID. The broker mints it once per report and delivery retries repeat it, so several events carrying one report_id are duplicates of one report and collapse to one issuance. Present on broker_report events only.

    - `session_id: string`

      The Claude Code session whose request triggered the mint, e.g. "cse_01HX..." or "session_01HX..." (the session's ID is carried in whichever tagged form the session's credential presented).

    - `target: string`

      The credential's configured target, e.g. "aws", "gcp", or "direct".

    - `test_mint: string`

      Set when the token was minted by the gateway verification test that runs while an admin registers a custom-gateway audience: "wrong_subject" for the probe token the gateway must reject, "right_subject" for the control token it must accept. Empty for tokens minted for live sessions.

    - `id: optional string`

      Unique identifier for the activity e.g. 'activity_abcd1234'

    - `created_at: optional string`

      When this activity occurred.

      format: date-time

    - `grant_source: optional "bundle_attach_rule" or "profile_binding" or "unspecified" or null`

      What allowed the session to use the credential's profile for this mint: "profile_binding" (a binding of the profile covers the session, such as a binding to its organization or agent; reported even when a rule also applies) or "bundle_attach_rule" (a rule attached the profile to the session's Slack channel). Values may be added over time. Set only on the mint broker's reports, whose issuance_path is `broker_report`. Absent on other events and on events published before this field existed.

      - `"bundle_attach_rule"`

      - `"profile_binding"`

      - `"unspecified"`

    - `organization_id: optional string or null`

      Organization ID this activity is associated with

    - `organization_uuid: optional string or null`

      Organization UUID where the activity occurred. Null when the activity is not tied to an organization (for example, login and logout events or calls to the Compliance API).

    - `slack_threads: optional array of object`

      The Slack threads in the session's provenance, when the session originated from Slack. At most 64 entries are included.

      - `channel_id: string`

        The Slack channel ID, e.g. "C0123ABCDE".

      - `enterprise_id: string`

        The Slack Enterprise Grid organization ID, e.g. "E0123ABCDE". Empty for workspaces that are not part of an Enterprise Grid.

      - `team_id: string`

        The Slack workspace (team) ID, e.g. "T0123ABCDE".

      - `thread_ts: string`

        The Slack thread timestamp within the channel, e.g. "1714000000.123456". Empty when no thread is recorded, for example for a session bound to a whole channel, or one that began before its thread existed.

    - `token_expires_at: optional string or null`

      When the minted token expires.

      format: date-time

    - `token_jti: optional string or null`

      The issued token's unique identifier (its `jti` claim), for matching this event to the token a gateway or cloud provider received; not the same value as mint_jti. Set only when issuance_path is `proxy_record` or `direct`, for live sessions, and only when the identifier could be read.

  - `CcrAgentProxyCredentialCreated object`

    A Claude Code agent proxy credential was created. Credentials hold the secrets the agent proxy injects into requests Claude Code sessions send to approved external services; each credential belongs to an agent proxy profile. Audit events carry only credential names and settings, never the secret material itself.

    - `type: optional "ccr_agent_proxy_credential_created"`

      default: ccr_agent_proxy_credential_created

    - `actor: APIActor or UserActor or UnauthenticatedUserActor or 9 more`

      - `APIActor object`

        - `type: optional "api_actor"`

          default: api_actor

        - `api_key_id: string`

        - `ip_address: string`

        - `user_agent: string`

      - `UserActor object`

        - `type: optional "user_actor"`

          default: user_actor

        - `email_address: string`

          format: email

        - `ip_address: string`

        - `user_agent: string`

        - `user_id: string`

      - `UnauthenticatedUserActor object`

        - `type: optional "unauthenticated_user_actor"`

          default: unauthenticated_user_actor

        - `ip_address: string`

        - `user_agent: string`

        - `unauthenticated_email_address: optional string or null`

          format: email

      - `AnthropicActor object`

        - `type: optional "anthropic_actor"`

          default: anthropic_actor

        - `email_address: optional string or null`

          format: email

      - `SystemActor object`

        Automated background processing performed by Anthropic systems, acting
        without a user or customer credential.

        - `type: optional "system_actor"`

          default: system_actor

        - `service: optional string or null`

          Name of the automated process that performed the action, when known.

      - `AgentActor object`

        An agent acting under its own identity rather than a user's.

        - `type: optional "agent_actor"`

          default: agent_actor

        - `agent_id: string`

          The agent's ID, such as "cagt_01HX...".

      - `AdminAPIKeyActor object`

        - `type: optional "admin_api_key_actor"`

          default: admin_api_key_actor

        - `admin_api_key_id: string`

        - `ip_address: string`

        - `user_agent: string`

      - `ServiceAccountActor object`

        - `type: optional "service_account_actor"`

          default: service_account_actor

        - `ip_address: string`

        - `service_account_id: string`

        - `user_agent: string`

      - `ScimDirectorySyncActor object`

        - `type: optional "scim_directory_sync_actor"`

          default: scim_directory_sync_actor

        - `directory_id: string`

        - `workos_event_id: string`

        - `idp_connection_type: optional string or null`

      - `FederatedIdentityActor object`

        A federated external workload authenticated via a verified OIDC token.

        Carries the verified issuer, subject, and audience claims from the
        presented JWT.

        - `type: optional "federated_identity_actor"`

          default: federated_identity_actor

        - `issuer: string`

        - `subject: string`

        - `audience: optional array of string`

        - `ip_address: optional string or null`

        - `user_agent: optional string or null`

      - `FederatedActor object`

        An external identity asserted by a trusted provider — a cloud-provider
        gateway or a customer-registered federation issuer — acting without an
        Anthropic-provisioned account or service account.

        - `type: optional "federated_actor"`

          default: federated_actor

        - `provider: Aws or Azure or Gcp or Oidc`

          - `Aws object`

            Asserting party: the AWS account the organization is bound to.

            - `type: optional "aws"`

              default: aws

            - `account_id: string`

            - `signed_principal: string`

              The AWS-signed ARN of the IAM principal that requested the token.

          - `Azure object`

            Asserting party: the Azure subscription the organization is bound to.

            - `type: optional "azure"`

              default: azure

            - `subscription_id: string`

          - `Gcp object`

            Asserting party: the GCP project the organization is bound to.

            - `type: optional "gcp"`

              default: gcp

            - `project_number: string`

          - `Oidc object`

            Asserting party: a customer-registered OIDC federation issuer.

            - `type: optional "oidc"`

              default: oidc

            - `issuer: optional string or null`

              The federation issuer's URL. Null when the presented credential failed verification.

        - `ip_address: optional string or null`

        - `subject: optional string or null`

          The provider's verified identifier for the caller; its form depends on the provider.

        - `user_agent: optional string or null`

      - `AttestedDeviceActor object`

        An attested mobile device authenticated via Apple App Attest.

        - `type: optional "attested_device_actor"`

          default: attested_device_actor

        - `external_client_id: string`

        - `kid_hash: string`

        - `ip_address: optional string or null`

        - `user_agent: optional string or null`

    - `credential_id: string`

      The credential that was created, e.g. "apc_01HX...".

    - `credential_type: string`

      The kind of credential, e.g. "bearer", "basic", "github_app", "mtls".

    - `display_name: string`

      The credential's display name.

    - `host_constraint_truncated: boolean`

      Whether host_constraint was capped and omits some of the configured host name patterns.

    - `profile_id: string`

      The agent proxy profile the credential belongs to, e.g. "capp_01HX...".

    - `id: optional string`

      Unique identifier for the activity e.g. 'activity_abcd1234'

    - `authorization_basis: optional object or null`

      How the actor was authorized to create this credential. Absent on system-initiated operations and on credentials created via a provisioning link.

      - `slack_channel_id: string`

        The Slack channel the credential's agent proxy profile is bound to, e.g. "C01ABC...".

      - `slack_enterprise_id: string`

        The Slack Enterprise Grid organization containing the workspace, e.g. "E01ABC...". Empty when the workspace does not belong to an Enterprise Grid organization.

      - `slack_team_id: string`

        The Slack workspace the credential's agent proxy profile is bound to, e.g. "T01ABC...".

      - `via_entitlement_leg: boolean`

        True when the actor's permission came from a custom role assigned in Roles & permissions. False when it came from a built-in Owner or Admin role.

      - `via_full_manage: boolean`

        True when the actor held the organization-wide Claude Tag management permission. False when the actor was instead authorized for the Slack channel identified below, either via the per-channel `claude_tag_channel:manage` permission or, when `via_account_assignment` is true, via a direct channel-manager assignment.

      - `granting_role_ids: optional array of string`

        The tagged IDs of the custom roles that granted the actor the per-channel `claude_tag_channel:manage` permission, e.g. "rbac_role_01HX...". Empty when `via_full_manage` is true (the actor was authorized by the organization-wide permission, so no per-channel role grant was evaluated) and when `via_account_assignment` is true (no role stands behind a direct assignment).

      - `via_account_assignment: optional boolean or null`

        True when the actor was authorized because an owner or admin assigned them directly as a manager of the Slack channel identified below (see ccr_channel_manager_added), rather than through a permission held via a role. When true, `via_full_manage` and `via_entitlement_leg` are false and `granting_role_ids` is empty. Absent on events recorded before direct channel-manager assignments existed; treat absence as false.

    - `created_at: optional string`

      When this activity occurred.

      format: date-time

    - `host_constraint: optional array of string`

      The host name patterns the credential may be sent to, e.g. "api.example.com" or "*.example.com". At most 100 entries are included; host_constraint_truncated indicates when the configured set is larger.

    - `organization_id: optional string or null`

      Organization ID this activity is associated with

    - `organization_uuid: optional string or null`

      Organization UUID where the activity occurred. Null when the activity is not tied to an organization (for example, login and logout events or calls to the Compliance API).

  - `CcrAgentProxyCredentialDeleted object`

    A Claude Code agent proxy credential was deleted. Its secret material was removed and can no longer be sent to any host.

    - `type: optional "ccr_agent_proxy_credential_deleted"`

      default: ccr_agent_proxy_credential_deleted

    - `actor: APIActor or UserActor or UnauthenticatedUserActor or 9 more`

      - `APIActor object`

        - `type: optional "api_actor"`

          default: api_actor

        - `api_key_id: string`

        - `ip_address: string`

        - `user_agent: string`

      - `UserActor object`

        - `type: optional "user_actor"`

          default: user_actor

        - `email_address: string`

          format: email

        - `ip_address: string`

        - `user_agent: string`

        - `user_id: string`

      - `UnauthenticatedUserActor object`

        - `type: optional "unauthenticated_user_actor"`

          default: unauthenticated_user_actor

        - `ip_address: string`

        - `user_agent: string`

        - `unauthenticated_email_address: optional string or null`

          format: email

      - `AnthropicActor object`

        - `type: optional "anthropic_actor"`

          default: anthropic_actor

        - `email_address: optional string or null`

          format: email

      - `SystemActor object`

        Automated background processing performed by Anthropic systems, acting
        without a user or customer credential.

        - `type: optional "system_actor"`

          default: system_actor

        - `service: optional string or null`

          Name of the automated process that performed the action, when known.

      - `AgentActor object`

        An agent acting under its own identity rather than a user's.

        - `type: optional "agent_actor"`

          default: agent_actor

        - `agent_id: string`

          The agent's ID, such as "cagt_01HX...".

      - `AdminAPIKeyActor object`

        - `type: optional "admin_api_key_actor"`

          default: admin_api_key_actor

        - `admin_api_key_id: string`

        - `ip_address: string`

        - `user_agent: string`

      - `ServiceAccountActor object`

        - `type: optional "service_account_actor"`

          default: service_account_actor

        - `ip_address: string`

        - `service_account_id: string`

        - `user_agent: string`

      - `ScimDirectorySyncActor object`

        - `type: optional "scim_directory_sync_actor"`

          default: scim_directory_sync_actor

        - `directory_id: string`

        - `workos_event_id: string`

        - `idp_connection_type: optional string or null`

      - `FederatedIdentityActor object`

        A federated external workload authenticated via a verified OIDC token.

        Carries the verified issuer, subject, and audience claims from the
        presented JWT.

        - `type: optional "federated_identity_actor"`

          default: federated_identity_actor

        - `issuer: string`

        - `subject: string`

        - `audience: optional array of string`

        - `ip_address: optional string or null`

        - `user_agent: optional string or null`

      - `FederatedActor object`

        An external identity asserted by a trusted provider — a cloud-provider
        gateway or a customer-registered federation issuer — acting without an
        Anthropic-provisioned account or service account.

        - `type: optional "federated_actor"`

          default: federated_actor

        - `provider: Aws or Azure or Gcp or Oidc`

          - `Aws object`

            Asserting party: the AWS account the organization is bound to.

            - `type: optional "aws"`

              default: aws

            - `account_id: string`

            - `signed_principal: string`

              The AWS-signed ARN of the IAM principal that requested the token.

          - `Azure object`

            Asserting party: the Azure subscription the organization is bound to.

            - `type: optional "azure"`

              default: azure

            - `subscription_id: string`

          - `Gcp object`

            Asserting party: the GCP project the organization is bound to.

            - `type: optional "gcp"`

              default: gcp

            - `project_number: string`

          - `Oidc object`

            Asserting party: a customer-registered OIDC federation issuer.

            - `type: optional "oidc"`

              default: oidc

            - `issuer: optional string or null`

              The federation issuer's URL. Null when the presented credential failed verification.

        - `ip_address: optional string or null`

        - `subject: optional string or null`

          The provider's verified identifier for the caller; its form depends on the provider.

        - `user_agent: optional string or null`

      - `AttestedDeviceActor object`

        An attested mobile device authenticated via Apple App Attest.

        - `type: optional "attested_device_actor"`

          default: attested_device_actor

        - `external_client_id: string`

        - `kid_hash: string`

        - `ip_address: optional string or null`

        - `user_agent: optional string or null`

    - `credential_id: string`

      The credential that was deleted, e.g. "apc_01HX...".

    - `profile_id: string`

      The agent proxy profile the credential belonged to, e.g. "capp_01HX...". Carried so the deletion can be correlated with the profile's other audit events after the credential row no longer exists.

    - `id: optional string`

      Unique identifier for the activity e.g. 'activity_abcd1234'

    - `authorization_basis: optional object or null`

      How the actor was authorized to delete this credential.

      - `slack_channel_id: string`

        The Slack channel the credential's agent proxy profile is bound to, e.g. "C01ABC...".

      - `slack_enterprise_id: string`

        The Slack Enterprise Grid organization containing the workspace, e.g. "E01ABC...". Empty when the workspace does not belong to an Enterprise Grid organization.

      - `slack_team_id: string`

        The Slack workspace the credential's agent proxy profile is bound to, e.g. "T01ABC...".

      - `via_entitlement_leg: boolean`

        True when the actor's permission came from a custom role assigned in Roles & permissions. False when it came from a built-in Owner or Admin role.

      - `via_full_manage: boolean`

        True when the actor held the organization-wide Claude Tag management permission. False when the actor was instead authorized for the Slack channel identified below, either via the per-channel `claude_tag_channel:manage` permission or, when `via_account_assignment` is true, via a direct channel-manager assignment.

      - `granting_role_ids: optional array of string`

        The tagged IDs of the custom roles that granted the actor the per-channel `claude_tag_channel:manage` permission, e.g. "rbac_role_01HX...". Empty when `via_full_manage` is true (the actor was authorized by the organization-wide permission, so no per-channel role grant was evaluated) and when `via_account_assignment` is true (no role stands behind a direct assignment).

      - `via_account_assignment: optional boolean or null`

        True when the actor was authorized because an owner or admin assigned them directly as a manager of the Slack channel identified below (see ccr_channel_manager_added), rather than through a permission held via a role. When true, `via_full_manage` and `via_entitlement_leg` are false and `granting_role_ids` is empty. Absent on events recorded before direct channel-manager assignments existed; treat absence as false.

    - `created_at: optional string`

      When this activity occurred.

      format: date-time

    - `organization_id: optional string or null`

      Organization ID this activity is associated with

    - `organization_uuid: optional string or null`

      Organization UUID where the activity occurred. Null when the activity is not tied to an organization (for example, login and logout events or calls to the Compliance API).

  - `CcrAgentProxyCredentialRotated object`

    A Claude Code agent proxy credential's secret material was replaced. The replacement keeps the same name, profile, and allowed hosts under a new credential identifier, and everything that referenced the old credential now uses the replacement.

    - `type: optional "ccr_agent_proxy_credential_rotated"`

      default: ccr_agent_proxy_credential_rotated

    - `actor: APIActor or UserActor or UnauthenticatedUserActor or 9 more`

      - `APIActor object`

        - `type: optional "api_actor"`

          default: api_actor

        - `api_key_id: string`

        - `ip_address: string`

        - `user_agent: string`

      - `UserActor object`

        - `type: optional "user_actor"`

          default: user_actor

        - `email_address: string`

          format: email

        - `ip_address: string`

        - `user_agent: string`

        - `user_id: string`

      - `UnauthenticatedUserActor object`

        - `type: optional "unauthenticated_user_actor"`

          default: unauthenticated_user_actor

        - `ip_address: string`

        - `user_agent: string`

        - `unauthenticated_email_address: optional string or null`

          format: email

      - `AnthropicActor object`

        - `type: optional "anthropic_actor"`

          default: anthropic_actor

        - `email_address: optional string or null`

          format: email

      - `SystemActor object`

        Automated background processing performed by Anthropic systems, acting
        without a user or customer credential.

        - `type: optional "system_actor"`

          default: system_actor

        - `service: optional string or null`

          Name of the automated process that performed the action, when known.

      - `AgentActor object`

        An agent acting under its own identity rather than a user's.

        - `type: optional "agent_actor"`

          default: agent_actor

        - `agent_id: string`

          The agent's ID, such as "cagt_01HX...".

      - `AdminAPIKeyActor object`

        - `type: optional "admin_api_key_actor"`

          default: admin_api_key_actor

        - `admin_api_key_id: string`

        - `ip_address: string`

        - `user_agent: string`

      - `ServiceAccountActor object`

        - `type: optional "service_account_actor"`

          default: service_account_actor

        - `ip_address: string`

        - `service_account_id: string`

        - `user_agent: string`

      - `ScimDirectorySyncActor object`

        - `type: optional "scim_directory_sync_actor"`

          default: scim_directory_sync_actor

        - `directory_id: string`

        - `workos_event_id: string`

        - `idp_connection_type: optional string or null`

      - `FederatedIdentityActor object`

        A federated external workload authenticated via a verified OIDC token.

        Carries the verified issuer, subject, and audience claims from the
        presented JWT.

        - `type: optional "federated_identity_actor"`

          default: federated_identity_actor

        - `issuer: string`

        - `subject: string`

        - `audience: optional array of string`

        - `ip_address: optional string or null`

        - `user_agent: optional string or null`

      - `FederatedActor object`

        An external identity asserted by a trusted provider — a cloud-provider
        gateway or a customer-registered federation issuer — acting without an
        Anthropic-provisioned account or service account.

        - `type: optional "federated_actor"`

          default: federated_actor

        - `provider: Aws or Azure or Gcp or Oidc`

          - `Aws object`

            Asserting party: the AWS account the organization is bound to.

            - `type: optional "aws"`

              default: aws

            - `account_id: string`

            - `signed_principal: string`

              The AWS-signed ARN of the IAM principal that requested the token.

          - `Azure object`

            Asserting party: the Azure subscription the organization is bound to.

            - `type: optional "azure"`

              default: azure

            - `subscription_id: string`

          - `Gcp object`

            Asserting party: the GCP project the organization is bound to.

            - `type: optional "gcp"`

              default: gcp

            - `project_number: string`

          - `Oidc object`

            Asserting party: a customer-registered OIDC federation issuer.

            - `type: optional "oidc"`

              default: oidc

            - `issuer: optional string or null`

              The federation issuer's URL. Null when the presented credential failed verification.

        - `ip_address: optional string or null`

        - `subject: optional string or null`

          The provider's verified identifier for the caller; its form depends on the provider.

        - `user_agent: optional string or null`

      - `AttestedDeviceActor object`

        An attested mobile device authenticated via Apple App Attest.

        - `type: optional "attested_device_actor"`

          default: attested_device_actor

        - `external_client_id: string`

        - `kid_hash: string`

        - `ip_address: optional string or null`

        - `user_agent: optional string or null`

    - `credential_id: string`

      The replacement credential, e.g. "apc_01HX...".

    - `credential_type: string`

      The kind of credential, e.g. "bearer", "basic", "github_app", "mtls".

    - `destinations_repointed: number`

      The number of agent proxy destinations that referenced the old credential and now reference the replacement.

    - `display_name: string`

      The credential's display name.

    - `previous_credential_id: string`

      The credential that was replaced, e.g. "apc_01HX...".

    - `profile_id: string`

      The agent proxy profile the credential belongs to, e.g. "capp_01HX...".

    - `rules_repointed: number`

      The number of agent proxy rules that referenced the old credential and now reference the replacement.

    - `id: optional string`

      Unique identifier for the activity e.g. 'activity_abcd1234'

    - `authorization_basis: optional object or null`

      How the actor was authorized to rotate this credential. Absent on automatic rotations initiated by the system rather than by a user.

      - `slack_channel_id: string`

        The Slack channel the credential's agent proxy profile is bound to, e.g. "C01ABC...".

      - `slack_enterprise_id: string`

        The Slack Enterprise Grid organization containing the workspace, e.g. "E01ABC...". Empty when the workspace does not belong to an Enterprise Grid organization.

      - `slack_team_id: string`

        The Slack workspace the credential's agent proxy profile is bound to, e.g. "T01ABC...".

      - `via_entitlement_leg: boolean`

        True when the actor's permission came from a custom role assigned in Roles & permissions. False when it came from a built-in Owner or Admin role.

      - `via_full_manage: boolean`

        True when the actor held the organization-wide Claude Tag management permission. False when the actor was instead authorized for the Slack channel identified below, either via the per-channel `claude_tag_channel:manage` permission or, when `via_account_assignment` is true, via a direct channel-manager assignment.

      - `granting_role_ids: optional array of string`

        The tagged IDs of the custom roles that granted the actor the per-channel `claude_tag_channel:manage` permission, e.g. "rbac_role_01HX...". Empty when `via_full_manage` is true (the actor was authorized by the organization-wide permission, so no per-channel role grant was evaluated) and when `via_account_assignment` is true (no role stands behind a direct assignment).

      - `via_account_assignment: optional boolean or null`

        True when the actor was authorized because an owner or admin assigned them directly as a manager of the Slack channel identified below (see ccr_channel_manager_added), rather than through a permission held via a role. When true, `via_full_manage` and `via_entitlement_leg` are false and `granting_role_ids` is empty. Absent on events recorded before direct channel-manager assignments existed; treat absence as false.

    - `created_at: optional string`

      When this activity occurred.

      format: date-time

    - `organization_id: optional string or null`

      Organization ID this activity is associated with

    - `organization_uuid: optional string or null`

      Organization UUID where the activity occurred. Null when the activity is not tied to an organization (for example, login and logout events or calls to the Compliance API).

  - `CcrAgentProxyCredentialUpdated object`

    A Claude Code agent proxy credential's settings were updated. Only the display name and the allowed host patterns can be updated; the secret material can only be replaced through a rotation.

    - `type: optional "ccr_agent_proxy_credential_updated"`

      default: ccr_agent_proxy_credential_updated

    - `actor: APIActor or UserActor or UnauthenticatedUserActor or 9 more`

      - `APIActor object`

        - `type: optional "api_actor"`

          default: api_actor

        - `api_key_id: string`

        - `ip_address: string`

        - `user_agent: string`

      - `UserActor object`

        - `type: optional "user_actor"`

          default: user_actor

        - `email_address: string`

          format: email

        - `ip_address: string`

        - `user_agent: string`

        - `user_id: string`

      - `UnauthenticatedUserActor object`

        - `type: optional "unauthenticated_user_actor"`

          default: unauthenticated_user_actor

        - `ip_address: string`

        - `user_agent: string`

        - `unauthenticated_email_address: optional string or null`

          format: email

      - `AnthropicActor object`

        - `type: optional "anthropic_actor"`

          default: anthropic_actor

        - `email_address: optional string or null`

          format: email

      - `SystemActor object`

        Automated background processing performed by Anthropic systems, acting
        without a user or customer credential.

        - `type: optional "system_actor"`

          default: system_actor

        - `service: optional string or null`

          Name of the automated process that performed the action, when known.

      - `AgentActor object`

        An agent acting under its own identity rather than a user's.

        - `type: optional "agent_actor"`

          default: agent_actor

        - `agent_id: string`

          The agent's ID, such as "cagt_01HX...".

      - `AdminAPIKeyActor object`

        - `type: optional "admin_api_key_actor"`

          default: admin_api_key_actor

        - `admin_api_key_id: string`

        - `ip_address: string`

        - `user_agent: string`

      - `ServiceAccountActor object`

        - `type: optional "service_account_actor"`

          default: service_account_actor

        - `ip_address: string`

        - `service_account_id: string`

        - `user_agent: string`

      - `ScimDirectorySyncActor object`

        - `type: optional "scim_directory_sync_actor"`

          default: scim_directory_sync_actor

        - `directory_id: string`

        - `workos_event_id: string`

        - `idp_connection_type: optional string or null`

      - `FederatedIdentityActor object`

        A federated external workload authenticated via a verified OIDC token.

        Carries the verified issuer, subject, and audience claims from the
        presented JWT.

        - `type: optional "federated_identity_actor"`

          default: federated_identity_actor

        - `issuer: string`

        - `subject: string`

        - `audience: optional array of string`

        - `ip_address: optional string or null`

        - `user_agent: optional string or null`

      - `FederatedActor object`

        An external identity asserted by a trusted provider — a cloud-provider
        gateway or a customer-registered federation issuer — acting without an
        Anthropic-provisioned account or service account.

        - `type: optional "federated_actor"`

          default: federated_actor

        - `provider: Aws or Azure or Gcp or Oidc`

          - `Aws object`

            Asserting party: the AWS account the organization is bound to.

            - `type: optional "aws"`

              default: aws

            - `account_id: string`

            - `signed_principal: string`

              The AWS-signed ARN of the IAM principal that requested the token.

          - `Azure object`

            Asserting party: the Azure subscription the organization is bound to.

            - `type: optional "azure"`

              default: azure

            - `subscription_id: string`

          - `Gcp object`

            Asserting party: the GCP project the organization is bound to.

            - `type: optional "gcp"`

              default: gcp

            - `project_number: string`

          - `Oidc object`

            Asserting party: a customer-registered OIDC federation issuer.

            - `type: optional "oidc"`

              default: oidc

            - `issuer: optional string or null`

              The federation issuer's URL. Null when the presented credential failed verification.

        - `ip_address: optional string or null`

        - `subject: optional string or null`

          The provider's verified identifier for the caller; its form depends on the provider.

        - `user_agent: optional string or null`

      - `AttestedDeviceActor object`

        An attested mobile device authenticated via Apple App Attest.

        - `type: optional "attested_device_actor"`

          default: attested_device_actor

        - `external_client_id: string`

        - `kid_hash: string`

        - `ip_address: optional string or null`

        - `user_agent: optional string or null`

    - `credential_id: string`

      The credential that was updated, e.g. "apc_01HX...".

    - `display_name: string`

      The credential's display name after the update.

    - `host_constraint_truncated: boolean`

      Whether host_constraint was capped and omits some of the configured host name patterns.

    - `profile_id: string`

      The agent proxy profile the credential belongs to, e.g. "capp_01HX...".

    - `id: optional string`

      Unique identifier for the activity e.g. 'activity_abcd1234'

    - `authorization_basis: optional object or null`

      How the actor was authorized to update this credential.

      - `slack_channel_id: string`

        The Slack channel the credential's agent proxy profile is bound to, e.g. "C01ABC...".

      - `slack_enterprise_id: string`

        The Slack Enterprise Grid organization containing the workspace, e.g. "E01ABC...". Empty when the workspace does not belong to an Enterprise Grid organization.

      - `slack_team_id: string`

        The Slack workspace the credential's agent proxy profile is bound to, e.g. "T01ABC...".

      - `via_entitlement_leg: boolean`

        True when the actor's permission came from a custom role assigned in Roles & permissions. False when it came from a built-in Owner or Admin role.

      - `via_full_manage: boolean`

        True when the actor held the organization-wide Claude Tag management permission. False when the actor was instead authorized for the Slack channel identified below, either via the per-channel `claude_tag_channel:manage` permission or, when `via_account_assignment` is true, via a direct channel-manager assignment.

      - `granting_role_ids: optional array of string`

        The tagged IDs of the custom roles that granted the actor the per-channel `claude_tag_channel:manage` permission, e.g. "rbac_role_01HX...". Empty when `via_full_manage` is true (the actor was authorized by the organization-wide permission, so no per-channel role grant was evaluated) and when `via_account_assignment` is true (no role stands behind a direct assignment).

      - `via_account_assignment: optional boolean or null`

        True when the actor was authorized because an owner or admin assigned them directly as a manager of the Slack channel identified below (see ccr_channel_manager_added), rather than through a permission held via a role. When true, `via_full_manage` and `via_entitlement_leg` are false and `granting_role_ids` is empty. Absent on events recorded before direct channel-manager assignments existed; treat absence as false.

    - `created_at: optional string`

      When this activity occurred.

      format: date-time

    - `host_constraint: optional array of string`

      The host name patterns the credential may be sent to after the update, e.g. "api.example.com" or "*.example.com". Populated only when the update changed them. At most 100 entries are included; host_constraint_truncated indicates when the configured set is larger.

    - `organization_id: optional string or null`

      Organization ID this activity is associated with

    - `organization_uuid: optional string or null`

      Organization UUID where the activity occurred. Null when the activity is not tied to an organization (for example, login and logout events or calls to the Compliance API).

    - `updated_fields: optional array of string`

      Names of the settings included in the update: "display_name", "host_constraint".

  - `CcrAgentProxyDestinationCreated object`

    An agent proxy destination was created: a server to which a rule can send a session's allowed outbound requests in place of the host each request names.

    - `type: optional "ccr_agent_proxy_destination_created"`

      default: ccr_agent_proxy_destination_created

    - `actor: APIActor or UserActor or UnauthenticatedUserActor or 9 more`

      - `APIActor object`

        - `type: optional "api_actor"`

          default: api_actor

        - `api_key_id: string`

        - `ip_address: string`

        - `user_agent: string`

      - `UserActor object`

        - `type: optional "user_actor"`

          default: user_actor

        - `email_address: string`

          format: email

        - `ip_address: string`

        - `user_agent: string`

        - `user_id: string`

      - `UnauthenticatedUserActor object`

        - `type: optional "unauthenticated_user_actor"`

          default: unauthenticated_user_actor

        - `ip_address: string`

        - `user_agent: string`

        - `unauthenticated_email_address: optional string or null`

          format: email

      - `AnthropicActor object`

        - `type: optional "anthropic_actor"`

          default: anthropic_actor

        - `email_address: optional string or null`

          format: email

      - `SystemActor object`

        Automated background processing performed by Anthropic systems, acting
        without a user or customer credential.

        - `type: optional "system_actor"`

          default: system_actor

        - `service: optional string or null`

          Name of the automated process that performed the action, when known.

      - `AgentActor object`

        An agent acting under its own identity rather than a user's.

        - `type: optional "agent_actor"`

          default: agent_actor

        - `agent_id: string`

          The agent's ID, such as "cagt_01HX...".

      - `AdminAPIKeyActor object`

        - `type: optional "admin_api_key_actor"`

          default: admin_api_key_actor

        - `admin_api_key_id: string`

        - `ip_address: string`

        - `user_agent: string`

      - `ServiceAccountActor object`

        - `type: optional "service_account_actor"`

          default: service_account_actor

        - `ip_address: string`

        - `service_account_id: string`

        - `user_agent: string`

      - `ScimDirectorySyncActor object`

        - `type: optional "scim_directory_sync_actor"`

          default: scim_directory_sync_actor

        - `directory_id: string`

        - `workos_event_id: string`

        - `idp_connection_type: optional string or null`

      - `FederatedIdentityActor object`

        A federated external workload authenticated via a verified OIDC token.

        Carries the verified issuer, subject, and audience claims from the
        presented JWT.

        - `type: optional "federated_identity_actor"`

          default: federated_identity_actor

        - `issuer: string`

        - `subject: string`

        - `audience: optional array of string`

        - `ip_address: optional string or null`

        - `user_agent: optional string or null`

      - `FederatedActor object`

        An external identity asserted by a trusted provider — a cloud-provider
        gateway or a customer-registered federation issuer — acting without an
        Anthropic-provisioned account or service account.

        - `type: optional "federated_actor"`

          default: federated_actor

        - `provider: Aws or Azure or Gcp or Oidc`

          - `Aws object`

            Asserting party: the AWS account the organization is bound to.

            - `type: optional "aws"`

              default: aws

            - `account_id: string`

            - `signed_principal: string`

              The AWS-signed ARN of the IAM principal that requested the token.

          - `Azure object`

            Asserting party: the Azure subscription the organization is bound to.

            - `type: optional "azure"`

              default: azure

            - `subscription_id: string`

          - `Gcp object`

            Asserting party: the GCP project the organization is bound to.

            - `type: optional "gcp"`

              default: gcp

            - `project_number: string`

          - `Oidc object`

            Asserting party: a customer-registered OIDC federation issuer.

            - `type: optional "oidc"`

              default: oidc

            - `issuer: optional string or null`

              The federation issuer's URL. Null when the presented credential failed verification.

        - `ip_address: optional string or null`

        - `subject: optional string or null`

          The provider's verified identifier for the caller; its form depends on the provider.

        - `user_agent: optional string or null`

      - `AttestedDeviceActor object`

        An attested mobile device authenticated via Apple App Attest.

        - `type: optional "attested_device_actor"`

          default: attested_device_actor

        - `external_client_id: string`

        - `kid_hash: string`

        - `ip_address: optional string or null`

        - `user_agent: optional string or null`

    - `custom_ca_configured: boolean`

      Whether a certificate authority bundle is configured on the destination for checking its server certificate.

    - `destination_id: string`

      The destination that was created, e.g. "apd_01HX...".

    - `profile_id: string`

      The agent proxy profile the destination belongs to, e.g. "capp_01HX...".

    - `id: optional string`

      Unique identifier for the activity e.g. 'activity_abcd1234'

    - `client_tls_credential_id: optional string or null`

      The managed credential presented as the client certificate when connecting to the destination, e.g. "apc_01HX..."; unset when none is presented.

    - `created_at: optional string`

      When this activity occurred.

      format: date-time

    - `organization_id: optional string or null`

      Organization ID this activity is associated with

    - `organization_uuid: optional string or null`

      Organization UUID where the activity occurred. Null when the activity is not tied to an organization (for example, login and logout events or calls to the Compliance API).

  - `CcrAgentProxyDestinationDeleted object`

    An agent proxy destination was deleted.

    - `type: optional "ccr_agent_proxy_destination_deleted"`

      default: ccr_agent_proxy_destination_deleted

    - `actor: APIActor or UserActor or UnauthenticatedUserActor or 9 more`

      - `APIActor object`

        - `type: optional "api_actor"`

          default: api_actor

        - `api_key_id: string`

        - `ip_address: string`

        - `user_agent: string`

      - `UserActor object`

        - `type: optional "user_actor"`

          default: user_actor

        - `email_address: string`

          format: email

        - `ip_address: string`

        - `user_agent: string`

        - `user_id: string`

      - `UnauthenticatedUserActor object`

        - `type: optional "unauthenticated_user_actor"`

          default: unauthenticated_user_actor

        - `ip_address: string`

        - `user_agent: string`

        - `unauthenticated_email_address: optional string or null`

          format: email

      - `AnthropicActor object`

        - `type: optional "anthropic_actor"`

          default: anthropic_actor

        - `email_address: optional string or null`

          format: email

      - `SystemActor object`

        Automated background processing performed by Anthropic systems, acting
        without a user or customer credential.

        - `type: optional "system_actor"`

          default: system_actor

        - `service: optional string or null`

          Name of the automated process that performed the action, when known.

      - `AgentActor object`

        An agent acting under its own identity rather than a user's.

        - `type: optional "agent_actor"`

          default: agent_actor

        - `agent_id: string`

          The agent's ID, such as "cagt_01HX...".

      - `AdminAPIKeyActor object`

        - `type: optional "admin_api_key_actor"`

          default: admin_api_key_actor

        - `admin_api_key_id: string`

        - `ip_address: string`

        - `user_agent: string`

      - `ServiceAccountActor object`

        - `type: optional "service_account_actor"`

          default: service_account_actor

        - `ip_address: string`

        - `service_account_id: string`

        - `user_agent: string`

      - `ScimDirectorySyncActor object`

        - `type: optional "scim_directory_sync_actor"`

          default: scim_directory_sync_actor

        - `directory_id: string`

        - `workos_event_id: string`

        - `idp_connection_type: optional string or null`

      - `FederatedIdentityActor object`

        A federated external workload authenticated via a verified OIDC token.

        Carries the verified issuer, subject, and audience claims from the
        presented JWT.

        - `type: optional "federated_identity_actor"`

          default: federated_identity_actor

        - `issuer: string`

        - `subject: string`

        - `audience: optional array of string`

        - `ip_address: optional string or null`

        - `user_agent: optional string or null`

      - `FederatedActor object`

        An external identity asserted by a trusted provider — a cloud-provider
        gateway or a customer-registered federation issuer — acting without an
        Anthropic-provisioned account or service account.

        - `type: optional "federated_actor"`

          default: federated_actor

        - `provider: Aws or Azure or Gcp or Oidc`

          - `Aws object`

            Asserting party: the AWS account the organization is bound to.

            - `type: optional "aws"`

              default: aws

            - `account_id: string`

            - `signed_principal: string`

              The AWS-signed ARN of the IAM principal that requested the token.

          - `Azure object`

            Asserting party: the Azure subscription the organization is bound to.

            - `type: optional "azure"`

              default: azure

            - `subscription_id: string`

          - `Gcp object`

            Asserting party: the GCP project the organization is bound to.

            - `type: optional "gcp"`

              default: gcp

            - `project_number: string`

          - `Oidc object`

            Asserting party: a customer-registered OIDC federation issuer.

            - `type: optional "oidc"`

              default: oidc

            - `issuer: optional string or null`

              The federation issuer's URL. Null when the presented credential failed verification.

        - `ip_address: optional string or null`

        - `subject: optional string or null`

          The provider's verified identifier for the caller; its form depends on the provider.

        - `user_agent: optional string or null`

      - `AttestedDeviceActor object`

        An attested mobile device authenticated via Apple App Attest.

        - `type: optional "attested_device_actor"`

          default: attested_device_actor

        - `external_client_id: string`

        - `kid_hash: string`

        - `ip_address: optional string or null`

        - `user_agent: optional string or null`

    - `deleted_with_profile: boolean`

      True when this deletion happened as part of deleting the whole profile (profile_id names the deleted profile). At most one of deleted_with_profile / cascade_trigger_credential_id is set; both unset means a direct DeleteAgentProxyDestination call.

    - `destination_id: string`

      The destination that was deleted, e.g. "apd_01HX...".

    - `profile_id: string`

      The agent proxy profile the destination belonged to, e.g. "capp_01HX...".

    - `id: optional string`

      Unique identifier for the activity e.g. 'activity_abcd1234'

    - `cascade_trigger_credential_id: optional string or null`

      Set when this deletion was triggered by a cascading DeleteAgentProxyCredential (the destination's client_tls_credential was the deleted credential). Unset for a direct DeleteAgentProxyDestination call and for the profile-delete cascade (see deleted_with_profile).

    - `created_at: optional string`

      When this activity occurred.

      format: date-time

    - `organization_id: optional string or null`

      Organization ID this activity is associated with

    - `organization_uuid: optional string or null`

      Organization UUID where the activity occurred. Null when the activity is not tied to an organization (for example, login and logout events or calls to the Compliance API).

  - `CcrAgentProxyNetworkEventsListed object`

    A Claude Code network activity export was accessed for the given hour.

    - `type: optional "ccr_agent_proxy_network_events_listed"`

      default: ccr_agent_proxy_network_events_listed

    - `actor: APIActor or UserActor or UnauthenticatedUserActor or 9 more`

      - `APIActor object`

        - `type: optional "api_actor"`

          default: api_actor

        - `api_key_id: string`

        - `ip_address: string`

        - `user_agent: string`

      - `UserActor object`

        - `type: optional "user_actor"`

          default: user_actor

        - `email_address: string`

          format: email

        - `ip_address: string`

        - `user_agent: string`

        - `user_id: string`

      - `UnauthenticatedUserActor object`

        - `type: optional "unauthenticated_user_actor"`

          default: unauthenticated_user_actor

        - `ip_address: string`

        - `user_agent: string`

        - `unauthenticated_email_address: optional string or null`

          format: email

      - `AnthropicActor object`

        - `type: optional "anthropic_actor"`

          default: anthropic_actor

        - `email_address: optional string or null`

          format: email

      - `SystemActor object`

        Automated background processing performed by Anthropic systems, acting
        without a user or customer credential.

        - `type: optional "system_actor"`

          default: system_actor

        - `service: optional string or null`

          Name of the automated process that performed the action, when known.

      - `AgentActor object`

        An agent acting under its own identity rather than a user's.

        - `type: optional "agent_actor"`

          default: agent_actor

        - `agent_id: string`

          The agent's ID, such as "cagt_01HX...".

      - `AdminAPIKeyActor object`

        - `type: optional "admin_api_key_actor"`

          default: admin_api_key_actor

        - `admin_api_key_id: string`

        - `ip_address: string`

        - `user_agent: string`

      - `ServiceAccountActor object`

        - `type: optional "service_account_actor"`

          default: service_account_actor

        - `ip_address: string`

        - `service_account_id: string`

        - `user_agent: string`

      - `ScimDirectorySyncActor object`

        - `type: optional "scim_directory_sync_actor"`

          default: scim_directory_sync_actor

        - `directory_id: string`

        - `workos_event_id: string`

        - `idp_connection_type: optional string or null`

      - `FederatedIdentityActor object`

        A federated external workload authenticated via a verified OIDC token.

        Carries the verified issuer, subject, and audience claims from the
        presented JWT.

        - `type: optional "federated_identity_actor"`

          default: federated_identity_actor

        - `issuer: string`

        - `subject: string`

        - `audience: optional array of string`

        - `ip_address: optional string or null`

        - `user_agent: optional string or null`

      - `FederatedActor object`

        An external identity asserted by a trusted provider — a cloud-provider
        gateway or a customer-registered federation issuer — acting without an
        Anthropic-provisioned account or service account.

        - `type: optional "federated_actor"`

          default: federated_actor

        - `provider: Aws or Azure or Gcp or Oidc`

          - `Aws object`

            Asserting party: the AWS account the organization is bound to.

            - `type: optional "aws"`

              default: aws

            - `account_id: string`

            - `signed_principal: string`

              The AWS-signed ARN of the IAM principal that requested the token.

          - `Azure object`

            Asserting party: the Azure subscription the organization is bound to.

            - `type: optional "azure"`

              default: azure

            - `subscription_id: string`

          - `Gcp object`

            Asserting party: the GCP project the organization is bound to.

            - `type: optional "gcp"`

              default: gcp

            - `project_number: string`

          - `Oidc object`

            Asserting party: a customer-registered OIDC federation issuer.

            - `type: optional "oidc"`

              default: oidc

            - `issuer: optional string or null`

              The federation issuer's URL. Null when the presented credential failed verification.

        - `ip_address: optional string or null`

        - `subject: optional string or null`

          The provider's verified identifier for the caller; its form depends on the provider.

        - `user_agent: optional string or null`

      - `AttestedDeviceActor object`

        An attested mobile device authenticated via Apple App Attest.

        - `type: optional "attested_device_actor"`

          default: attested_device_actor

        - `external_client_id: string`

        - `kid_hash: string`

        - `ip_address: optional string or null`

        - `user_agent: optional string or null`

    - `failed: boolean`

      True when the export request did not complete successfully.

    - `id: optional string`

      Unique identifier for the activity e.g. 'activity_abcd1234'

    - `created_at: optional string`

      When this activity occurred.

      format: date-time

    - `hour: optional string or null`

      The UTC hour that was exported.

      format: date-time

    - `organization_id: optional string or null`

      Organization ID this activity is associated with

    - `organization_uuid: optional string or null`

      Organization UUID where the activity occurred. Null when the activity is not tied to an organization (for example, login and logout events or calls to the Compliance API).

  - `CcrAgentProxyProfileBound object`

    A Claude Code agent proxy profile was bound to a scope, applying its policy to Claude Code sessions in that scope.

    - `type: optional "ccr_agent_proxy_profile_bound"`

      default: ccr_agent_proxy_profile_bound

    - `actor: APIActor or UserActor or UnauthenticatedUserActor or 9 more`

      - `APIActor object`

        - `type: optional "api_actor"`

          default: api_actor

        - `api_key_id: string`

        - `ip_address: string`

        - `user_agent: string`

      - `UserActor object`

        - `type: optional "user_actor"`

          default: user_actor

        - `email_address: string`

          format: email

        - `ip_address: string`

        - `user_agent: string`

        - `user_id: string`

      - `UnauthenticatedUserActor object`

        - `type: optional "unauthenticated_user_actor"`

          default: unauthenticated_user_actor

        - `ip_address: string`

        - `user_agent: string`

        - `unauthenticated_email_address: optional string or null`

          format: email

      - `AnthropicActor object`

        - `type: optional "anthropic_actor"`

          default: anthropic_actor

        - `email_address: optional string or null`

          format: email

      - `SystemActor object`

        Automated background processing performed by Anthropic systems, acting
        without a user or customer credential.

        - `type: optional "system_actor"`

          default: system_actor

        - `service: optional string or null`

          Name of the automated process that performed the action, when known.

      - `AgentActor object`

        An agent acting under its own identity rather than a user's.

        - `type: optional "agent_actor"`

          default: agent_actor

        - `agent_id: string`

          The agent's ID, such as "cagt_01HX...".

      - `AdminAPIKeyActor object`

        - `type: optional "admin_api_key_actor"`

          default: admin_api_key_actor

        - `admin_api_key_id: string`

        - `ip_address: string`

        - `user_agent: string`

      - `ServiceAccountActor object`

        - `type: optional "service_account_actor"`

          default: service_account_actor

        - `ip_address: string`

        - `service_account_id: string`

        - `user_agent: string`

      - `ScimDirectorySyncActor object`

        - `type: optional "scim_directory_sync_actor"`

          default: scim_directory_sync_actor

        - `directory_id: string`

        - `workos_event_id: string`

        - `idp_connection_type: optional string or null`

      - `FederatedIdentityActor object`

        A federated external workload authenticated via a verified OIDC token.

        Carries the verified issuer, subject, and audience claims from the
        presented JWT.

        - `type: optional "federated_identity_actor"`

          default: federated_identity_actor

        - `issuer: string`

        - `subject: string`

        - `audience: optional array of string`

        - `ip_address: optional string or null`

        - `user_agent: optional string or null`

      - `FederatedActor object`

        An external identity asserted by a trusted provider — a cloud-provider
        gateway or a customer-registered federation issuer — acting without an
        Anthropic-provisioned account or service account.

        - `type: optional "federated_actor"`

          default: federated_actor

        - `provider: Aws or Azure or Gcp or Oidc`

          - `Aws object`

            Asserting party: the AWS account the organization is bound to.

            - `type: optional "aws"`

              default: aws

            - `account_id: string`

            - `signed_principal: string`

              The AWS-signed ARN of the IAM principal that requested the token.

          - `Azure object`

            Asserting party: the Azure subscription the organization is bound to.

            - `type: optional "azure"`

              default: azure

            - `subscription_id: string`

          - `Gcp object`

            Asserting party: the GCP project the organization is bound to.

            - `type: optional "gcp"`

              default: gcp

            - `project_number: string`

          - `Oidc object`

            Asserting party: a customer-registered OIDC federation issuer.

            - `type: optional "oidc"`

              default: oidc

            - `issuer: optional string or null`

              The federation issuer's URL. Null when the presented credential failed verification.

        - `ip_address: optional string or null`

        - `subject: optional string or null`

          The provider's verified identifier for the caller; its form depends on the provider.

        - `user_agent: optional string or null`

      - `AttestedDeviceActor object`

        An attested mobile device authenticated via Apple App Attest.

        - `type: optional "attested_device_actor"`

          default: attested_device_actor

        - `external_client_id: string`

        - `kid_hash: string`

        - `ip_address: optional string or null`

        - `user_agent: optional string or null`

    - `profile_id: string`

      The profile that was bound, e.g. "capp_01HX...".

    - `scope_id: string`

      The identifier of the scope the profile was bound to.

    - `scope_kind: string`

      The kind of scope the profile was bound to: "organization", "environment", "account", or "agent".

    - `id: optional string`

      Unique identifier for the activity e.g. 'activity_abcd1234'

    - `created_at: optional string`

      When this activity occurred.

      format: date-time

    - `organization_id: optional string or null`

      Organization ID this activity is associated with

    - `organization_uuid: optional string or null`

      Organization UUID where the activity occurred. Null when the activity is not tied to an organization (for example, login and logout events or calls to the Compliance API).

  - `CcrAgentProxyProfileCreated object`

    A Claude Code agent proxy profile was created. Agent proxy profiles are named, reusable bundles of access policy that administrators bind to parts of the organization.

    - `type: optional "ccr_agent_proxy_profile_created"`

      default: ccr_agent_proxy_profile_created

    - `actor: APIActor or UserActor or UnauthenticatedUserActor or 9 more`

      - `APIActor object`

        - `type: optional "api_actor"`

          default: api_actor

        - `api_key_id: string`

        - `ip_address: string`

        - `user_agent: string`

      - `UserActor object`

        - `type: optional "user_actor"`

          default: user_actor

        - `email_address: string`

          format: email

        - `ip_address: string`

        - `user_agent: string`

        - `user_id: string`

      - `UnauthenticatedUserActor object`

        - `type: optional "unauthenticated_user_actor"`

          default: unauthenticated_user_actor

        - `ip_address: string`

        - `user_agent: string`

        - `unauthenticated_email_address: optional string or null`

          format: email

      - `AnthropicActor object`

        - `type: optional "anthropic_actor"`

          default: anthropic_actor

        - `email_address: optional string or null`

          format: email

      - `SystemActor object`

        Automated background processing performed by Anthropic systems, acting
        without a user or customer credential.

        - `type: optional "system_actor"`

          default: system_actor

        - `service: optional string or null`

          Name of the automated process that performed the action, when known.

      - `AgentActor object`

        An agent acting under its own identity rather than a user's.

        - `type: optional "agent_actor"`

          default: agent_actor

        - `agent_id: string`

          The agent's ID, such as "cagt_01HX...".

      - `AdminAPIKeyActor object`

        - `type: optional "admin_api_key_actor"`

          default: admin_api_key_actor

        - `admin_api_key_id: string`

        - `ip_address: string`

        - `user_agent: string`

      - `ServiceAccountActor object`

        - `type: optional "service_account_actor"`

          default: service_account_actor

        - `ip_address: string`

        - `service_account_id: string`

        - `user_agent: string`

      - `ScimDirectorySyncActor object`

        - `type: optional "scim_directory_sync_actor"`

          default: scim_directory_sync_actor

        - `directory_id: string`

        - `workos_event_id: string`

        - `idp_connection_type: optional string or null`

      - `FederatedIdentityActor object`

        A federated external workload authenticated via a verified OIDC token.

        Carries the verified issuer, subject, and audience claims from the
        presented JWT.

        - `type: optional "federated_identity_actor"`

          default: federated_identity_actor

        - `issuer: string`

        - `subject: string`

        - `audience: optional array of string`

        - `ip_address: optional string or null`

        - `user_agent: optional string or null`

      - `FederatedActor object`

        An external identity asserted by a trusted provider — a cloud-provider
        gateway or a customer-registered federation issuer — acting without an
        Anthropic-provisioned account or service account.

        - `type: optional "federated_actor"`

          default: federated_actor

        - `provider: Aws or Azure or Gcp or Oidc`

          - `Aws object`

            Asserting party: the AWS account the organization is bound to.

            - `type: optional "aws"`

              default: aws

            - `account_id: string`

            - `signed_principal: string`

              The AWS-signed ARN of the IAM principal that requested the token.

          - `Azure object`

            Asserting party: the Azure subscription the organization is bound to.

            - `type: optional "azure"`

              default: azure

            - `subscription_id: string`

          - `Gcp object`

            Asserting party: the GCP project the organization is bound to.

            - `type: optional "gcp"`

              default: gcp

            - `project_number: string`

          - `Oidc object`

            Asserting party: a customer-registered OIDC federation issuer.

            - `type: optional "oidc"`

              default: oidc

            - `issuer: optional string or null`

              The federation issuer's URL. Null when the presented credential failed verification.

        - `ip_address: optional string or null`

        - `subject: optional string or null`

          The provider's verified identifier for the caller; its form depends on the provider.

        - `user_agent: optional string or null`

      - `AttestedDeviceActor object`

        An attested mobile device authenticated via Apple App Attest.

        - `type: optional "attested_device_actor"`

          default: attested_device_actor

        - `external_client_id: string`

        - `kid_hash: string`

        - `ip_address: optional string or null`

        - `user_agent: optional string or null`

    - `display_name: string`

      The profile's display name at creation time.

    - `profile_id: string`

      The profile that was created, e.g. "capp_01HX...".

    - `slug: string`

      The profile's URL-safe identifier, unique within the organization.

    - `id: optional string`

      Unique identifier for the activity e.g. 'activity_abcd1234'

    - `created_at: optional string`

      When this activity occurred.

      format: date-time

    - `github_access: optional array of object`

      The GitHub repository access the profile grants, one entry per GitHub App installation. Empty when the profile grants no GitHub access.

      - `access_mode: string`

        How repository access is granted: "none" (no access), "list" (exactly the repositories in repos, plus those in read_only_repo_ids for reading only), or "all" — a legacy value for policies created before per-repository grants were required; it can no longer be assigned.

      - `github_installation_id: number`

        The GitHub App installation the access applies to.

      - `repo_count: number`

        The total number of repositories the profile can read and write to, including any omitted from repos.

      - `repos_truncated: boolean`

        Whether repos was capped and omits some of the granted repositories.

      - `ghe_configuration_id: optional number or null`

        The GitHub host configuration this installation belongs to. Distinguishes installations with the same numeric installation ID across github.com and GitHub Enterprise Server hosts. Absent for github.com installations.

      - `read_only_repo_count: optional number or null`

        The total number of repositories the profile can read but not write to. Not included when there are none.

      - `read_only_repo_ids: optional array of number`

        The numeric GitHub repository IDs the profile can read but not write to. They are not in repos, repo_ids or repo_count. At most 100 IDs are included; read_only_repo_count is the full number.

      - `repo_ids: optional array of number`

        The numeric GitHub repository IDs the profile can read and write to, in the same order as repos (and subject to the same 100-entry cap). These IDs are the authoritative identity of the granted repositories — access is enforced against them, not against the display names in repos.

      - `repos: optional array of string`

        Repository names (owner/name) the profile can read and write to, populated when access_mode is "list". Names are display-only labels resolved when the event was recorded and may lag a repository rename; the entries in repo_ids are the authoritative identity of the granted repositories. A repository whose name is unavailable is listed as its numeric GitHub repository ID instead. At most 100 entries are included; repos_truncated indicates when the granted set is larger.

    - `organization_id: optional string or null`

      Organization ID this activity is associated with

    - `organization_uuid: optional string or null`

      Organization UUID where the activity occurred. Null when the activity is not tied to an organization (for example, login and logout events or calls to the Compliance API).

  - `CcrAgentProxyProfileDeleted object`

    A Claude Code agent proxy profile was deleted, removing its policy from everything it was bound to.

    - `type: optional "ccr_agent_proxy_profile_deleted"`

      default: ccr_agent_proxy_profile_deleted

    - `actor: APIActor or UserActor or UnauthenticatedUserActor or 9 more`

      - `APIActor object`

        - `type: optional "api_actor"`

          default: api_actor

        - `api_key_id: string`

        - `ip_address: string`

        - `user_agent: string`

      - `UserActor object`

        - `type: optional "user_actor"`

          default: user_actor

        - `email_address: string`

          format: email

        - `ip_address: string`

        - `user_agent: string`

        - `user_id: string`

      - `UnauthenticatedUserActor object`

        - `type: optional "unauthenticated_user_actor"`

          default: unauthenticated_user_actor

        - `ip_address: string`

        - `user_agent: string`

        - `unauthenticated_email_address: optional string or null`

          format: email

      - `AnthropicActor object`

        - `type: optional "anthropic_actor"`

          default: anthropic_actor

        - `email_address: optional string or null`

          format: email

      - `SystemActor object`

        Automated background processing performed by Anthropic systems, acting
        without a user or customer credential.

        - `type: optional "system_actor"`

          default: system_actor

        - `service: optional string or null`

          Name of the automated process that performed the action, when known.

      - `AgentActor object`

        An agent acting under its own identity rather than a user's.

        - `type: optional "agent_actor"`

          default: agent_actor

        - `agent_id: string`

          The agent's ID, such as "cagt_01HX...".

      - `AdminAPIKeyActor object`

        - `type: optional "admin_api_key_actor"`

          default: admin_api_key_actor

        - `admin_api_key_id: string`

        - `ip_address: string`

        - `user_agent: string`

      - `ServiceAccountActor object`

        - `type: optional "service_account_actor"`

          default: service_account_actor

        - `ip_address: string`

        - `service_account_id: string`

        - `user_agent: string`

      - `ScimDirectorySyncActor object`

        - `type: optional "scim_directory_sync_actor"`

          default: scim_directory_sync_actor

        - `directory_id: string`

        - `workos_event_id: string`

        - `idp_connection_type: optional string or null`

      - `FederatedIdentityActor object`

        A federated external workload authenticated via a verified OIDC token.

        Carries the verified issuer, subject, and audience claims from the
        presented JWT.

        - `type: optional "federated_identity_actor"`

          default: federated_identity_actor

        - `issuer: string`

        - `subject: string`

        - `audience: optional array of string`

        - `ip_address: optional string or null`

        - `user_agent: optional string or null`

      - `FederatedActor object`

        An external identity asserted by a trusted provider — a cloud-provider
        gateway or a customer-registered federation issuer — acting without an
        Anthropic-provisioned account or service account.

        - `type: optional "federated_actor"`

          default: federated_actor

        - `provider: Aws or Azure or Gcp or Oidc`

          - `Aws object`

            Asserting party: the AWS account the organization is bound to.

            - `type: optional "aws"`

              default: aws

            - `account_id: string`

            - `signed_principal: string`

              The AWS-signed ARN of the IAM principal that requested the token.

          - `Azure object`

            Asserting party: the Azure subscription the organization is bound to.

            - `type: optional "azure"`

              default: azure

            - `subscription_id: string`

          - `Gcp object`

            Asserting party: the GCP project the organization is bound to.

            - `type: optional "gcp"`

              default: gcp

            - `project_number: string`

          - `Oidc object`

            Asserting party: a customer-registered OIDC federation issuer.

            - `type: optional "oidc"`

              default: oidc

            - `issuer: optional string or null`

              The federation issuer's URL. Null when the presented credential failed verification.

        - `ip_address: optional string or null`

        - `subject: optional string or null`

          The provider's verified identifier for the caller; its form depends on the provider.

        - `user_agent: optional string or null`

      - `AttestedDeviceActor object`

        An attested mobile device authenticated via Apple App Attest.

        - `type: optional "attested_device_actor"`

          default: attested_device_actor

        - `external_client_id: string`

        - `kid_hash: string`

        - `ip_address: optional string or null`

        - `user_agent: optional string or null`

    - `deleted_credential_count: number`

      Number of credentials deleted together with the profile — deleting a profile also deletes the credentials attached to it. Each deleted credential additionally emits its own ccr_agent_proxy_credential_deleted activity, at most 100 per profile deletion. Best-effort: when deleted_credentials_unknown is true the count could not be determined and 0 here does not mean the profile had no credentials.

    - `deleted_credentials_unknown: boolean`

      Whether the number of credentials deleted with the profile could not be determined. When true, deleted_credential_count is 0 and no per-credential deletion activities were emitted, even though the deletion may have destroyed credentials.

    - `deleted_destination_count: number`

      Number of destinations deleted together with the profile. Each deleted destination additionally emits its own ccr_agent_proxy_destination_deleted activity with deleted_with_profile set, at most 100 per profile deletion. Best-effort: when deleted_destinations_unknown is true the count could not be determined and 0 here does not mean the profile had no destinations.

    - `deleted_destinations_unknown: boolean`

      Whether the number of destinations deleted with the profile could not be determined. Same semantics as deleted_credentials_unknown.

    - `deleted_rule_count: number`

      Number of rules deleted together with the profile. Each deleted rule additionally emits its own ccr_agent_proxy_rule_deleted activity with deleted_with_profile set, at most 100 per profile deletion. Best-effort: when deleted_rules_unknown is true the count could not be determined and 0 here does not mean the profile had no rules.

    - `deleted_rules_unknown: boolean`

      Whether the number of rules deleted with the profile could not be determined. Same semantics as deleted_credentials_unknown.

    - `profile_id: string`

      The profile that was deleted, e.g. "capp_01HX...".

    - `id: optional string`

      Unique identifier for the activity e.g. 'activity_abcd1234'

    - `created_at: optional string`

      When this activity occurred.

      format: date-time

    - `organization_id: optional string or null`

      Organization ID this activity is associated with

    - `organization_uuid: optional string or null`

      Organization UUID where the activity occurred. Null when the activity is not tied to an organization (for example, login and logout events or calls to the Compliance API).

  - `CcrAgentProxyProfileUnbound object`

    A Claude Code agent proxy profile was unbound from a scope, removing its policy from Claude Code sessions in that scope.

    - `type: optional "ccr_agent_proxy_profile_unbound"`

      default: ccr_agent_proxy_profile_unbound

    - `actor: APIActor or UserActor or UnauthenticatedUserActor or 9 more`

      - `APIActor object`

        - `type: optional "api_actor"`

          default: api_actor

        - `api_key_id: string`

        - `ip_address: string`

        - `user_agent: string`

      - `UserActor object`

        - `type: optional "user_actor"`

          default: user_actor

        - `email_address: string`

          format: email

        - `ip_address: string`

        - `user_agent: string`

        - `user_id: string`

      - `UnauthenticatedUserActor object`

        - `type: optional "unauthenticated_user_actor"`

          default: unauthenticated_user_actor

        - `ip_address: string`

        - `user_agent: string`

        - `unauthenticated_email_address: optional string or null`

          format: email

      - `AnthropicActor object`

        - `type: optional "anthropic_actor"`

          default: anthropic_actor

        - `email_address: optional string or null`

          format: email

      - `SystemActor object`

        Automated background processing performed by Anthropic systems, acting
        without a user or customer credential.

        - `type: optional "system_actor"`

          default: system_actor

        - `service: optional string or null`

          Name of the automated process that performed the action, when known.

      - `AgentActor object`

        An agent acting under its own identity rather than a user's.

        - `type: optional "agent_actor"`

          default: agent_actor

        - `agent_id: string`

          The agent's ID, such as "cagt_01HX...".

      - `AdminAPIKeyActor object`

        - `type: optional "admin_api_key_actor"`

          default: admin_api_key_actor

        - `admin_api_key_id: string`

        - `ip_address: string`

        - `user_agent: string`

      - `ServiceAccountActor object`

        - `type: optional "service_account_actor"`

          default: service_account_actor

        - `ip_address: string`

        - `service_account_id: string`

        - `user_agent: string`

      - `ScimDirectorySyncActor object`

        - `type: optional "scim_directory_sync_actor"`

          default: scim_directory_sync_actor

        - `directory_id: string`

        - `workos_event_id: string`

        - `idp_connection_type: optional string or null`

      - `FederatedIdentityActor object`

        A federated external workload authenticated via a verified OIDC token.

        Carries the verified issuer, subject, and audience claims from the
        presented JWT.

        - `type: optional "federated_identity_actor"`

          default: federated_identity_actor

        - `issuer: string`

        - `subject: string`

        - `audience: optional array of string`

        - `ip_address: optional string or null`

        - `user_agent: optional string or null`

      - `FederatedActor object`

        An external identity asserted by a trusted provider — a cloud-provider
        gateway or a customer-registered federation issuer — acting without an
        Anthropic-provisioned account or service account.

        - `type: optional "federated_actor"`

          default: federated_actor

        - `provider: Aws or Azure or Gcp or Oidc`

          - `Aws object`

            Asserting party: the AWS account the organization is bound to.

            - `type: optional "aws"`

              default: aws

            - `account_id: string`

            - `signed_principal: string`

              The AWS-signed ARN of the IAM principal that requested the token.

          - `Azure object`

            Asserting party: the Azure subscription the organization is bound to.

            - `type: optional "azure"`

              default: azure

            - `subscription_id: string`

          - `Gcp object`

            Asserting party: the GCP project the organization is bound to.

            - `type: optional "gcp"`

              default: gcp

            - `project_number: string`

          - `Oidc object`

            Asserting party: a customer-registered OIDC federation issuer.

            - `type: optional "oidc"`

              default: oidc

            - `issuer: optional string or null`

              The federation issuer's URL. Null when the presented credential failed verification.

        - `ip_address: optional string or null`

        - `subject: optional string or null`

          The provider's verified identifier for the caller; its form depends on the provider.

        - `user_agent: optional string or null`

      - `AttestedDeviceActor object`

        An attested mobile device authenticated via Apple App Attest.

        - `type: optional "attested_device_actor"`

          default: attested_device_actor

        - `external_client_id: string`

        - `kid_hash: string`

        - `ip_address: optional string or null`

        - `user_agent: optional string or null`

    - `profile_id: string`

      The profile that was unbound, e.g. "capp_01HX...".

    - `scope_id: string`

      The identifier of the scope the profile was unbound from.

    - `scope_kind: string`

      The kind of scope the profile was unbound from: "organization", "environment", "account", or "agent".

    - `id: optional string`

      Unique identifier for the activity e.g. 'activity_abcd1234'

    - `created_at: optional string`

      When this activity occurred.

      format: date-time

    - `organization_id: optional string or null`

      Organization ID this activity is associated with

    - `organization_uuid: optional string or null`

      Organization UUID where the activity occurred. Null when the activity is not tied to an organization (for example, login and logout events or calls to the Compliance API).

  - `CcrAgentProxyProfileUpdated object`

    A Claude Code agent proxy profile's configuration was updated.

    - `type: optional "ccr_agent_proxy_profile_updated"`

      default: ccr_agent_proxy_profile_updated

    - `actor: APIActor or UserActor or UnauthenticatedUserActor or 9 more`

      - `APIActor object`

        - `type: optional "api_actor"`

          default: api_actor

        - `api_key_id: string`

        - `ip_address: string`

        - `user_agent: string`

      - `UserActor object`

        - `type: optional "user_actor"`

          default: user_actor

        - `email_address: string`

          format: email

        - `ip_address: string`

        - `user_agent: string`

        - `user_id: string`

      - `UnauthenticatedUserActor object`

        - `type: optional "unauthenticated_user_actor"`

          default: unauthenticated_user_actor

        - `ip_address: string`

        - `user_agent: string`

        - `unauthenticated_email_address: optional string or null`

          format: email

      - `AnthropicActor object`

        - `type: optional "anthropic_actor"`

          default: anthropic_actor

        - `email_address: optional string or null`

          format: email

      - `SystemActor object`

        Automated background processing performed by Anthropic systems, acting
        without a user or customer credential.

        - `type: optional "system_actor"`

          default: system_actor

        - `service: optional string or null`

          Name of the automated process that performed the action, when known.

      - `AgentActor object`

        An agent acting under its own identity rather than a user's.

        - `type: optional "agent_actor"`

          default: agent_actor

        - `agent_id: string`

          The agent's ID, such as "cagt_01HX...".

      - `AdminAPIKeyActor object`

        - `type: optional "admin_api_key_actor"`

          default: admin_api_key_actor

        - `admin_api_key_id: string`

        - `ip_address: string`

        - `user_agent: string`

      - `ServiceAccountActor object`

        - `type: optional "service_account_actor"`

          default: service_account_actor

        - `ip_address: string`

        - `service_account_id: string`

        - `user_agent: string`

      - `ScimDirectorySyncActor object`

        - `type: optional "scim_directory_sync_actor"`

          default: scim_directory_sync_actor

        - `directory_id: string`

        - `workos_event_id: string`

        - `idp_connection_type: optional string or null`

      - `FederatedIdentityActor object`

        A federated external workload authenticated via a verified OIDC token.

        Carries the verified issuer, subject, and audience claims from the
        presented JWT.

        - `type: optional "federated_identity_actor"`

          default: federated_identity_actor

        - `issuer: string`

        - `subject: string`

        - `audience: optional array of string`

        - `ip_address: optional string or null`

        - `user_agent: optional string or null`

      - `FederatedActor object`

        An external identity asserted by a trusted provider — a cloud-provider
        gateway or a customer-registered federation issuer — acting without an
        Anthropic-provisioned account or service account.

        - `type: optional "federated_actor"`

          default: federated_actor

        - `provider: Aws or Azure or Gcp or Oidc`

          - `Aws object`

            Asserting party: the AWS account the organization is bound to.

            - `type: optional "aws"`

              default: aws

            - `account_id: string`

            - `signed_principal: string`

              The AWS-signed ARN of the IAM principal that requested the token.

          - `Azure object`

            Asserting party: the Azure subscription the organization is bound to.

            - `type: optional "azure"`

              default: azure

            - `subscription_id: string`

          - `Gcp object`

            Asserting party: the GCP project the organization is bound to.

            - `type: optional "gcp"`

              default: gcp

            - `project_number: string`

          - `Oidc object`

            Asserting party: a customer-registered OIDC federation issuer.

            - `type: optional "oidc"`

              default: oidc

            - `issuer: optional string or null`

              The federation issuer's URL. Null when the presented credential failed verification.

        - `ip_address: optional string or null`

        - `subject: optional string or null`

          The provider's verified identifier for the caller; its form depends on the provider.

        - `user_agent: optional string or null`

      - `AttestedDeviceActor object`

        An attested mobile device authenticated via Apple App Attest.

        - `type: optional "attested_device_actor"`

          default: attested_device_actor

        - `external_client_id: string`

        - `kid_hash: string`

        - `ip_address: optional string or null`

        - `user_agent: optional string or null`

    - `profile_id: string`

      The profile that was updated, e.g. "capp_01HX...".

    - `id: optional string`

      Unique identifier for the activity e.g. 'activity_abcd1234'

    - `created_at: optional string`

      When this activity occurred.

      format: date-time

    - `github_access_changes: optional array of object`

      How the profile's GitHub repository access changed, one entry per GitHub App installation whose access changed. Empty when the update did not change GitHub access.

      - `access_mode: string`

        How repository access is granted after the change: "none" (no access), "list" (access is restricted to an explicit repository list — repos_added/repos_removed carry this change's delta and repo_count the post-change total), or "all" — a legacy value for policies created before per-repository grants were required; it can no longer be assigned.

      - `github_installation_id: number`

        The GitHub App installation the change applies to.

      - `repo_count: number`

        The total number of repositories the profile can read and write to after the change.

      - `repos_truncated: boolean`

        Whether repos_added or repos_removed was capped and omits some of the changed repositories.

      - `ghe_configuration_id: optional number or null`

        The GitHub host configuration this installation belongs to. Distinguishes installations with the same numeric installation ID across github.com and GitHub Enterprise Server hosts. Absent for github.com installations.

      - `previous_access_mode: optional string or null`

        How repository access was granted before the change. Present only when the access mode changed.

      - `read_only_repo_count: optional number or null`

        The total number of repositories the profile can read but not write to after the change. Not included when there were none before or after the change, or when the number is not known.

      - `read_only_repo_ids_added: optional array of number`

        The numeric GitHub repository IDs that became read-only: the profile can now read them but not write to them. A repository it could write to before is also in repo_ids_removed, unless the access mode was "all". At most 100 IDs are included; read_only_repo_ids_truncated indicates when more changed.

      - `read_only_repo_ids_removed: optional array of number`

        The numeric GitHub repository IDs that are no longer read-only: the profile can now write to them, or can no longer read them. At most 100 IDs are included. Empty when read_only_repo_count is not included.

      - `read_only_repo_ids_truncated: optional boolean or null`

        Whether read_only_repo_ids_added or read_only_repo_ids_removed was capped and omits some of the changed repositories. Not included when read_only_repo_count is not.

      - `repo_ids_added: optional array of number`

        The numeric GitHub repository IDs of the added repositories, in the same order as repos_added (and subject to the same 100-entry cap). These IDs are the authoritative identity of the added repositories — access is enforced against them, not against the display names in repos_added.

      - `repo_ids_removed: optional array of number`

        The numeric GitHub repository IDs of the removed repositories, in the same order as repos_removed (and subject to the same 100-entry cap). These IDs are the authoritative identity of the removed repositories.

      - `repos_added: optional array of string`

        Repository names (owner/name) the profile can now read and write to. Names are display-only labels resolved when the event was recorded and may lag a repository rename; the entries in repo_ids_added are the authoritative identity of the added repositories. A repository whose name is unavailable is listed as its numeric GitHub repository ID instead. At most 100 entries are included; repos_truncated indicates when more were added. Empty when the change involves "all" access, which grants every repository regardless of any explicit list.

      - `repos_removed: optional array of string`

        Repository names (owner/name) the profile can no longer write to. Same rendering, cap, and "all" handling as repos_added; repo_ids_removed carries the authoritative identity of the removed repositories.

    - `organization_id: optional string or null`

      Organization ID this activity is associated with

    - `organization_uuid: optional string or null`

      Organization UUID where the activity occurred. Null when the activity is not tied to an organization (for example, login and logout events or calls to the Compliance API).

    - `plugin_ids_added: optional array of string`

      The plugins the update added to the profile, e.g. "plugin_01HX...", in sorted order. At most 100 entries are included; plugin_ids_incomplete indicates when the list may be incomplete. Empty when the update added no plugin. May also be empty for an organization that uses customer-managed encryption keys, or if that is not known.

    - `plugin_ids_incomplete: optional boolean or null`

      Whether plugin_ids_added or plugin_ids_removed may omit some of the changed plugins: a list was capped, a changed entry was not a plugin identifier, plugins were added automatically when a credential was connected, what changed could not be determined, or both lists were left empty because the organization uses customer-managed encryption keys or that is not known. False when the update did not set the profile's plugins. Events recorded before these fields existed do not include it.

    - `plugin_ids_removed: optional array of string`

      The plugins the update removed from the profile. Same order, cap, and empty cases as plugin_ids_added.

    - `updated_fields: optional array of string`

      Names of the configuration fields included in the update, e.g. "display_name", "github_installation_permissions".

  - `CcrAgentProxyProvisioningCredentialRejected object`

    An organization owner rejected a credential that a teammate submitted via an agent proxy provisioning link: the credential and its disabled rule were deleted and the link was revoked. The actor is the owner; the submitter is recorded for attribution.

    - `type: optional "ccr_agent_proxy_provisioning_credential_rejected"`

      default: ccr_agent_proxy_provisioning_credential_rejected

    - `actor: APIActor or UserActor or UnauthenticatedUserActor or 9 more`

      - `APIActor object`

        - `type: optional "api_actor"`

          default: api_actor

        - `api_key_id: string`

        - `ip_address: string`

        - `user_agent: string`

      - `UserActor object`

        - `type: optional "user_actor"`

          default: user_actor

        - `email_address: string`

          format: email

        - `ip_address: string`

        - `user_agent: string`

        - `user_id: string`

      - `UnauthenticatedUserActor object`

        - `type: optional "unauthenticated_user_actor"`

          default: unauthenticated_user_actor

        - `ip_address: string`

        - `user_agent: string`

        - `unauthenticated_email_address: optional string or null`

          format: email

      - `AnthropicActor object`

        - `type: optional "anthropic_actor"`

          default: anthropic_actor

        - `email_address: optional string or null`

          format: email

      - `SystemActor object`

        Automated background processing performed by Anthropic systems, acting
        without a user or customer credential.

        - `type: optional "system_actor"`

          default: system_actor

        - `service: optional string or null`

          Name of the automated process that performed the action, when known.

      - `AgentActor object`

        An agent acting under its own identity rather than a user's.

        - `type: optional "agent_actor"`

          default: agent_actor

        - `agent_id: string`

          The agent's ID, such as "cagt_01HX...".

      - `AdminAPIKeyActor object`

        - `type: optional "admin_api_key_actor"`

          default: admin_api_key_actor

        - `admin_api_key_id: string`

        - `ip_address: string`

        - `user_agent: string`

      - `ServiceAccountActor object`

        - `type: optional "service_account_actor"`

          default: service_account_actor

        - `ip_address: string`

        - `service_account_id: string`

        - `user_agent: string`

      - `ScimDirectorySyncActor object`

        - `type: optional "scim_directory_sync_actor"`

          default: scim_directory_sync_actor

        - `directory_id: string`

        - `workos_event_id: string`

        - `idp_connection_type: optional string or null`

      - `FederatedIdentityActor object`

        A federated external workload authenticated via a verified OIDC token.

        Carries the verified issuer, subject, and audience claims from the
        presented JWT.

        - `type: optional "federated_identity_actor"`

          default: federated_identity_actor

        - `issuer: string`

        - `subject: string`

        - `audience: optional array of string`

        - `ip_address: optional string or null`

        - `user_agent: optional string or null`

      - `FederatedActor object`

        An external identity asserted by a trusted provider — a cloud-provider
        gateway or a customer-registered federation issuer — acting without an
        Anthropic-provisioned account or service account.

        - `type: optional "federated_actor"`

          default: federated_actor

        - `provider: Aws or Azure or Gcp or Oidc`

          - `Aws object`

            Asserting party: the AWS account the organization is bound to.

            - `type: optional "aws"`

              default: aws

            - `account_id: string`

            - `signed_principal: string`

              The AWS-signed ARN of the IAM principal that requested the token.

          - `Azure object`

            Asserting party: the Azure subscription the organization is bound to.

            - `type: optional "azure"`

              default: azure

            - `subscription_id: string`

          - `Gcp object`

            Asserting party: the GCP project the organization is bound to.

            - `type: optional "gcp"`

              default: gcp

            - `project_number: string`

          - `Oidc object`

            Asserting party: a customer-registered OIDC federation issuer.

            - `type: optional "oidc"`

              default: oidc

            - `issuer: optional string or null`

              The federation issuer's URL. Null when the presented credential failed verification.

        - `ip_address: optional string or null`

        - `subject: optional string or null`

          The provider's verified identifier for the caller; its form depends on the provider.

        - `user_agent: optional string or null`

      - `AttestedDeviceActor object`

        An attested mobile device authenticated via Apple App Attest.

        - `type: optional "attested_device_actor"`

          default: attested_device_actor

        - `external_client_id: string`

        - `kid_hash: string`

        - `ip_address: optional string or null`

        - `user_agent: optional string or null`

    - `credential_id: string`

      The credential the member submitted, e.g. "apc_01HX...".

    - `link_id: string`

      The provisioning link's identifier.

    - `profile_id: string`

      The agent proxy profile the credential lived in, e.g. "capp_01HX...".

    - `rule_id: string`

      The disabled rule that was deleted alongside the credential, e.g. "apr_01HX...".

    - `submitted_by_user_id: string`

      The tagged account ID of the user who originally submitted the credential, e.g. "user_01HX...".

    - `id: optional string`

      Unique identifier for the activity e.g. 'activity_abcd1234'

    - `created_at: optional string`

      When this activity occurred.

      format: date-time

    - `organization_id: optional string or null`

      Organization ID this activity is associated with

    - `organization_uuid: optional string or null`

      Organization UUID where the activity occurred. Null when the activity is not tied to an organization (for example, login and logout events or calls to the Compliance API).

  - `CcrAgentProxyProvisioningLinkEnabled object`

    An organization owner enabled a credential that a teammate submitted via an agent proxy provisioning link: the disabled rule created at submission was switched to enforce, so the credential now takes traffic. The actor is the owner; the submitter is the actor on the prior ccr_agent_proxy_provisioning_link_submitted event.

    - `type: optional "ccr_agent_proxy_provisioning_link_enabled"`

      default: ccr_agent_proxy_provisioning_link_enabled

    - `actor: APIActor or UserActor or UnauthenticatedUserActor or 9 more`

      - `APIActor object`

        - `type: optional "api_actor"`

          default: api_actor

        - `api_key_id: string`

        - `ip_address: string`

        - `user_agent: string`

      - `UserActor object`

        - `type: optional "user_actor"`

          default: user_actor

        - `email_address: string`

          format: email

        - `ip_address: string`

        - `user_agent: string`

        - `user_id: string`

      - `UnauthenticatedUserActor object`

        - `type: optional "unauthenticated_user_actor"`

          default: unauthenticated_user_actor

        - `ip_address: string`

        - `user_agent: string`

        - `unauthenticated_email_address: optional string or null`

          format: email

      - `AnthropicActor object`

        - `type: optional "anthropic_actor"`

          default: anthropic_actor

        - `email_address: optional string or null`

          format: email

      - `SystemActor object`

        Automated background processing performed by Anthropic systems, acting
        without a user or customer credential.

        - `type: optional "system_actor"`

          default: system_actor

        - `service: optional string or null`

          Name of the automated process that performed the action, when known.

      - `AgentActor object`

        An agent acting under its own identity rather than a user's.

        - `type: optional "agent_actor"`

          default: agent_actor

        - `agent_id: string`

          The agent's ID, such as "cagt_01HX...".

      - `AdminAPIKeyActor object`

        - `type: optional "admin_api_key_actor"`

          default: admin_api_key_actor

        - `admin_api_key_id: string`

        - `ip_address: string`

        - `user_agent: string`

      - `ServiceAccountActor object`

        - `type: optional "service_account_actor"`

          default: service_account_actor

        - `ip_address: string`

        - `service_account_id: string`

        - `user_agent: string`

      - `ScimDirectorySyncActor object`

        - `type: optional "scim_directory_sync_actor"`

          default: scim_directory_sync_actor

        - `directory_id: string`

        - `workos_event_id: string`

        - `idp_connection_type: optional string or null`

      - `FederatedIdentityActor object`

        A federated external workload authenticated via a verified OIDC token.

        Carries the verified issuer, subject, and audience claims from the
        presented JWT.

        - `type: optional "federated_identity_actor"`

          default: federated_identity_actor

        - `issuer: string`

        - `subject: string`

        - `audience: optional array of string`

        - `ip_address: optional string or null`

        - `user_agent: optional string or null`

      - `FederatedActor object`

        An external identity asserted by a trusted provider — a cloud-provider
        gateway or a customer-registered federation issuer — acting without an
        Anthropic-provisioned account or service account.

        - `type: optional "federated_actor"`

          default: federated_actor

        - `provider: Aws or Azure or Gcp or Oidc`

          - `Aws object`

            Asserting party: the AWS account the organization is bound to.

            - `type: optional "aws"`

              default: aws

            - `account_id: string`

            - `signed_principal: string`

              The AWS-signed ARN of the IAM principal that requested the token.

          - `Azure object`

            Asserting party: the Azure subscription the organization is bound to.

            - `type: optional "azure"`

              default: azure

            - `subscription_id: string`

          - `Gcp object`

            Asserting party: the GCP project the organization is bound to.

            - `type: optional "gcp"`

              default: gcp

            - `project_number: string`

          - `Oidc object`

            Asserting party: a customer-registered OIDC federation issuer.

            - `type: optional "oidc"`

              default: oidc

            - `issuer: optional string or null`

              The federation issuer's URL. Null when the presented credential failed verification.

        - `ip_address: optional string or null`

        - `subject: optional string or null`

          The provider's verified identifier for the caller; its form depends on the provider.

        - `user_agent: optional string or null`

      - `AttestedDeviceActor object`

        An attested mobile device authenticated via Apple App Attest.

        - `type: optional "attested_device_actor"`

          default: attested_device_actor

        - `external_client_id: string`

        - `kid_hash: string`

        - `ip_address: optional string or null`

        - `user_agent: optional string or null`

    - `credential_id: string`

      The credential the member submitted, e.g. "apc_01HX...".

    - `link_id: string`

      The provisioning link's identifier.

    - `profile_id: string`

      The agent proxy profile the credential lives in, e.g. "capp_01HX...".

    - `rule_id: string`

      The rule that was flipped to enforce, e.g. "apr_01HX...".

    - `id: optional string`

      Unique identifier for the activity e.g. 'activity_abcd1234'

    - `created_at: optional string`

      When this activity occurred.

      format: date-time

    - `organization_id: optional string or null`

      Organization ID this activity is associated with

    - `organization_uuid: optional string or null`

      Organization UUID where the activity occurred. Null when the activity is not tied to an organization (for example, login and logout events or calls to the Compliance API).

  - `CcrAgentProxyProvisioningLinkGenerated object`

    An organization owner generated a one-time agent proxy credential provisioning link so a teammate can submit a credential into the target agent proxy profile without holding the owner role.

    - `type: optional "ccr_agent_proxy_provisioning_link_generated"`

      default: ccr_agent_proxy_provisioning_link_generated

    - `actor: APIActor or UserActor or UnauthenticatedUserActor or 9 more`

      - `APIActor object`

        - `type: optional "api_actor"`

          default: api_actor

        - `api_key_id: string`

        - `ip_address: string`

        - `user_agent: string`

      - `UserActor object`

        - `type: optional "user_actor"`

          default: user_actor

        - `email_address: string`

          format: email

        - `ip_address: string`

        - `user_agent: string`

        - `user_id: string`

      - `UnauthenticatedUserActor object`

        - `type: optional "unauthenticated_user_actor"`

          default: unauthenticated_user_actor

        - `ip_address: string`

        - `user_agent: string`

        - `unauthenticated_email_address: optional string or null`

          format: email

      - `AnthropicActor object`

        - `type: optional "anthropic_actor"`

          default: anthropic_actor

        - `email_address: optional string or null`

          format: email

      - `SystemActor object`

        Automated background processing performed by Anthropic systems, acting
        without a user or customer credential.

        - `type: optional "system_actor"`

          default: system_actor

        - `service: optional string or null`

          Name of the automated process that performed the action, when known.

      - `AgentActor object`

        An agent acting under its own identity rather than a user's.

        - `type: optional "agent_actor"`

          default: agent_actor

        - `agent_id: string`

          The agent's ID, such as "cagt_01HX...".

      - `AdminAPIKeyActor object`

        - `type: optional "admin_api_key_actor"`

          default: admin_api_key_actor

        - `admin_api_key_id: string`

        - `ip_address: string`

        - `user_agent: string`

      - `ServiceAccountActor object`

        - `type: optional "service_account_actor"`

          default: service_account_actor

        - `ip_address: string`

        - `service_account_id: string`

        - `user_agent: string`

      - `ScimDirectorySyncActor object`

        - `type: optional "scim_directory_sync_actor"`

          default: scim_directory_sync_actor

        - `directory_id: string`

        - `workos_event_id: string`

        - `idp_connection_type: optional string or null`

      - `FederatedIdentityActor object`

        A federated external workload authenticated via a verified OIDC token.

        Carries the verified issuer, subject, and audience claims from the
        presented JWT.

        - `type: optional "federated_identity_actor"`

          default: federated_identity_actor

        - `issuer: string`

        - `subject: string`

        - `audience: optional array of string`

        - `ip_address: optional string or null`

        - `user_agent: optional string or null`

      - `FederatedActor object`

        An external identity asserted by a trusted provider — a cloud-provider
        gateway or a customer-registered federation issuer — acting without an
        Anthropic-provisioned account or service account.

        - `type: optional "federated_actor"`

          default: federated_actor

        - `provider: Aws or Azure or Gcp or Oidc`

          - `Aws object`

            Asserting party: the AWS account the organization is bound to.

            - `type: optional "aws"`

              default: aws

            - `account_id: string`

            - `signed_principal: string`

              The AWS-signed ARN of the IAM principal that requested the token.

          - `Azure object`

            Asserting party: the Azure subscription the organization is bound to.

            - `type: optional "azure"`

              default: azure

            - `subscription_id: string`

          - `Gcp object`

            Asserting party: the GCP project the organization is bound to.

            - `type: optional "gcp"`

              default: gcp

            - `project_number: string`

          - `Oidc object`

            Asserting party: a customer-registered OIDC federation issuer.

            - `type: optional "oidc"`

              default: oidc

            - `issuer: optional string or null`

              The federation issuer's URL. Null when the presented credential failed verification.

        - `ip_address: optional string or null`

        - `subject: optional string or null`

          The provider's verified identifier for the caller; its form depends on the provider.

        - `user_agent: optional string or null`

      - `AttestedDeviceActor object`

        An attested mobile device authenticated via Apple App Attest.

        - `type: optional "attested_device_actor"`

          default: attested_device_actor

        - `external_client_id: string`

        - `kid_hash: string`

        - `ip_address: optional string or null`

        - `user_agent: optional string or null`

    - `link_id: string`

      The provisioning link's identifier. Correlation only; redemption requires an org-member session, so this is not a bearer credential.

    - `profile_id: string`

      The agent proxy profile the submitted credential will be created in, e.g. "capp_01HX...".

    - `id: optional string`

      Unique identifier for the activity e.g. 'activity_abcd1234'

    - `created_at: optional string`

      When this activity occurred.

      format: date-time

    - `organization_id: optional string or null`

      Organization ID this activity is associated with

    - `organization_uuid: optional string or null`

      Organization UUID where the activity occurred. Null when the activity is not tied to an organization (for example, login and logout events or calls to the Compliance API).

  - `CcrAgentProxyProvisioningLinkRevoked object`

    An organization owner revoked an unfilled agent proxy provisioning link.

    - `type: optional "ccr_agent_proxy_provisioning_link_revoked"`

      default: ccr_agent_proxy_provisioning_link_revoked

    - `actor: APIActor or UserActor or UnauthenticatedUserActor or 9 more`

      - `APIActor object`

        - `type: optional "api_actor"`

          default: api_actor

        - `api_key_id: string`

        - `ip_address: string`

        - `user_agent: string`

      - `UserActor object`

        - `type: optional "user_actor"`

          default: user_actor

        - `email_address: string`

          format: email

        - `ip_address: string`

        - `user_agent: string`

        - `user_id: string`

      - `UnauthenticatedUserActor object`

        - `type: optional "unauthenticated_user_actor"`

          default: unauthenticated_user_actor

        - `ip_address: string`

        - `user_agent: string`

        - `unauthenticated_email_address: optional string or null`

          format: email

      - `AnthropicActor object`

        - `type: optional "anthropic_actor"`

          default: anthropic_actor

        - `email_address: optional string or null`

          format: email

      - `SystemActor object`

        Automated background processing performed by Anthropic systems, acting
        without a user or customer credential.

        - `type: optional "system_actor"`

          default: system_actor

        - `service: optional string or null`

          Name of the automated process that performed the action, when known.

      - `AgentActor object`

        An agent acting under its own identity rather than a user's.

        - `type: optional "agent_actor"`

          default: agent_actor

        - `agent_id: string`

          The agent's ID, such as "cagt_01HX...".

      - `AdminAPIKeyActor object`

        - `type: optional "admin_api_key_actor"`

          default: admin_api_key_actor

        - `admin_api_key_id: string`

        - `ip_address: string`

        - `user_agent: string`

      - `ServiceAccountActor object`

        - `type: optional "service_account_actor"`

          default: service_account_actor

        - `ip_address: string`

        - `service_account_id: string`

        - `user_agent: string`

      - `ScimDirectorySyncActor object`

        - `type: optional "scim_directory_sync_actor"`

          default: scim_directory_sync_actor

        - `directory_id: string`

        - `workos_event_id: string`

        - `idp_connection_type: optional string or null`

      - `FederatedIdentityActor object`

        A federated external workload authenticated via a verified OIDC token.

        Carries the verified issuer, subject, and audience claims from the
        presented JWT.

        - `type: optional "federated_identity_actor"`

          default: federated_identity_actor

        - `issuer: string`

        - `subject: string`

        - `audience: optional array of string`

        - `ip_address: optional string or null`

        - `user_agent: optional string or null`

      - `FederatedActor object`

        An external identity asserted by a trusted provider — a cloud-provider
        gateway or a customer-registered federation issuer — acting without an
        Anthropic-provisioned account or service account.

        - `type: optional "federated_actor"`

          default: federated_actor

        - `provider: Aws or Azure or Gcp or Oidc`

          - `Aws object`

            Asserting party: the AWS account the organization is bound to.

            - `type: optional "aws"`

              default: aws

            - `account_id: string`

            - `signed_principal: string`

              The AWS-signed ARN of the IAM principal that requested the token.

          - `Azure object`

            Asserting party: the Azure subscription the organization is bound to.

            - `type: optional "azure"`

              default: azure

            - `subscription_id: string`

          - `Gcp object`

            Asserting party: the GCP project the organization is bound to.

            - `type: optional "gcp"`

              default: gcp

            - `project_number: string`

          - `Oidc object`

            Asserting party: a customer-registered OIDC federation issuer.

            - `type: optional "oidc"`

              default: oidc

            - `issuer: optional string or null`

              The federation issuer's URL. Null when the presented credential failed verification.

        - `ip_address: optional string or null`

        - `subject: optional string or null`

          The provider's verified identifier for the caller; its form depends on the provider.

        - `user_agent: optional string or null`

      - `AttestedDeviceActor object`

        An attested mobile device authenticated via Apple App Attest.

        - `type: optional "attested_device_actor"`

          default: attested_device_actor

        - `external_client_id: string`

        - `kid_hash: string`

        - `ip_address: optional string or null`

        - `user_agent: optional string or null`

    - `link_id: string`

      The provisioning link's identifier.

    - `profile_id: string`

      The agent proxy profile the link targeted, e.g. "capp_01HX...".

    - `id: optional string`

      Unique identifier for the activity e.g. 'activity_abcd1234'

    - `created_at: optional string`

      When this activity occurred.

      format: date-time

    - `organization_id: optional string or null`

      Organization ID this activity is associated with

    - `organization_uuid: optional string or null`

      Organization UUID where the activity occurred. Null when the activity is not tied to an organization (for example, login and logout events or calls to the Compliance API).

  - `CcrAgentProxyProvisioningLinkSubmitted object`

    A teammate submitted a credential via an agent proxy provisioning link. The credential and a disabled rule are created; the credential takes traffic only after an organization owner enables the submitted credential. This event records the link-mediated lifecycle; the credential itself additionally emits ccr_agent_proxy_credential_created.

    - `type: optional "ccr_agent_proxy_provisioning_link_submitted"`

      default: ccr_agent_proxy_provisioning_link_submitted

    - `actor: APIActor or UserActor or UnauthenticatedUserActor or 9 more`

      - `APIActor object`

        - `type: optional "api_actor"`

          default: api_actor

        - `api_key_id: string`

        - `ip_address: string`

        - `user_agent: string`

      - `UserActor object`

        - `type: optional "user_actor"`

          default: user_actor

        - `email_address: string`

          format: email

        - `ip_address: string`

        - `user_agent: string`

        - `user_id: string`

      - `UnauthenticatedUserActor object`

        - `type: optional "unauthenticated_user_actor"`

          default: unauthenticated_user_actor

        - `ip_address: string`

        - `user_agent: string`

        - `unauthenticated_email_address: optional string or null`

          format: email

      - `AnthropicActor object`

        - `type: optional "anthropic_actor"`

          default: anthropic_actor

        - `email_address: optional string or null`

          format: email

      - `SystemActor object`

        Automated background processing performed by Anthropic systems, acting
        without a user or customer credential.

        - `type: optional "system_actor"`

          default: system_actor

        - `service: optional string or null`

          Name of the automated process that performed the action, when known.

      - `AgentActor object`

        An agent acting under its own identity rather than a user's.

        - `type: optional "agent_actor"`

          default: agent_actor

        - `agent_id: string`

          The agent's ID, such as "cagt_01HX...".

      - `AdminAPIKeyActor object`

        - `type: optional "admin_api_key_actor"`

          default: admin_api_key_actor

        - `admin_api_key_id: string`

        - `ip_address: string`

        - `user_agent: string`

      - `ServiceAccountActor object`

        - `type: optional "service_account_actor"`

          default: service_account_actor

        - `ip_address: string`

        - `service_account_id: string`

        - `user_agent: string`

      - `ScimDirectorySyncActor object`

        - `type: optional "scim_directory_sync_actor"`

          default: scim_directory_sync_actor

        - `directory_id: string`

        - `workos_event_id: string`

        - `idp_connection_type: optional string or null`

      - `FederatedIdentityActor object`

        A federated external workload authenticated via a verified OIDC token.

        Carries the verified issuer, subject, and audience claims from the
        presented JWT.

        - `type: optional "federated_identity_actor"`

          default: federated_identity_actor

        - `issuer: string`

        - `subject: string`

        - `audience: optional array of string`

        - `ip_address: optional string or null`

        - `user_agent: optional string or null`

      - `FederatedActor object`

        An external identity asserted by a trusted provider — a cloud-provider
        gateway or a customer-registered federation issuer — acting without an
        Anthropic-provisioned account or service account.

        - `type: optional "federated_actor"`

          default: federated_actor

        - `provider: Aws or Azure or Gcp or Oidc`

          - `Aws object`

            Asserting party: the AWS account the organization is bound to.

            - `type: optional "aws"`

              default: aws

            - `account_id: string`

            - `signed_principal: string`

              The AWS-signed ARN of the IAM principal that requested the token.

          - `Azure object`

            Asserting party: the Azure subscription the organization is bound to.

            - `type: optional "azure"`

              default: azure

            - `subscription_id: string`

          - `Gcp object`

            Asserting party: the GCP project the organization is bound to.

            - `type: optional "gcp"`

              default: gcp

            - `project_number: string`

          - `Oidc object`

            Asserting party: a customer-registered OIDC federation issuer.

            - `type: optional "oidc"`

              default: oidc

            - `issuer: optional string or null`

              The federation issuer's URL. Null when the presented credential failed verification.

        - `ip_address: optional string or null`

        - `subject: optional string or null`

          The provider's verified identifier for the caller; its form depends on the provider.

        - `user_agent: optional string or null`

      - `AttestedDeviceActor object`

        An attested mobile device authenticated via Apple App Attest.

        - `type: optional "attested_device_actor"`

          default: attested_device_actor

        - `external_client_id: string`

        - `kid_hash: string`

        - `ip_address: optional string or null`

        - `user_agent: optional string or null`

    - `credential_id: string`

      The credential that was created, e.g. "apc_01HX...".

    - `credential_type: string`

      The kind of credential, e.g. "bearer" or "basic".

    - `link_id: string`

      The provisioning link's identifier.

    - `profile_id: string`

      The agent proxy profile the credential was created in, e.g. "capp_01HX...".

    - `id: optional string`

      Unique identifier for the activity e.g. 'activity_abcd1234'

    - `created_at: optional string`

      When this activity occurred.

      format: date-time

    - `host_constraint: optional array of string`

      The host name patterns the credential may be sent to.

    - `organization_id: optional string or null`

      Organization ID this activity is associated with

    - `organization_uuid: optional string or null`

      Organization UUID where the activity occurred. Null when the activity is not tied to an organization (for example, login and logout events or calls to the Compliance API).

  - `CcrAgentProxyRuleCreated object`

    An agent proxy rule was created. A rule decides what happens to a session's outbound requests that match it.

    - `type: optional "ccr_agent_proxy_rule_created"`

      default: ccr_agent_proxy_rule_created

    - `action: "allow" or "deny" or "require_approval" or "unspecified"`

      What the rule does with a matching request.

      - `"allow"`

      - `"deny"`

      - `"require_approval"`

      - `"unspecified"`

    - `actor: APIActor or UserActor or UnauthenticatedUserActor or 9 more`

      - `APIActor object`

        - `type: optional "api_actor"`

          default: api_actor

        - `api_key_id: string`

        - `ip_address: string`

        - `user_agent: string`

      - `UserActor object`

        - `type: optional "user_actor"`

          default: user_actor

        - `email_address: string`

          format: email

        - `ip_address: string`

        - `user_agent: string`

        - `user_id: string`

      - `UnauthenticatedUserActor object`

        - `type: optional "unauthenticated_user_actor"`

          default: unauthenticated_user_actor

        - `ip_address: string`

        - `user_agent: string`

        - `unauthenticated_email_address: optional string or null`

          format: email

      - `AnthropicActor object`

        - `type: optional "anthropic_actor"`

          default: anthropic_actor

        - `email_address: optional string or null`

          format: email

      - `SystemActor object`

        Automated background processing performed by Anthropic systems, acting
        without a user or customer credential.

        - `type: optional "system_actor"`

          default: system_actor

        - `service: optional string or null`

          Name of the automated process that performed the action, when known.

      - `AgentActor object`

        An agent acting under its own identity rather than a user's.

        - `type: optional "agent_actor"`

          default: agent_actor

        - `agent_id: string`

          The agent's ID, such as "cagt_01HX...".

      - `AdminAPIKeyActor object`

        - `type: optional "admin_api_key_actor"`

          default: admin_api_key_actor

        - `admin_api_key_id: string`

        - `ip_address: string`

        - `user_agent: string`

      - `ServiceAccountActor object`

        - `type: optional "service_account_actor"`

          default: service_account_actor

        - `ip_address: string`

        - `service_account_id: string`

        - `user_agent: string`

      - `ScimDirectorySyncActor object`

        - `type: optional "scim_directory_sync_actor"`

          default: scim_directory_sync_actor

        - `directory_id: string`

        - `workos_event_id: string`

        - `idp_connection_type: optional string or null`

      - `FederatedIdentityActor object`

        A federated external workload authenticated via a verified OIDC token.

        Carries the verified issuer, subject, and audience claims from the
        presented JWT.

        - `type: optional "federated_identity_actor"`

          default: federated_identity_actor

        - `issuer: string`

        - `subject: string`

        - `audience: optional array of string`

        - `ip_address: optional string or null`

        - `user_agent: optional string or null`

      - `FederatedActor object`

        An external identity asserted by a trusted provider — a cloud-provider
        gateway or a customer-registered federation issuer — acting without an
        Anthropic-provisioned account or service account.

        - `type: optional "federated_actor"`

          default: federated_actor

        - `provider: Aws or Azure or Gcp or Oidc`

          - `Aws object`

            Asserting party: the AWS account the organization is bound to.

            - `type: optional "aws"`

              default: aws

            - `account_id: string`

            - `signed_principal: string`

              The AWS-signed ARN of the IAM principal that requested the token.

          - `Azure object`

            Asserting party: the Azure subscription the organization is bound to.

            - `type: optional "azure"`

              default: azure

            - `subscription_id: string`

          - `Gcp object`

            Asserting party: the GCP project the organization is bound to.

            - `type: optional "gcp"`

              default: gcp

            - `project_number: string`

          - `Oidc object`

            Asserting party: a customer-registered OIDC federation issuer.

            - `type: optional "oidc"`

              default: oidc

            - `issuer: optional string or null`

              The federation issuer's URL. Null when the presented credential failed verification.

        - `ip_address: optional string or null`

        - `subject: optional string or null`

          The provider's verified identifier for the caller; its form depends on the provider.

        - `user_agent: optional string or null`

      - `AttestedDeviceActor object`

        An attested mobile device authenticated via Apple App Attest.

        - `type: optional "attested_device_actor"`

          default: attested_device_actor

        - `external_client_id: string`

        - `kid_hash: string`

        - `ip_address: optional string or null`

        - `user_agent: optional string or null`

    - `has_condition: boolean`

      Whether the rule carries a custom condition expression that further narrows the requests it matches beyond the host name patterns, ports, methods and paths.

    - `hosts_truncated: boolean`

      Whether hosts was capped and omits some of the configured host name patterns.

    - `injects_credential: boolean`

      Whether the rule adds a managed credential to the requests it allows.

    - `mode: "disabled" or "enforce" or "shadow" or "unspecified"`

      Whether the rule is enforced, only observed, or switched off.

      - `"disabled"`

      - `"enforce"`

      - `"shadow"`

      - `"unspecified"`

    - `path_pattern_count: number`

      How many request path patterns (prefixes or regular expressions) narrow the requests the rule matches; 0 when the rule matches every path.

    - `ports_truncated: boolean`

      Whether ports was capped and omits some of the configured ports.

    - `priority: number`

      Where the rule is evaluated among the profile's rules: a lower number is evaluated first, and the first matching rule decides the request.

    - `profile_id: string`

      The agent proxy profile the rule belongs to, e.g. "capp_01HX...".

    - `protocol: "http" or "mysql" or "postgres" or 3 more`

      The kind of connection the rule applies to.

      - `"http"`

      - `"mysql"`

      - `"postgres"`

      - `"ssh"`

      - `"tcp"`

      - `"unspecified"`

    - `rule_id: string`

      The rule that was created, e.g. "apr_01HX...".

    - `id: optional string`

      Unique identifier for the activity e.g. 'activity_abcd1234'

    - `created_at: optional string`

      When this activity occurred.

      format: date-time

    - `hosts: optional array of string`

      The host name patterns the rule matches, in canonical form (lowercase, internationalized names in their ASCII encoding), e.g. "api.example.com" or "*.example.com". At most 100 entries are included; hosts_truncated indicates when the configured set is larger.

    - `injected_credential_id: optional string or null`

      The managed credential the rule adds to the requests it allows, e.g. "apc_01HX...". Unset when the rule adds none.

    - `methods: optional array of string`

      The HTTP methods the rule matches, e.g. `GET`. Empty when the rule matches every method.

    - `mutation_kinds: optional array of "inject_credential" or "route_to" or "set_header" or 2 more`

      The kinds of change the rule makes to the requests it allows, each listed once.

      - `"inject_credential"`

      - `"route_to"`

      - `"set_header"`

      - `"strip_header"`

      - `"unspecified"`

    - `organization_id: optional string or null`

      Organization ID this activity is associated with

    - `organization_uuid: optional string or null`

      Organization UUID where the activity occurred. Null when the activity is not tied to an organization (for example, login and logout events or calls to the Compliance API).

    - `ports: optional array of number`

      The TCP ports the rule matches, e.g. 443. At most 100 entries are included; ports_truncated indicates when the configured set is larger.

    - `route_to_destination_id: optional string or null`

      The configured destination the rule sends allowed requests to instead of the host they name, e.g. "apd_01HX...". Unset when the rule reroutes nothing.

  - `CcrAgentProxyRuleDeleted object`

    An agent proxy rule was deleted.

    - `type: optional "ccr_agent_proxy_rule_deleted"`

      default: ccr_agent_proxy_rule_deleted

    - `actor: APIActor or UserActor or UnauthenticatedUserActor or 9 more`

      - `APIActor object`

        - `type: optional "api_actor"`

          default: api_actor

        - `api_key_id: string`

        - `ip_address: string`

        - `user_agent: string`

      - `UserActor object`

        - `type: optional "user_actor"`

          default: user_actor

        - `email_address: string`

          format: email

        - `ip_address: string`

        - `user_agent: string`

        - `user_id: string`

      - `UnauthenticatedUserActor object`

        - `type: optional "unauthenticated_user_actor"`

          default: unauthenticated_user_actor

        - `ip_address: string`

        - `user_agent: string`

        - `unauthenticated_email_address: optional string or null`

          format: email

      - `AnthropicActor object`

        - `type: optional "anthropic_actor"`

          default: anthropic_actor

        - `email_address: optional string or null`

          format: email

      - `SystemActor object`

        Automated background processing performed by Anthropic systems, acting
        without a user or customer credential.

        - `type: optional "system_actor"`

          default: system_actor

        - `service: optional string or null`

          Name of the automated process that performed the action, when known.

      - `AgentActor object`

        An agent acting under its own identity rather than a user's.

        - `type: optional "agent_actor"`

          default: agent_actor

        - `agent_id: string`

          The agent's ID, such as "cagt_01HX...".

      - `AdminAPIKeyActor object`

        - `type: optional "admin_api_key_actor"`

          default: admin_api_key_actor

        - `admin_api_key_id: string`

        - `ip_address: string`

        - `user_agent: string`

      - `ServiceAccountActor object`

        - `type: optional "service_account_actor"`

          default: service_account_actor

        - `ip_address: string`

        - `service_account_id: string`

        - `user_agent: string`

      - `ScimDirectorySyncActor object`

        - `type: optional "scim_directory_sync_actor"`

          default: scim_directory_sync_actor

        - `directory_id: string`

        - `workos_event_id: string`

        - `idp_connection_type: optional string or null`

      - `FederatedIdentityActor object`

        A federated external workload authenticated via a verified OIDC token.

        Carries the verified issuer, subject, and audience claims from the
        presented JWT.

        - `type: optional "federated_identity_actor"`

          default: federated_identity_actor

        - `issuer: string`

        - `subject: string`

        - `audience: optional array of string`

        - `ip_address: optional string or null`

        - `user_agent: optional string or null`

      - `FederatedActor object`

        An external identity asserted by a trusted provider — a cloud-provider
        gateway or a customer-registered federation issuer — acting without an
        Anthropic-provisioned account or service account.

        - `type: optional "federated_actor"`

          default: federated_actor

        - `provider: Aws or Azure or Gcp or Oidc`

          - `Aws object`

            Asserting party: the AWS account the organization is bound to.

            - `type: optional "aws"`

              default: aws

            - `account_id: string`

            - `signed_principal: string`

              The AWS-signed ARN of the IAM principal that requested the token.

          - `Azure object`

            Asserting party: the Azure subscription the organization is bound to.

            - `type: optional "azure"`

              default: azure

            - `subscription_id: string`

          - `Gcp object`

            Asserting party: the GCP project the organization is bound to.

            - `type: optional "gcp"`

              default: gcp

            - `project_number: string`

          - `Oidc object`

            Asserting party: a customer-registered OIDC federation issuer.

            - `type: optional "oidc"`

              default: oidc

            - `issuer: optional string or null`

              The federation issuer's URL. Null when the presented credential failed verification.

        - `ip_address: optional string or null`

        - `subject: optional string or null`

          The provider's verified identifier for the caller; its form depends on the provider.

        - `user_agent: optional string or null`

      - `AttestedDeviceActor object`

        An attested mobile device authenticated via Apple App Attest.

        - `type: optional "attested_device_actor"`

          default: attested_device_actor

        - `external_client_id: string`

        - `kid_hash: string`

        - `ip_address: optional string or null`

        - `user_agent: optional string or null`

    - `deleted_with_profile: boolean`

      True when this deletion happened as part of deleting the whole profile (profile_id names the deleted profile). At most one of deleted_with_profile / cascade_trigger_credential_id is set; both unset means a direct DeleteAgentProxyRule call or a provisioning-link reject (RejectAgentProxyProvisionedCredential) — the reject case also emits CcrAgentProxyProvisioningCredentialRejected with the same rule_id in the same batch.

    - `profile_id: string`

      The agent proxy profile the rule belonged to, e.g. "capp_01HX...".

    - `rule_id: string`

      The rule that was deleted, e.g. "apr_01HX...".

    - `id: optional string`

      Unique identifier for the activity e.g. 'activity_abcd1234'

    - `cascade_trigger_credential_id: optional string or null`

      Set when this deletion was triggered by a cascading DeleteAgentProxyCredential (the rule inject_credential-referenced the deleted credential). Unset for a direct DeleteAgentProxyRule call, for the profile-delete cascade (see deleted_with_profile), and for a provisioning-link reject that removed the provisioned rule.

    - `created_at: optional string`

      When this activity occurred.

      format: date-time

    - `organization_id: optional string or null`

      Organization ID this activity is associated with

    - `organization_uuid: optional string or null`

      Organization UUID where the activity occurred. Null when the activity is not tied to an organization (for example, login and logout events or calls to the Compliance API).

  - `CcrAgentProxyRuleUpdated object`

    An agent proxy rule was updated. An update replaces everything the rule matches and does, so the host name patterns here are the rule's complete set after the update.

    - `type: optional "ccr_agent_proxy_rule_updated"`

      default: ccr_agent_proxy_rule_updated

    - `action: "allow" or "deny" or "require_approval" or "unspecified"`

      What the rule does with a matching request.

      - `"allow"`

      - `"deny"`

      - `"require_approval"`

      - `"unspecified"`

    - `actor: APIActor or UserActor or UnauthenticatedUserActor or 9 more`

      - `APIActor object`

        - `type: optional "api_actor"`

          default: api_actor

        - `api_key_id: string`

        - `ip_address: string`

        - `user_agent: string`

      - `UserActor object`

        - `type: optional "user_actor"`

          default: user_actor

        - `email_address: string`

          format: email

        - `ip_address: string`

        - `user_agent: string`

        - `user_id: string`

      - `UnauthenticatedUserActor object`

        - `type: optional "unauthenticated_user_actor"`

          default: unauthenticated_user_actor

        - `ip_address: string`

        - `user_agent: string`

        - `unauthenticated_email_address: optional string or null`

          format: email

      - `AnthropicActor object`

        - `type: optional "anthropic_actor"`

          default: anthropic_actor

        - `email_address: optional string or null`

          format: email

      - `SystemActor object`

        Automated background processing performed by Anthropic systems, acting
        without a user or customer credential.

        - `type: optional "system_actor"`

          default: system_actor

        - `service: optional string or null`

          Name of the automated process that performed the action, when known.

      - `AgentActor object`

        An agent acting under its own identity rather than a user's.

        - `type: optional "agent_actor"`

          default: agent_actor

        - `agent_id: string`

          The agent's ID, such as "cagt_01HX...".

      - `AdminAPIKeyActor object`

        - `type: optional "admin_api_key_actor"`

          default: admin_api_key_actor

        - `admin_api_key_id: string`

        - `ip_address: string`

        - `user_agent: string`

      - `ServiceAccountActor object`

        - `type: optional "service_account_actor"`

          default: service_account_actor

        - `ip_address: string`

        - `service_account_id: string`

        - `user_agent: string`

      - `ScimDirectorySyncActor object`

        - `type: optional "scim_directory_sync_actor"`

          default: scim_directory_sync_actor

        - `directory_id: string`

        - `workos_event_id: string`

        - `idp_connection_type: optional string or null`

      - `FederatedIdentityActor object`

        A federated external workload authenticated via a verified OIDC token.

        Carries the verified issuer, subject, and audience claims from the
        presented JWT.

        - `type: optional "federated_identity_actor"`

          default: federated_identity_actor

        - `issuer: string`

        - `subject: string`

        - `audience: optional array of string`

        - `ip_address: optional string or null`

        - `user_agent: optional string or null`

      - `FederatedActor object`

        An external identity asserted by a trusted provider — a cloud-provider
        gateway or a customer-registered federation issuer — acting without an
        Anthropic-provisioned account or service account.

        - `type: optional "federated_actor"`

          default: federated_actor

        - `provider: Aws or Azure or Gcp or Oidc`

          - `Aws object`

            Asserting party: the AWS account the organization is bound to.

            - `type: optional "aws"`

              default: aws

            - `account_id: string`

            - `signed_principal: string`

              The AWS-signed ARN of the IAM principal that requested the token.

          - `Azure object`

            Asserting party: the Azure subscription the organization is bound to.

            - `type: optional "azure"`

              default: azure

            - `subscription_id: string`

          - `Gcp object`

            Asserting party: the GCP project the organization is bound to.

            - `type: optional "gcp"`

              default: gcp

            - `project_number: string`

          - `Oidc object`

            Asserting party: a customer-registered OIDC federation issuer.

            - `type: optional "oidc"`

              default: oidc

            - `issuer: optional string or null`

              The federation issuer's URL. Null when the presented credential failed verification.

        - `ip_address: optional string or null`

        - `subject: optional string or null`

          The provider's verified identifier for the caller; its form depends on the provider.

        - `user_agent: optional string or null`

      - `AttestedDeviceActor object`

        An attested mobile device authenticated via Apple App Attest.

        - `type: optional "attested_device_actor"`

          default: attested_device_actor

        - `external_client_id: string`

        - `kid_hash: string`

        - `ip_address: optional string or null`

        - `user_agent: optional string or null`

    - `has_condition: boolean`

      Whether the rule carries a custom condition expression that further narrows the requests it matches beyond the host name patterns, ports, methods and paths.

    - `hosts_truncated: boolean`

      Whether hosts was capped and omits some of the configured host name patterns.

    - `injects_credential: boolean`

      Whether the rule adds a managed credential to the requests it allows.

    - `mode: "disabled" or "enforce" or "shadow" or "unspecified"`

      Whether the rule is enforced, only observed, or switched off.

      - `"disabled"`

      - `"enforce"`

      - `"shadow"`

      - `"unspecified"`

    - `path_pattern_count: number`

      How many request path patterns (prefixes or regular expressions) narrow the requests the rule matches after the update; 0 when the rule matches every path.

    - `ports_truncated: boolean`

      Whether ports was capped and omits some of the configured ports.

    - `priority: number`

      Where the rule is evaluated among the profile's rules: a lower number is evaluated first, and the first matching rule decides the request.

    - `profile_id: string`

      The agent proxy profile the rule belongs to, e.g. "capp_01HX...".

    - `protocol: "http" or "mysql" or "postgres" or 3 more`

      The kind of connection the rule applies to.

      - `"http"`

      - `"mysql"`

      - `"postgres"`

      - `"ssh"`

      - `"tcp"`

      - `"unspecified"`

    - `rule_id: string`

      The rule that was updated, e.g. "apr_01HX...".

    - `version: number`

      The rule's version after the update; it increases by one on every update.

    - `id: optional string`

      Unique identifier for the activity e.g. 'activity_abcd1234'

    - `created_at: optional string`

      When this activity occurred.

      format: date-time

    - `hosts: optional array of string`

      The host name patterns the rule matches after the update, in canonical form (lowercase, internationalized names in their ASCII encoding). At most 100 entries are included; hosts_truncated indicates when the configured set is larger.

    - `injected_credential_id: optional string or null`

      The managed credential the rule adds to the requests it allows, e.g. "apc_01HX...". Unset when the rule adds none.

    - `methods: optional array of string`

      The HTTP methods the rule matches after the update, e.g. `GET`. Empty when the rule matches every method.

    - `mutation_kinds: optional array of "inject_credential" or "route_to" or "set_header" or 2 more`

      The kinds of change the rule makes to the requests it allows after the update, each listed once.

      - `"inject_credential"`

      - `"route_to"`

      - `"set_header"`

      - `"strip_header"`

      - `"unspecified"`

    - `organization_id: optional string or null`

      Organization ID this activity is associated with

    - `organization_uuid: optional string or null`

      Organization UUID where the activity occurred. Null when the activity is not tied to an organization (for example, login and logout events or calls to the Compliance API).

    - `ports: optional array of number`

      The TCP ports the rule matches, e.g. 443. At most 100 entries are included; ports_truncated indicates when the configured set is larger.

    - `route_to_destination_id: optional string or null`

      The configured destination the rule sends allowed requests to instead of the host they name, e.g. "apd_01HX...". Unset when the rule reroutes nothing.

  - `CcrAgentSlackAccessScopeCreated object`

    A Claude Code agent was granted access to read or write in an additional Slack channel beyond the one it is assigned to.

    - `type: optional "ccr_agent_slack_access_scope_created"`

      default: ccr_agent_slack_access_scope_created

    - `actor: APIActor or UserActor or UnauthenticatedUserActor or 9 more`

      - `APIActor object`

        - `type: optional "api_actor"`

          default: api_actor

        - `api_key_id: string`

        - `ip_address: string`

        - `user_agent: string`

      - `UserActor object`

        - `type: optional "user_actor"`

          default: user_actor

        - `email_address: string`

          format: email

        - `ip_address: string`

        - `user_agent: string`

        - `user_id: string`

      - `UnauthenticatedUserActor object`

        - `type: optional "unauthenticated_user_actor"`

          default: unauthenticated_user_actor

        - `ip_address: string`

        - `user_agent: string`

        - `unauthenticated_email_address: optional string or null`

          format: email

      - `AnthropicActor object`

        - `type: optional "anthropic_actor"`

          default: anthropic_actor

        - `email_address: optional string or null`

          format: email

      - `SystemActor object`

        Automated background processing performed by Anthropic systems, acting
        without a user or customer credential.

        - `type: optional "system_actor"`

          default: system_actor

        - `service: optional string or null`

          Name of the automated process that performed the action, when known.

      - `AgentActor object`

        An agent acting under its own identity rather than a user's.

        - `type: optional "agent_actor"`

          default: agent_actor

        - `agent_id: string`

          The agent's ID, such as "cagt_01HX...".

      - `AdminAPIKeyActor object`

        - `type: optional "admin_api_key_actor"`

          default: admin_api_key_actor

        - `admin_api_key_id: string`

        - `ip_address: string`

        - `user_agent: string`

      - `ServiceAccountActor object`

        - `type: optional "service_account_actor"`

          default: service_account_actor

        - `ip_address: string`

        - `service_account_id: string`

        - `user_agent: string`

      - `ScimDirectorySyncActor object`

        - `type: optional "scim_directory_sync_actor"`

          default: scim_directory_sync_actor

        - `directory_id: string`

        - `workos_event_id: string`

        - `idp_connection_type: optional string or null`

      - `FederatedIdentityActor object`

        A federated external workload authenticated via a verified OIDC token.

        Carries the verified issuer, subject, and audience claims from the
        presented JWT.

        - `type: optional "federated_identity_actor"`

          default: federated_identity_actor

        - `issuer: string`

        - `subject: string`

        - `audience: optional array of string`

        - `ip_address: optional string or null`

        - `user_agent: optional string or null`

      - `FederatedActor object`

        An external identity asserted by a trusted provider — a cloud-provider
        gateway or a customer-registered federation issuer — acting without an
        Anthropic-provisioned account or service account.

        - `type: optional "federated_actor"`

          default: federated_actor

        - `provider: Aws or Azure or Gcp or Oidc`

          - `Aws object`

            Asserting party: the AWS account the organization is bound to.

            - `type: optional "aws"`

              default: aws

            - `account_id: string`

            - `signed_principal: string`

              The AWS-signed ARN of the IAM principal that requested the token.

          - `Azure object`

            Asserting party: the Azure subscription the organization is bound to.

            - `type: optional "azure"`

              default: azure

            - `subscription_id: string`

          - `Gcp object`

            Asserting party: the GCP project the organization is bound to.

            - `type: optional "gcp"`

              default: gcp

            - `project_number: string`

          - `Oidc object`

            Asserting party: a customer-registered OIDC federation issuer.

            - `type: optional "oidc"`

              default: oidc

            - `issuer: optional string or null`

              The federation issuer's URL. Null when the presented credential failed verification.

        - `ip_address: optional string or null`

        - `subject: optional string or null`

          The provider's verified identifier for the caller; its form depends on the provider.

        - `user_agent: optional string or null`

      - `AttestedDeviceActor object`

        An attested mobile device authenticated via Apple App Attest.

        - `type: optional "attested_device_actor"`

          default: attested_device_actor

        - `external_client_id: string`

        - `kid_hash: string`

        - `ip_address: optional string or null`

        - `user_agent: optional string or null`

    - `agent_id: string`

      The agent that was granted access, e.g. "cagt_01HX...".

    - `can_write: boolean`

      Whether the grant includes permission to post messages in the channel, in addition to reading it.

    - `slack_channel_id: string`

      The Slack channel the agent was granted access to, e.g. "C01ABC...". Empty when the grant covers the entire workspace.

    - `slack_team_id: string`

      The Slack workspace containing the channel, e.g. "T01ABC...".

    - `id: optional string`

      Unique identifier for the activity e.g. 'activity_abcd1234'

    - `created_at: optional string`

      When this activity occurred.

      format: date-time

    - `organization_id: optional string or null`

      Organization ID this activity is associated with

    - `organization_uuid: optional string or null`

      Organization UUID where the activity occurred. Null when the activity is not tied to an organization (for example, login and logout events or calls to the Compliance API).

  - `CcrAgentSlackAccessScopeDeleted object`

    A Claude Code agent's access to an additional Slack channel was revoked.

    - `type: optional "ccr_agent_slack_access_scope_deleted"`

      default: ccr_agent_slack_access_scope_deleted

    - `actor: APIActor or UserActor or UnauthenticatedUserActor or 9 more`

      - `APIActor object`

        - `type: optional "api_actor"`

          default: api_actor

        - `api_key_id: string`

        - `ip_address: string`

        - `user_agent: string`

      - `UserActor object`

        - `type: optional "user_actor"`

          default: user_actor

        - `email_address: string`

          format: email

        - `ip_address: string`

        - `user_agent: string`

        - `user_id: string`

      - `UnauthenticatedUserActor object`

        - `type: optional "unauthenticated_user_actor"`

          default: unauthenticated_user_actor

        - `ip_address: string`

        - `user_agent: string`

        - `unauthenticated_email_address: optional string or null`

          format: email

      - `AnthropicActor object`

        - `type: optional "anthropic_actor"`

          default: anthropic_actor

        - `email_address: optional string or null`

          format: email

      - `SystemActor object`

        Automated background processing performed by Anthropic systems, acting
        without a user or customer credential.

        - `type: optional "system_actor"`

          default: system_actor

        - `service: optional string or null`

          Name of the automated process that performed the action, when known.

      - `AgentActor object`

        An agent acting under its own identity rather than a user's.

        - `type: optional "agent_actor"`

          default: agent_actor

        - `agent_id: string`

          The agent's ID, such as "cagt_01HX...".

      - `AdminAPIKeyActor object`

        - `type: optional "admin_api_key_actor"`

          default: admin_api_key_actor

        - `admin_api_key_id: string`

        - `ip_address: string`

        - `user_agent: string`

      - `ServiceAccountActor object`

        - `type: optional "service_account_actor"`

          default: service_account_actor

        - `ip_address: string`

        - `service_account_id: string`

        - `user_agent: string`

      - `ScimDirectorySyncActor object`

        - `type: optional "scim_directory_sync_actor"`

          default: scim_directory_sync_actor

        - `directory_id: string`

        - `workos_event_id: string`

        - `idp_connection_type: optional string or null`

      - `FederatedIdentityActor object`

        A federated external workload authenticated via a verified OIDC token.

        Carries the verified issuer, subject, and audience claims from the
        presented JWT.

        - `type: optional "federated_identity_actor"`

          default: federated_identity_actor

        - `issuer: string`

        - `subject: string`

        - `audience: optional array of string`

        - `ip_address: optional string or null`

        - `user_agent: optional string or null`

      - `FederatedActor object`

        An external identity asserted by a trusted provider — a cloud-provider
        gateway or a customer-registered federation issuer — acting without an
        Anthropic-provisioned account or service account.

        - `type: optional "federated_actor"`

          default: federated_actor

        - `provider: Aws or Azure or Gcp or Oidc`

          - `Aws object`

            Asserting party: the AWS account the organization is bound to.

            - `type: optional "aws"`

              default: aws

            - `account_id: string`

            - `signed_principal: string`

              The AWS-signed ARN of the IAM principal that requested the token.

          - `Azure object`

            Asserting party: the Azure subscription the organization is bound to.

            - `type: optional "azure"`

              default: azure

            - `subscription_id: string`

          - `Gcp object`

            Asserting party: the GCP project the organization is bound to.

            - `type: optional "gcp"`

              default: gcp

            - `project_number: string`

          - `Oidc object`

            Asserting party: a customer-registered OIDC federation issuer.

            - `type: optional "oidc"`

              default: oidc

            - `issuer: optional string or null`

              The federation issuer's URL. Null when the presented credential failed verification.

        - `ip_address: optional string or null`

        - `subject: optional string or null`

          The provider's verified identifier for the caller; its form depends on the provider.

        - `user_agent: optional string or null`

      - `AttestedDeviceActor object`

        An attested mobile device authenticated via Apple App Attest.

        - `type: optional "attested_device_actor"`

          default: attested_device_actor

        - `external_client_id: string`

        - `kid_hash: string`

        - `ip_address: optional string or null`

        - `user_agent: optional string or null`

    - `agent_id: string`

      The agent whose access was revoked, e.g. "cagt_01HX...".

    - `slack_channel_id: string`

      The Slack channel the agent's access was revoked from, e.g. "C01ABC...". Empty when the revoked grant covered the entire workspace.

    - `slack_team_id: string`

      The Slack workspace containing the channel, e.g. "T01ABC...".

    - `id: optional string`

      Unique identifier for the activity e.g. 'activity_abcd1234'

    - `created_at: optional string`

      When this activity occurred.

      format: date-time

    - `organization_id: optional string or null`

      Organization ID this activity is associated with

    - `organization_uuid: optional string or null`

      Organization UUID where the activity occurred. Null when the activity is not tied to an organization (for example, login and logout events or calls to the Compliance API).

  - `CcrAgentSlackBindingCreated object`

    A Claude Code agent was assigned to a Slack channel or workspace as its dedicated agent.

    - `type: optional "ccr_agent_slack_binding_created"`

      default: ccr_agent_slack_binding_created

    - `actor: APIActor or UserActor or UnauthenticatedUserActor or 9 more`

      - `APIActor object`

        - `type: optional "api_actor"`

          default: api_actor

        - `api_key_id: string`

        - `ip_address: string`

        - `user_agent: string`

      - `UserActor object`

        - `type: optional "user_actor"`

          default: user_actor

        - `email_address: string`

          format: email

        - `ip_address: string`

        - `user_agent: string`

        - `user_id: string`

      - `UnauthenticatedUserActor object`

        - `type: optional "unauthenticated_user_actor"`

          default: unauthenticated_user_actor

        - `ip_address: string`

        - `user_agent: string`

        - `unauthenticated_email_address: optional string or null`

          format: email

      - `AnthropicActor object`

        - `type: optional "anthropic_actor"`

          default: anthropic_actor

        - `email_address: optional string or null`

          format: email

      - `SystemActor object`

        Automated background processing performed by Anthropic systems, acting
        without a user or customer credential.

        - `type: optional "system_actor"`

          default: system_actor

        - `service: optional string or null`

          Name of the automated process that performed the action, when known.

      - `AgentActor object`

        An agent acting under its own identity rather than a user's.

        - `type: optional "agent_actor"`

          default: agent_actor

        - `agent_id: string`

          The agent's ID, such as "cagt_01HX...".

      - `AdminAPIKeyActor object`

        - `type: optional "admin_api_key_actor"`

          default: admin_api_key_actor

        - `admin_api_key_id: string`

        - `ip_address: string`

        - `user_agent: string`

      - `ServiceAccountActor object`

        - `type: optional "service_account_actor"`

          default: service_account_actor

        - `ip_address: string`

        - `service_account_id: string`

        - `user_agent: string`

      - `ScimDirectorySyncActor object`

        - `type: optional "scim_directory_sync_actor"`

          default: scim_directory_sync_actor

        - `directory_id: string`

        - `workos_event_id: string`

        - `idp_connection_type: optional string or null`

      - `FederatedIdentityActor object`

        A federated external workload authenticated via a verified OIDC token.

        Carries the verified issuer, subject, and audience claims from the
        presented JWT.

        - `type: optional "federated_identity_actor"`

          default: federated_identity_actor

        - `issuer: string`

        - `subject: string`

        - `audience: optional array of string`

        - `ip_address: optional string or null`

        - `user_agent: optional string or null`

      - `FederatedActor object`

        An external identity asserted by a trusted provider — a cloud-provider
        gateway or a customer-registered federation issuer — acting without an
        Anthropic-provisioned account or service account.

        - `type: optional "federated_actor"`

          default: federated_actor

        - `provider: Aws or Azure or Gcp or Oidc`

          - `Aws object`

            Asserting party: the AWS account the organization is bound to.

            - `type: optional "aws"`

              default: aws

            - `account_id: string`

            - `signed_principal: string`

              The AWS-signed ARN of the IAM principal that requested the token.

          - `Azure object`

            Asserting party: the Azure subscription the organization is bound to.

            - `type: optional "azure"`

              default: azure

            - `subscription_id: string`

          - `Gcp object`

            Asserting party: the GCP project the organization is bound to.

            - `type: optional "gcp"`

              default: gcp

            - `project_number: string`

          - `Oidc object`

            Asserting party: a customer-registered OIDC federation issuer.

            - `type: optional "oidc"`

              default: oidc

            - `issuer: optional string or null`

              The federation issuer's URL. Null when the presented credential failed verification.

        - `ip_address: optional string or null`

        - `subject: optional string or null`

          The provider's verified identifier for the caller; its form depends on the provider.

        - `user_agent: optional string or null`

      - `AttestedDeviceActor object`

        An attested mobile device authenticated via Apple App Attest.

        - `type: optional "attested_device_actor"`

          default: attested_device_actor

        - `external_client_id: string`

        - `kid_hash: string`

        - `ip_address: optional string or null`

        - `user_agent: optional string or null`

    - `agent_id: string`

      The agent the binding was created for, e.g. "cagt_01HX...".

    - `slack_channel_id: string`

      The Slack channel the agent was assigned to, e.g. "C01ABC...". Empty when the agent was assigned to the entire workspace.

    - `slack_team_id: string`

      The Slack workspace the agent was assigned to, e.g. "T01ABC...".

    - `id: optional string`

      Unique identifier for the activity e.g. 'activity_abcd1234'

    - `created_at: optional string`

      When this activity occurred.

      format: date-time

    - `organization_id: optional string or null`

      Organization ID this activity is associated with

    - `organization_uuid: optional string or null`

      Organization UUID where the activity occurred. Null when the activity is not tied to an organization (for example, login and logout events or calls to the Compliance API).

  - `CcrAgentSlackBindingDeleted object`

    A Claude Code agent's assignment to a Slack channel or workspace was removed.

    - `type: optional "ccr_agent_slack_binding_deleted"`

      default: ccr_agent_slack_binding_deleted

    - `actor: APIActor or UserActor or UnauthenticatedUserActor or 9 more`

      - `APIActor object`

        - `type: optional "api_actor"`

          default: api_actor

        - `api_key_id: string`

        - `ip_address: string`

        - `user_agent: string`

      - `UserActor object`

        - `type: optional "user_actor"`

          default: user_actor

        - `email_address: string`

          format: email

        - `ip_address: string`

        - `user_agent: string`

        - `user_id: string`

      - `UnauthenticatedUserActor object`

        - `type: optional "unauthenticated_user_actor"`

          default: unauthenticated_user_actor

        - `ip_address: string`

        - `user_agent: string`

        - `unauthenticated_email_address: optional string or null`

          format: email

      - `AnthropicActor object`

        - `type: optional "anthropic_actor"`

          default: anthropic_actor

        - `email_address: optional string or null`

          format: email

      - `SystemActor object`

        Automated background processing performed by Anthropic systems, acting
        without a user or customer credential.

        - `type: optional "system_actor"`

          default: system_actor

        - `service: optional string or null`

          Name of the automated process that performed the action, when known.

      - `AgentActor object`

        An agent acting under its own identity rather than a user's.

        - `type: optional "agent_actor"`

          default: agent_actor

        - `agent_id: string`

          The agent's ID, such as "cagt_01HX...".

      - `AdminAPIKeyActor object`

        - `type: optional "admin_api_key_actor"`

          default: admin_api_key_actor

        - `admin_api_key_id: string`

        - `ip_address: string`

        - `user_agent: string`

      - `ServiceAccountActor object`

        - `type: optional "service_account_actor"`

          default: service_account_actor

        - `ip_address: string`

        - `service_account_id: string`

        - `user_agent: string`

      - `ScimDirectorySyncActor object`

        - `type: optional "scim_directory_sync_actor"`

          default: scim_directory_sync_actor

        - `directory_id: string`

        - `workos_event_id: string`

        - `idp_connection_type: optional string or null`

      - `FederatedIdentityActor object`

        A federated external workload authenticated via a verified OIDC token.

        Carries the verified issuer, subject, and audience claims from the
        presented JWT.

        - `type: optional "federated_identity_actor"`

          default: federated_identity_actor

        - `issuer: string`

        - `subject: string`

        - `audience: optional array of string`

        - `ip_address: optional string or null`

        - `user_agent: optional string or null`

      - `FederatedActor object`

        An external identity asserted by a trusted provider — a cloud-provider
        gateway or a customer-registered federation issuer — acting without an
        Anthropic-provisioned account or service account.

        - `type: optional "federated_actor"`

          default: federated_actor

        - `provider: Aws or Azure or Gcp or Oidc`

          - `Aws object`

            Asserting party: the AWS account the organization is bound to.

            - `type: optional "aws"`

              default: aws

            - `account_id: string`

            - `signed_principal: string`

              The AWS-signed ARN of the IAM principal that requested the token.

          - `Azure object`

            Asserting party: the Azure subscription the organization is bound to.

            - `type: optional "azure"`

              default: azure

            - `subscription_id: string`

          - `Gcp object`

            Asserting party: the GCP project the organization is bound to.

            - `type: optional "gcp"`

              default: gcp

            - `project_number: string`

          - `Oidc object`

            Asserting party: a customer-registered OIDC federation issuer.

            - `type: optional "oidc"`

              default: oidc

            - `issuer: optional string or null`

              The federation issuer's URL. Null when the presented credential failed verification.

        - `ip_address: optional string or null`

        - `subject: optional string or null`

          The provider's verified identifier for the caller; its form depends on the provider.

        - `user_agent: optional string or null`

      - `AttestedDeviceActor object`

        An attested mobile device authenticated via Apple App Attest.

        - `type: optional "attested_device_actor"`

          default: attested_device_actor

        - `external_client_id: string`

        - `kid_hash: string`

        - `ip_address: optional string or null`

        - `user_agent: optional string or null`

    - `agent_id: string`

      The agent the binding was removed from, e.g. "cagt_01HX...".

    - `slack_channel_id: string`

      The Slack channel the agent was unassigned from, e.g. "C01ABC...". Empty when the assignment covered the entire workspace.

    - `slack_team_id: string`

      The Slack workspace the agent was unassigned from, e.g. "T01ABC...".

    - `id: optional string`

      Unique identifier for the activity e.g. 'activity_abcd1234'

    - `created_at: optional string`

      When this activity occurred.

      format: date-time

    - `organization_id: optional string or null`

      Organization ID this activity is associated with

    - `organization_uuid: optional string or null`

      Organization UUID where the activity occurred. Null when the activity is not tied to an organization (for example, login and logout events or calls to the Compliance API).

  - `CcrAgentUpdated object`

    A Claude Code agent's configuration was updated. Also emitted with updated_fields ["is_virtual"] alone when an auto-provisioned agent is promoted to a configured one, whether by an update request targeting it or by binding an agent proxy profile to it.

    - `type: optional "ccr_agent_updated"`

      default: ccr_agent_updated

    - `actor: APIActor or UserActor or UnauthenticatedUserActor or 9 more`

      - `APIActor object`

        - `type: optional "api_actor"`

          default: api_actor

        - `api_key_id: string`

        - `ip_address: string`

        - `user_agent: string`

      - `UserActor object`

        - `type: optional "user_actor"`

          default: user_actor

        - `email_address: string`

          format: email

        - `ip_address: string`

        - `user_agent: string`

        - `user_id: string`

      - `UnauthenticatedUserActor object`

        - `type: optional "unauthenticated_user_actor"`

          default: unauthenticated_user_actor

        - `ip_address: string`

        - `user_agent: string`

        - `unauthenticated_email_address: optional string or null`

          format: email

      - `AnthropicActor object`

        - `type: optional "anthropic_actor"`

          default: anthropic_actor

        - `email_address: optional string or null`

          format: email

      - `SystemActor object`

        Automated background processing performed by Anthropic systems, acting
        without a user or customer credential.

        - `type: optional "system_actor"`

          default: system_actor

        - `service: optional string or null`

          Name of the automated process that performed the action, when known.

      - `AgentActor object`

        An agent acting under its own identity rather than a user's.

        - `type: optional "agent_actor"`

          default: agent_actor

        - `agent_id: string`

          The agent's ID, such as "cagt_01HX...".

      - `AdminAPIKeyActor object`

        - `type: optional "admin_api_key_actor"`

          default: admin_api_key_actor

        - `admin_api_key_id: string`

        - `ip_address: string`

        - `user_agent: string`

      - `ServiceAccountActor object`

        - `type: optional "service_account_actor"`

          default: service_account_actor

        - `ip_address: string`

        - `service_account_id: string`

        - `user_agent: string`

      - `ScimDirectorySyncActor object`

        - `type: optional "scim_directory_sync_actor"`

          default: scim_directory_sync_actor

        - `directory_id: string`

        - `workos_event_id: string`

        - `idp_connection_type: optional string or null`

      - `FederatedIdentityActor object`

        A federated external workload authenticated via a verified OIDC token.

        Carries the verified issuer, subject, and audience claims from the
        presented JWT.

        - `type: optional "federated_identity_actor"`

          default: federated_identity_actor

        - `issuer: string`

        - `subject: string`

        - `audience: optional array of string`

        - `ip_address: optional string or null`

        - `user_agent: optional string or null`

      - `FederatedActor object`

        An external identity asserted by a trusted provider — a cloud-provider
        gateway or a customer-registered federation issuer — acting without an
        Anthropic-provisioned account or service account.

        - `type: optional "federated_actor"`

          default: federated_actor

        - `provider: Aws or Azure or Gcp or Oidc`

          - `Aws object`

            Asserting party: the AWS account the organization is bound to.

            - `type: optional "aws"`

              default: aws

            - `account_id: string`

            - `signed_principal: string`

              The AWS-signed ARN of the IAM principal that requested the token.

          - `Azure object`

            Asserting party: the Azure subscription the organization is bound to.

            - `type: optional "azure"`

              default: azure

            - `subscription_id: string`

          - `Gcp object`

            Asserting party: the GCP project the organization is bound to.

            - `type: optional "gcp"`

              default: gcp

            - `project_number: string`

          - `Oidc object`

            Asserting party: a customer-registered OIDC federation issuer.

            - `type: optional "oidc"`

              default: oidc

            - `issuer: optional string or null`

              The federation issuer's URL. Null when the presented credential failed verification.

        - `ip_address: optional string or null`

        - `subject: optional string or null`

          The provider's verified identifier for the caller; its form depends on the provider.

        - `user_agent: optional string or null`

      - `AttestedDeviceActor object`

        An attested mobile device authenticated via Apple App Attest.

        - `type: optional "attested_device_actor"`

          default: attested_device_actor

        - `external_client_id: string`

        - `kid_hash: string`

        - `ip_address: optional string or null`

        - `user_agent: optional string or null`

    - `agent_id: string`

      The agent that was updated, e.g. "cagt_01HX...".

    - `default_source_urls_truncated: boolean`

      Whether default_source_urls was capped and omits some of the granted repositories.

    - `omitted_source_url_count: number`

      Number of default repository entries that could not be safely rendered as a credential-free URL and were omitted from default_source_urls. A non-zero value with an empty list means repositories were granted but could not be displayed — not that all repositories were removed.

    - `id: optional string`

      Unique identifier for the activity e.g. 'activity_abcd1234'

    - `created_at: optional string`

      When this activity occurred.

      format: date-time

    - `default_source_urls: optional array of string`

      The agent's default repository URLs after the update, reduced to scheme, host, and path — credentials and query parameters are never included. Populated only when the update changed them — "default_source_urls" appears in updated_fields. Empty while listed in updated_fields AND omitted_source_url_count is 0 means all default repositories were removed. At most 100 entries are included; default_source_urls_truncated indicates when more were granted.

    - `delegation_result_policy: optional string or null`

      The agent's review policy for Claude Tag tasks that use a member's personal connectors, after the update: "choice" (each member chooses), "review" (members review every result), "direct" (reviewing every result is not offered), or "default" when the update removed the agent's own value. Owners set it for the whole organization, on the organization-level agent. Takes effect only on the Enterprise plan. Present only when the update included it.

    - `guest_policy: optional string or null`

      The agent's response policy for Slack channels that include guest users and Slack Connect channels shared with other organizations, after the update: "allow", "restrict", "channel" (the agent responds, using only that channel's own content and configuration), or "default" when the update removed the agent-specific policy so the agent inherits the surrounding default. In Slack Connect channels "allow" gives at most "channel" access. Present only when the update changed it.

    - `organization_id: optional string or null`

      Organization ID this activity is associated with

    - `organization_uuid: optional string or null`

      Organization UUID where the activity occurred. Null when the activity is not tied to an organization (for example, login and logout events or calls to the Compliance API).

    - `slack_alias: optional string or null`

      The agent's Slack trigger word after the update. Present only when the update changed it. An empty value means the agent responds to bare "@Claude" mentions.

    - `updated_fields: optional array of string`

      Names of the configuration fields included in the update, e.g. "display_name", "system_prompt_addendum", "guest_policy". Includes "is_virtual" when this update was the first administrator action on an auto-provisioned agent — a durable state change even when no other field was supplied.

  - `CcrChannelManagerAdded object`

    An org owner/admin assigned an organization member to manage the Claude-in-Slack configuration of one Slack channel.

    - `type: optional "ccr_channel_manager_added"`

      default: ccr_channel_manager_added

    - `actor: APIActor or UserActor or UnauthenticatedUserActor or 9 more`

      - `APIActor object`

        - `type: optional "api_actor"`

          default: api_actor

        - `api_key_id: string`

        - `ip_address: string`

        - `user_agent: string`

      - `UserActor object`

        - `type: optional "user_actor"`

          default: user_actor

        - `email_address: string`

          format: email

        - `ip_address: string`

        - `user_agent: string`

        - `user_id: string`

      - `UnauthenticatedUserActor object`

        - `type: optional "unauthenticated_user_actor"`

          default: unauthenticated_user_actor

        - `ip_address: string`

        - `user_agent: string`

        - `unauthenticated_email_address: optional string or null`

          format: email

      - `AnthropicActor object`

        - `type: optional "anthropic_actor"`

          default: anthropic_actor

        - `email_address: optional string or null`

          format: email

      - `SystemActor object`

        Automated background processing performed by Anthropic systems, acting
        without a user or customer credential.

        - `type: optional "system_actor"`

          default: system_actor

        - `service: optional string or null`

          Name of the automated process that performed the action, when known.

      - `AgentActor object`

        An agent acting under its own identity rather than a user's.

        - `type: optional "agent_actor"`

          default: agent_actor

        - `agent_id: string`

          The agent's ID, such as "cagt_01HX...".

      - `AdminAPIKeyActor object`

        - `type: optional "admin_api_key_actor"`

          default: admin_api_key_actor

        - `admin_api_key_id: string`

        - `ip_address: string`

        - `user_agent: string`

      - `ServiceAccountActor object`

        - `type: optional "service_account_actor"`

          default: service_account_actor

        - `ip_address: string`

        - `service_account_id: string`

        - `user_agent: string`

      - `ScimDirectorySyncActor object`

        - `type: optional "scim_directory_sync_actor"`

          default: scim_directory_sync_actor

        - `directory_id: string`

        - `workos_event_id: string`

        - `idp_connection_type: optional string or null`

      - `FederatedIdentityActor object`

        A federated external workload authenticated via a verified OIDC token.

        Carries the verified issuer, subject, and audience claims from the
        presented JWT.

        - `type: optional "federated_identity_actor"`

          default: federated_identity_actor

        - `issuer: string`

        - `subject: string`

        - `audience: optional array of string`

        - `ip_address: optional string or null`

        - `user_agent: optional string or null`

      - `FederatedActor object`

        An external identity asserted by a trusted provider — a cloud-provider
        gateway or a customer-registered federation issuer — acting without an
        Anthropic-provisioned account or service account.

        - `type: optional "federated_actor"`

          default: federated_actor

        - `provider: Aws or Azure or Gcp or Oidc`

          - `Aws object`

            Asserting party: the AWS account the organization is bound to.

            - `type: optional "aws"`

              default: aws

            - `account_id: string`

            - `signed_principal: string`

              The AWS-signed ARN of the IAM principal that requested the token.

          - `Azure object`

            Asserting party: the Azure subscription the organization is bound to.

            - `type: optional "azure"`

              default: azure

            - `subscription_id: string`

          - `Gcp object`

            Asserting party: the GCP project the organization is bound to.

            - `type: optional "gcp"`

              default: gcp

            - `project_number: string`

          - `Oidc object`

            Asserting party: a customer-registered OIDC federation issuer.

            - `type: optional "oidc"`

              default: oidc

            - `issuer: optional string or null`

              The federation issuer's URL. Null when the presented credential failed verification.

        - `ip_address: optional string or null`

        - `subject: optional string or null`

          The provider's verified identifier for the caller; its form depends on the provider.

        - `user_agent: optional string or null`

      - `AttestedDeviceActor object`

        An attested mobile device authenticated via Apple App Attest.

        - `type: optional "attested_device_actor"`

          default: attested_device_actor

        - `external_client_id: string`

        - `kid_hash: string`

        - `ip_address: optional string or null`

        - `user_agent: optional string or null`

    - `agent_id: string`

      The channel's Claude agent (cagt_...) the assignment is recorded against.

    - `slack_channel_id: string`

      The Slack channel the member may now manage, e.g. "C01ABC...".

    - `slack_team_id: string`

      The Slack workspace containing the channel, e.g. "T01ABC...".

    - `user_id: string`

      Tagged ID of the member who was assigned.

    - `id: optional string`

      Unique identifier for the activity e.g. 'activity_abcd1234'

    - `created_at: optional string`

      When this activity occurred.

      format: date-time

    - `organization_id: optional string or null`

      Organization ID this activity is associated with

    - `organization_uuid: optional string or null`

      Organization UUID where the activity occurred. Null when the activity is not tied to an organization (for example, login and logout events or calls to the Compliance API).

  - `CcrChannelManagerRemoved object`

    An org owner/admin removed an organization member's assignment to manage the Claude-in-Slack configuration of one Slack channel.

    - `type: optional "ccr_channel_manager_removed"`

      default: ccr_channel_manager_removed

    - `actor: APIActor or UserActor or UnauthenticatedUserActor or 9 more`

      - `APIActor object`

        - `type: optional "api_actor"`

          default: api_actor

        - `api_key_id: string`

        - `ip_address: string`

        - `user_agent: string`

      - `UserActor object`

        - `type: optional "user_actor"`

          default: user_actor

        - `email_address: string`

          format: email

        - `ip_address: string`

        - `user_agent: string`

        - `user_id: string`

      - `UnauthenticatedUserActor object`

        - `type: optional "unauthenticated_user_actor"`

          default: unauthenticated_user_actor

        - `ip_address: string`

        - `user_agent: string`

        - `unauthenticated_email_address: optional string or null`

          format: email

      - `AnthropicActor object`

        - `type: optional "anthropic_actor"`

          default: anthropic_actor

        - `email_address: optional string or null`

          format: email

      - `SystemActor object`

        Automated background processing performed by Anthropic systems, acting
        without a user or customer credential.

        - `type: optional "system_actor"`

          default: system_actor

        - `service: optional string or null`

          Name of the automated process that performed the action, when known.

      - `AgentActor object`

        An agent acting under its own identity rather than a user's.

        - `type: optional "agent_actor"`

          default: agent_actor

        - `agent_id: string`

          The agent's ID, such as "cagt_01HX...".

      - `AdminAPIKeyActor object`

        - `type: optional "admin_api_key_actor"`

          default: admin_api_key_actor

        - `admin_api_key_id: string`

        - `ip_address: string`

        - `user_agent: string`

      - `ServiceAccountActor object`

        - `type: optional "service_account_actor"`

          default: service_account_actor

        - `ip_address: string`

        - `service_account_id: string`

        - `user_agent: string`

      - `ScimDirectorySyncActor object`

        - `type: optional "scim_directory_sync_actor"`

          default: scim_directory_sync_actor

        - `directory_id: string`

        - `workos_event_id: string`

        - `idp_connection_type: optional string or null`

      - `FederatedIdentityActor object`

        A federated external workload authenticated via a verified OIDC token.

        Carries the verified issuer, subject, and audience claims from the
        presented JWT.

        - `type: optional "federated_identity_actor"`

          default: federated_identity_actor

        - `issuer: string`

        - `subject: string`

        - `audience: optional array of string`

        - `ip_address: optional string or null`

        - `user_agent: optional string or null`

      - `FederatedActor object`

        An external identity asserted by a trusted provider — a cloud-provider
        gateway or a customer-registered federation issuer — acting without an
        Anthropic-provisioned account or service account.

        - `type: optional "federated_actor"`

          default: federated_actor

        - `provider: Aws or Azure or Gcp or Oidc`

          - `Aws object`

            Asserting party: the AWS account the organization is bound to.

            - `type: optional "aws"`

              default: aws

            - `account_id: string`

            - `signed_principal: string`

              The AWS-signed ARN of the IAM principal that requested the token.

          - `Azure object`

            Asserting party: the Azure subscription the organization is bound to.

            - `type: optional "azure"`

              default: azure

            - `subscription_id: string`

          - `Gcp object`

            Asserting party: the GCP project the organization is bound to.

            - `type: optional "gcp"`

              default: gcp

            - `project_number: string`

          - `Oidc object`

            Asserting party: a customer-registered OIDC federation issuer.

            - `type: optional "oidc"`

              default: oidc

            - `issuer: optional string or null`

              The federation issuer's URL. Null when the presented credential failed verification.

        - `ip_address: optional string or null`

        - `subject: optional string or null`

          The provider's verified identifier for the caller; its form depends on the provider.

        - `user_agent: optional string or null`

      - `AttestedDeviceActor object`

        An attested mobile device authenticated via Apple App Attest.

        - `type: optional "attested_device_actor"`

          default: attested_device_actor

        - `external_client_id: string`

        - `kid_hash: string`

        - `ip_address: optional string or null`

        - `user_agent: optional string or null`

    - `agent_id: string`

      The channel's Claude agent (cagt_...) the assignment was recorded against.

    - `slack_channel_id: string`

      The Slack channel the member managed, e.g. "C01ABC...".

    - `slack_team_id: string`

      The Slack workspace containing the channel, e.g. "T01ABC...".

    - `user_id: string`

      Tagged ID of the member whose assignment was removed.

    - `id: optional string`

      Unique identifier for the activity e.g. 'activity_abcd1234'

    - `created_at: optional string`

      When this activity occurred.

      format: date-time

    - `organization_id: optional string or null`

      Organization ID this activity is associated with

    - `organization_uuid: optional string or null`

      Organization UUID where the activity occurred. Null when the activity is not tied to an organization (for example, login and logout events or calls to the Compliance API).

  - `CcrCrossSessionMessageAccepted object`

    A message from one of a user's Claude Code cloud sessions was accepted into another of the same user's sessions that requires a trusted device. A cloud session has no device, so the server checked that the sending session requires a trusted device too. The message text is not recorded.

    - `type: optional "ccr_cross_session_message_accepted"`

      default: ccr_cross_session_message_accepted

    - `actor: APIActor or UserActor or UnauthenticatedUserActor or 9 more`

      - `APIActor object`

        - `type: optional "api_actor"`

          default: api_actor

        - `api_key_id: string`

        - `ip_address: string`

        - `user_agent: string`

      - `UserActor object`

        - `type: optional "user_actor"`

          default: user_actor

        - `email_address: string`

          format: email

        - `ip_address: string`

        - `user_agent: string`

        - `user_id: string`

      - `UnauthenticatedUserActor object`

        - `type: optional "unauthenticated_user_actor"`

          default: unauthenticated_user_actor

        - `ip_address: string`

        - `user_agent: string`

        - `unauthenticated_email_address: optional string or null`

          format: email

      - `AnthropicActor object`

        - `type: optional "anthropic_actor"`

          default: anthropic_actor

        - `email_address: optional string or null`

          format: email

      - `SystemActor object`

        Automated background processing performed by Anthropic systems, acting
        without a user or customer credential.

        - `type: optional "system_actor"`

          default: system_actor

        - `service: optional string or null`

          Name of the automated process that performed the action, when known.

      - `AgentActor object`

        An agent acting under its own identity rather than a user's.

        - `type: optional "agent_actor"`

          default: agent_actor

        - `agent_id: string`

          The agent's ID, such as "cagt_01HX...".

      - `AdminAPIKeyActor object`

        - `type: optional "admin_api_key_actor"`

          default: admin_api_key_actor

        - `admin_api_key_id: string`

        - `ip_address: string`

        - `user_agent: string`

      - `ServiceAccountActor object`

        - `type: optional "service_account_actor"`

          default: service_account_actor

        - `ip_address: string`

        - `service_account_id: string`

        - `user_agent: string`

      - `ScimDirectorySyncActor object`

        - `type: optional "scim_directory_sync_actor"`

          default: scim_directory_sync_actor

        - `directory_id: string`

        - `workos_event_id: string`

        - `idp_connection_type: optional string or null`

      - `FederatedIdentityActor object`

        A federated external workload authenticated via a verified OIDC token.

        Carries the verified issuer, subject, and audience claims from the
        presented JWT.

        - `type: optional "federated_identity_actor"`

          default: federated_identity_actor

        - `issuer: string`

        - `subject: string`

        - `audience: optional array of string`

        - `ip_address: optional string or null`

        - `user_agent: optional string or null`

      - `FederatedActor object`

        An external identity asserted by a trusted provider — a cloud-provider
        gateway or a customer-registered federation issuer — acting without an
        Anthropic-provisioned account or service account.

        - `type: optional "federated_actor"`

          default: federated_actor

        - `provider: Aws or Azure or Gcp or Oidc`

          - `Aws object`

            Asserting party: the AWS account the organization is bound to.

            - `type: optional "aws"`

              default: aws

            - `account_id: string`

            - `signed_principal: string`

              The AWS-signed ARN of the IAM principal that requested the token.

          - `Azure object`

            Asserting party: the Azure subscription the organization is bound to.

            - `type: optional "azure"`

              default: azure

            - `subscription_id: string`

          - `Gcp object`

            Asserting party: the GCP project the organization is bound to.

            - `type: optional "gcp"`

              default: gcp

            - `project_number: string`

          - `Oidc object`

            Asserting party: a customer-registered OIDC federation issuer.

            - `type: optional "oidc"`

              default: oidc

            - `issuer: optional string or null`

              The federation issuer's URL. Null when the presented credential failed verification.

        - `ip_address: optional string or null`

        - `subject: optional string or null`

          The provider's verified identifier for the caller; its form depends on the provider.

        - `user_agent: optional string or null`

      - `AttestedDeviceActor object`

        An attested mobile device authenticated via Apple App Attest.

        - `type: optional "attested_device_actor"`

          default: attested_device_actor

        - `external_client_id: string`

        - `kid_hash: string`

        - `ip_address: optional string or null`

        - `user_agent: optional string or null`

    - `message_id: string`

      The message as it appears in the receiving session's transcript, e.g. "csev_01HX...".

    - `sender_session_id: string`

      The session that sent the message, e.g. "cse_01HX...".

    - `target_session_id: string`

      The session that received the message, e.g. "cse_01HX...".

    - `id: optional string`

      Unique identifier for the activity e.g. 'activity_abcd1234'

    - `created_at: optional string`

      When this activity occurred.

      format: date-time

    - `organization_id: optional string or null`

      Organization ID this activity is associated with

    - `organization_uuid: optional string or null`

      Organization UUID where the activity occurred. Null when the activity is not tied to an organization (for example, login and logout events or calls to the Compliance API).

  - `CcrRoleChannelAssignmentDeleted object`

    CcrRoleChannelAssignmentDeleted is emitted when an org owner/admin removes an RBAC role's channel assignment row (the role reverts to granting zero channels).

    - `type: optional "ccr_role_channel_assignment_deleted"`

      default: ccr_role_channel_assignment_deleted

    - `actor: APIActor or UserActor or UnauthenticatedUserActor or 9 more`

      - `APIActor object`

        - `type: optional "api_actor"`

          default: api_actor

        - `api_key_id: string`

        - `ip_address: string`

        - `user_agent: string`

      - `UserActor object`

        - `type: optional "user_actor"`

          default: user_actor

        - `email_address: string`

          format: email

        - `ip_address: string`

        - `user_agent: string`

        - `user_id: string`

      - `UnauthenticatedUserActor object`

        - `type: optional "unauthenticated_user_actor"`

          default: unauthenticated_user_actor

        - `ip_address: string`

        - `user_agent: string`

        - `unauthenticated_email_address: optional string or null`

          format: email

      - `AnthropicActor object`

        - `type: optional "anthropic_actor"`

          default: anthropic_actor

        - `email_address: optional string or null`

          format: email

      - `SystemActor object`

        Automated background processing performed by Anthropic systems, acting
        without a user or customer credential.

        - `type: optional "system_actor"`

          default: system_actor

        - `service: optional string or null`

          Name of the automated process that performed the action, when known.

      - `AgentActor object`

        An agent acting under its own identity rather than a user's.

        - `type: optional "agent_actor"`

          default: agent_actor

        - `agent_id: string`

          The agent's ID, such as "cagt_01HX...".

      - `AdminAPIKeyActor object`

        - `type: optional "admin_api_key_actor"`

          default: admin_api_key_actor

        - `admin_api_key_id: string`

        - `ip_address: string`

        - `user_agent: string`

      - `ServiceAccountActor object`

        - `type: optional "service_account_actor"`

          default: service_account_actor

        - `ip_address: string`

        - `service_account_id: string`

        - `user_agent: string`

      - `ScimDirectorySyncActor object`

        - `type: optional "scim_directory_sync_actor"`

          default: scim_directory_sync_actor

        - `directory_id: string`

        - `workos_event_id: string`

        - `idp_connection_type: optional string or null`

      - `FederatedIdentityActor object`

        A federated external workload authenticated via a verified OIDC token.

        Carries the verified issuer, subject, and audience claims from the
        presented JWT.

        - `type: optional "federated_identity_actor"`

          default: federated_identity_actor

        - `issuer: string`

        - `subject: string`

        - `audience: optional array of string`

        - `ip_address: optional string or null`

        - `user_agent: optional string or null`

      - `FederatedActor object`

        An external identity asserted by a trusted provider — a cloud-provider
        gateway or a customer-registered federation issuer — acting without an
        Anthropic-provisioned account or service account.

        - `type: optional "federated_actor"`

          default: federated_actor

        - `provider: Aws or Azure or Gcp or Oidc`

          - `Aws object`

            Asserting party: the AWS account the organization is bound to.

            - `type: optional "aws"`

              default: aws

            - `account_id: string`

            - `signed_principal: string`

              The AWS-signed ARN of the IAM principal that requested the token.

          - `Azure object`

            Asserting party: the Azure subscription the organization is bound to.

            - `type: optional "azure"`

              default: azure

            - `subscription_id: string`

          - `Gcp object`

            Asserting party: the GCP project the organization is bound to.

            - `type: optional "gcp"`

              default: gcp

            - `project_number: string`

          - `Oidc object`

            Asserting party: a customer-registered OIDC federation issuer.

            - `type: optional "oidc"`

              default: oidc

            - `issuer: optional string or null`

              The federation issuer's URL. Null when the presented credential failed verification.

        - `ip_address: optional string or null`

        - `subject: optional string or null`

          The provider's verified identifier for the caller; its form depends on the provider.

        - `user_agent: optional string or null`

      - `AttestedDeviceActor object`

        An attested mobile device authenticated via Apple App Attest.

        - `type: optional "attested_device_actor"`

          default: attested_device_actor

        - `external_client_id: string`

        - `kid_hash: string`

        - `ip_address: optional string or null`

        - `user_agent: optional string or null`

    - `previous_channel_count: number`

      Number of (team, channel) pairs the role was assigned before deletion.

    - `role_id: string`

      Tagged ID of the role whose channel assignment was removed.

    - `id: optional string`

      Unique identifier for the activity e.g. 'activity_abcd1234'

    - `created_at: optional string`

      When this activity occurred.

      format: date-time

    - `organization_id: optional string or null`

      Organization ID this activity is associated with

    - `organization_uuid: optional string or null`

      Organization UUID where the activity occurred. Null when the activity is not tied to an organization (for example, login and logout events or calls to the Compliance API).

  - `CcrRoleChannelAssignmentUpdated object`

    CcrRoleChannelAssignmentUpdated is emitted when an org owner/admin sets or replaces the list of Slack channels an RBAC role's holders may configure via the delegated Claude-in-Slack channel-manage surface.

    - `type: optional "ccr_role_channel_assignment_updated"`

      default: ccr_role_channel_assignment_updated

    - `actor: APIActor or UserActor or UnauthenticatedUserActor or 9 more`

      - `APIActor object`

        - `type: optional "api_actor"`

          default: api_actor

        - `api_key_id: string`

        - `ip_address: string`

        - `user_agent: string`

      - `UserActor object`

        - `type: optional "user_actor"`

          default: user_actor

        - `email_address: string`

          format: email

        - `ip_address: string`

        - `user_agent: string`

        - `user_id: string`

      - `UnauthenticatedUserActor object`

        - `type: optional "unauthenticated_user_actor"`

          default: unauthenticated_user_actor

        - `ip_address: string`

        - `user_agent: string`

        - `unauthenticated_email_address: optional string or null`

          format: email

      - `AnthropicActor object`

        - `type: optional "anthropic_actor"`

          default: anthropic_actor

        - `email_address: optional string or null`

          format: email

      - `SystemActor object`

        Automated background processing performed by Anthropic systems, acting
        without a user or customer credential.

        - `type: optional "system_actor"`

          default: system_actor

        - `service: optional string or null`

          Name of the automated process that performed the action, when known.

      - `AgentActor object`

        An agent acting under its own identity rather than a user's.

        - `type: optional "agent_actor"`

          default: agent_actor

        - `agent_id: string`

          The agent's ID, such as "cagt_01HX...".

      - `AdminAPIKeyActor object`

        - `type: optional "admin_api_key_actor"`

          default: admin_api_key_actor

        - `admin_api_key_id: string`

        - `ip_address: string`

        - `user_agent: string`

      - `ServiceAccountActor object`

        - `type: optional "service_account_actor"`

          default: service_account_actor

        - `ip_address: string`

        - `service_account_id: string`

        - `user_agent: string`

      - `ScimDirectorySyncActor object`

        - `type: optional "scim_directory_sync_actor"`

          default: scim_directory_sync_actor

        - `directory_id: string`

        - `workos_event_id: string`

        - `idp_connection_type: optional string or null`

      - `FederatedIdentityActor object`

        A federated external workload authenticated via a verified OIDC token.

        Carries the verified issuer, subject, and audience claims from the
        presented JWT.

        - `type: optional "federated_identity_actor"`

          default: federated_identity_actor

        - `issuer: string`

        - `subject: string`

        - `audience: optional array of string`

        - `ip_address: optional string or null`

        - `user_agent: optional string or null`

      - `FederatedActor object`

        An external identity asserted by a trusted provider — a cloud-provider
        gateway or a customer-registered federation issuer — acting without an
        Anthropic-provisioned account or service account.

        - `type: optional "federated_actor"`

          default: federated_actor

        - `provider: Aws or Azure or Gcp or Oidc`

          - `Aws object`

            Asserting party: the AWS account the organization is bound to.

            - `type: optional "aws"`

              default: aws

            - `account_id: string`

            - `signed_principal: string`

              The AWS-signed ARN of the IAM principal that requested the token.

          - `Azure object`

            Asserting party: the Azure subscription the organization is bound to.

            - `type: optional "azure"`

              default: azure

            - `subscription_id: string`

          - `Gcp object`

            Asserting party: the GCP project the organization is bound to.

            - `type: optional "gcp"`

              default: gcp

            - `project_number: string`

          - `Oidc object`

            Asserting party: a customer-registered OIDC federation issuer.

            - `type: optional "oidc"`

              default: oidc

            - `issuer: optional string or null`

              The federation issuer's URL. Null when the presented credential failed verification.

        - `ip_address: optional string or null`

        - `subject: optional string or null`

          The provider's verified identifier for the caller; its form depends on the provider.

        - `user_agent: optional string or null`

      - `AttestedDeviceActor object`

        An attested mobile device authenticated via Apple App Attest.

        - `type: optional "attested_device_actor"`

          default: attested_device_actor

        - `external_client_id: string`

        - `kid_hash: string`

        - `ip_address: optional string or null`

        - `user_agent: optional string or null`

    - `channel_count: number`

      Number of channels assigned after the write.

    - `previous_channel_count: number`

      Number of channels assigned before the write.

    - `role_id: string`

      Tagged ID of the role whose channel assignment was written.

    - `id: optional string`

      Unique identifier for the activity e.g. 'activity_abcd1234'

    - `agent_ids: optional array of string`

      The channel-silo agents (cagt_...) assigned after the write. Capped at 100 entries; channel_count carries the uncapped total.

    - `created_at: optional string`

      When this activity occurred.

      format: date-time

    - `organization_id: optional string or null`

      Organization ID this activity is associated with

    - `organization_uuid: optional string or null`

      Organization UUID where the activity occurred. Null when the activity is not tied to an organization (for example, login and logout events or calls to the Compliance API).

  - `CcrRoutineTagsUpdated object`

    The tags on a Claude Code routine (also called a scheduled task in the apps) were changed: a value was set or changed for some tag keys, or removed for others.

    - `type: optional "ccr_routine_tags_updated"`

      default: ccr_routine_tags_updated

    - `actor: APIActor or UserActor or UnauthenticatedUserActor or 9 more`

      - `APIActor object`

        - `type: optional "api_actor"`

          default: api_actor

        - `api_key_id: string`

        - `ip_address: string`

        - `user_agent: string`

      - `UserActor object`

        - `type: optional "user_actor"`

          default: user_actor

        - `email_address: string`

          format: email

        - `ip_address: string`

        - `user_agent: string`

        - `user_id: string`

      - `UnauthenticatedUserActor object`

        - `type: optional "unauthenticated_user_actor"`

          default: unauthenticated_user_actor

        - `ip_address: string`

        - `user_agent: string`

        - `unauthenticated_email_address: optional string or null`

          format: email

      - `AnthropicActor object`

        - `type: optional "anthropic_actor"`

          default: anthropic_actor

        - `email_address: optional string or null`

          format: email

      - `SystemActor object`

        Automated background processing performed by Anthropic systems, acting
        without a user or customer credential.

        - `type: optional "system_actor"`

          default: system_actor

        - `service: optional string or null`

          Name of the automated process that performed the action, when known.

      - `AgentActor object`

        An agent acting under its own identity rather than a user's.

        - `type: optional "agent_actor"`

          default: agent_actor

        - `agent_id: string`

          The agent's ID, such as "cagt_01HX...".

      - `AdminAPIKeyActor object`

        - `type: optional "admin_api_key_actor"`

          default: admin_api_key_actor

        - `admin_api_key_id: string`

        - `ip_address: string`

        - `user_agent: string`

      - `ServiceAccountActor object`

        - `type: optional "service_account_actor"`

          default: service_account_actor

        - `ip_address: string`

        - `service_account_id: string`

        - `user_agent: string`

      - `ScimDirectorySyncActor object`

        - `type: optional "scim_directory_sync_actor"`

          default: scim_directory_sync_actor

        - `directory_id: string`

        - `workos_event_id: string`

        - `idp_connection_type: optional string or null`

      - `FederatedIdentityActor object`

        A federated external workload authenticated via a verified OIDC token.

        Carries the verified issuer, subject, and audience claims from the
        presented JWT.

        - `type: optional "federated_identity_actor"`

          default: federated_identity_actor

        - `issuer: string`

        - `subject: string`

        - `audience: optional array of string`

        - `ip_address: optional string or null`

        - `user_agent: optional string or null`

      - `FederatedActor object`

        An external identity asserted by a trusted provider — a cloud-provider
        gateway or a customer-registered federation issuer — acting without an
        Anthropic-provisioned account or service account.

        - `type: optional "federated_actor"`

          default: federated_actor

        - `provider: Aws or Azure or Gcp or Oidc`

          - `Aws object`

            Asserting party: the AWS account the organization is bound to.

            - `type: optional "aws"`

              default: aws

            - `account_id: string`

            - `signed_principal: string`

              The AWS-signed ARN of the IAM principal that requested the token.

          - `Azure object`

            Asserting party: the Azure subscription the organization is bound to.

            - `type: optional "azure"`

              default: azure

            - `subscription_id: string`

          - `Gcp object`

            Asserting party: the GCP project the organization is bound to.

            - `type: optional "gcp"`

              default: gcp

            - `project_number: string`

          - `Oidc object`

            Asserting party: a customer-registered OIDC federation issuer.

            - `type: optional "oidc"`

              default: oidc

            - `issuer: optional string or null`

              The federation issuer's URL. Null when the presented credential failed verification.

        - `ip_address: optional string or null`

        - `subject: optional string or null`

          The provider's verified identifier for the caller; its form depends on the provider.

        - `user_agent: optional string or null`

      - `AttestedDeviceActor object`

        An attested mobile device authenticated via Apple App Attest.

        - `type: optional "attested_device_actor"`

          default: attested_device_actor

        - `external_client_id: string`

        - `kid_hash: string`

        - `ip_address: optional string or null`

        - `user_agent: optional string or null`

    - `scheduled_task_id: string`

      The routine, e.g. "trig_01HX...".

    - `id: optional string`

      Unique identifier for the activity e.g. 'activity_abcd1234'

    - `created_at: optional string`

      When this activity occurred.

      format: date-time

    - `organization_id: optional string or null`

      Organization ID this activity is associated with

    - `organization_uuid: optional string or null`

      Organization UUID where the activity occurred. Null when the activity is not tied to an organization (for example, login and logout events or calls to the Compliance API).

    - `removed_claude_project_tag_key_ids: optional array of string`

      Tagged IDs of the tag keys whose value was removed from the routine.

    - `set_claude_project_tag_key_ids: optional array of string`

      Tagged IDs of the tag keys whose value on the routine was set or changed.

  - `CcrSessionCreated object`

    A Claude Code session was created. A session is one coding interaction with Claude.

    - `type: optional "ccr_session_created"`

      default: ccr_session_created

    - `actor: APIActor or UserActor or UnauthenticatedUserActor or 9 more`

      - `APIActor object`

        - `type: optional "api_actor"`

          default: api_actor

        - `api_key_id: string`

        - `ip_address: string`

        - `user_agent: string`

      - `UserActor object`

        - `type: optional "user_actor"`

          default: user_actor

        - `email_address: string`

          format: email

        - `ip_address: string`

        - `user_agent: string`

        - `user_id: string`

      - `UnauthenticatedUserActor object`

        - `type: optional "unauthenticated_user_actor"`

          default: unauthenticated_user_actor

        - `ip_address: string`

        - `user_agent: string`

        - `unauthenticated_email_address: optional string or null`

          format: email

      - `AnthropicActor object`

        - `type: optional "anthropic_actor"`

          default: anthropic_actor

        - `email_address: optional string or null`

          format: email

      - `SystemActor object`

        Automated background processing performed by Anthropic systems, acting
        without a user or customer credential.

        - `type: optional "system_actor"`

          default: system_actor

        - `service: optional string or null`

          Name of the automated process that performed the action, when known.

      - `AgentActor object`

        An agent acting under its own identity rather than a user's.

        - `type: optional "agent_actor"`

          default: agent_actor

        - `agent_id: string`

          The agent's ID, such as "cagt_01HX...".

      - `AdminAPIKeyActor object`

        - `type: optional "admin_api_key_actor"`

          default: admin_api_key_actor

        - `admin_api_key_id: string`

        - `ip_address: string`

        - `user_agent: string`

      - `ServiceAccountActor object`

        - `type: optional "service_account_actor"`

          default: service_account_actor

        - `ip_address: string`

        - `service_account_id: string`

        - `user_agent: string`

      - `ScimDirectorySyncActor object`

        - `type: optional "scim_directory_sync_actor"`

          default: scim_directory_sync_actor

        - `directory_id: string`

        - `workos_event_id: string`

        - `idp_connection_type: optional string or null`

      - `FederatedIdentityActor object`

        A federated external workload authenticated via a verified OIDC token.

        Carries the verified issuer, subject, and audience claims from the
        presented JWT.

        - `type: optional "federated_identity_actor"`

          default: federated_identity_actor

        - `issuer: string`

        - `subject: string`

        - `audience: optional array of string`

        - `ip_address: optional string or null`

        - `user_agent: optional string or null`

      - `FederatedActor object`

        An external identity asserted by a trusted provider — a cloud-provider
        gateway or a customer-registered federation issuer — acting without an
        Anthropic-provisioned account or service account.

        - `type: optional "federated_actor"`

          default: federated_actor

        - `provider: Aws or Azure or Gcp or Oidc`

          - `Aws object`

            Asserting party: the AWS account the organization is bound to.

            - `type: optional "aws"`

              default: aws

            - `account_id: string`

            - `signed_principal: string`

              The AWS-signed ARN of the IAM principal that requested the token.

          - `Azure object`

            Asserting party: the Azure subscription the organization is bound to.

            - `type: optional "azure"`

              default: azure

            - `subscription_id: string`

          - `Gcp object`

            Asserting party: the GCP project the organization is bound to.

            - `type: optional "gcp"`

              default: gcp

            - `project_number: string`

          - `Oidc object`

            Asserting party: a customer-registered OIDC federation issuer.

            - `type: optional "oidc"`

              default: oidc

            - `issuer: optional string or null`

              The federation issuer's URL. Null when the presented credential failed verification.

        - `ip_address: optional string or null`

        - `subject: optional string or null`

          The provider's verified identifier for the caller; its form depends on the provider.

        - `user_agent: optional string or null`

      - `AttestedDeviceActor object`

        An attested mobile device authenticated via Apple App Attest.

        - `type: optional "attested_device_actor"`

          default: attested_device_actor

        - `external_client_id: string`

        - `kid_hash: string`

        - `ip_address: optional string or null`

        - `user_agent: optional string or null`

    - `session_id: string`

      The session that was created, e.g. "cse_01HX...".

    - `id: optional string`

      Unique identifier for the activity e.g. 'activity_abcd1234'

    - `agent_id: optional string or null`

      The Claude Code agent attached to the session, e.g. "cagt_01HX...". Omitted when the session was created without an agent.

    - `claude_project_id: optional string or null`

      The Claude project named when the session was created, e.g. "claude_proj_01HX...". Omitted when none was named then.

    - `created_at: optional string`

      When this activity occurred.

      format: date-time

    - `organization_id: optional string or null`

      Organization ID this activity is associated with

    - `organization_uuid: optional string or null`

      Organization UUID where the activity occurred. Null when the activity is not tied to an organization (for example, login and logout events or calls to the Compliance API).

    - `runner_pool_id: optional string or null`

      The self-hosted runner pool the session was created on, e.g. "ccpool_01HX...". Null when the session was not created on a self-hosted runner pool, when its pool is not known, and on events recorded before this field was introduced.

  - `CcrSessionDeleted object`

    A Claude Code session was deleted.

    - `type: optional "ccr_session_deleted"`

      default: ccr_session_deleted

    - `actor: APIActor or UserActor or UnauthenticatedUserActor or 9 more`

      - `APIActor object`

        - `type: optional "api_actor"`

          default: api_actor

        - `api_key_id: string`

        - `ip_address: string`

        - `user_agent: string`

      - `UserActor object`

        - `type: optional "user_actor"`

          default: user_actor

        - `email_address: string`

          format: email

        - `ip_address: string`

        - `user_agent: string`

        - `user_id: string`

      - `UnauthenticatedUserActor object`

        - `type: optional "unauthenticated_user_actor"`

          default: unauthenticated_user_actor

        - `ip_address: string`

        - `user_agent: string`

        - `unauthenticated_email_address: optional string or null`

          format: email

      - `AnthropicActor object`

        - `type: optional "anthropic_actor"`

          default: anthropic_actor

        - `email_address: optional string or null`

          format: email

      - `SystemActor object`

        Automated background processing performed by Anthropic systems, acting
        without a user or customer credential.

        - `type: optional "system_actor"`

          default: system_actor

        - `service: optional string or null`

          Name of the automated process that performed the action, when known.

      - `AgentActor object`

        An agent acting under its own identity rather than a user's.

        - `type: optional "agent_actor"`

          default: agent_actor

        - `agent_id: string`

          The agent's ID, such as "cagt_01HX...".

      - `AdminAPIKeyActor object`

        - `type: optional "admin_api_key_actor"`

          default: admin_api_key_actor

        - `admin_api_key_id: string`

        - `ip_address: string`

        - `user_agent: string`

      - `ServiceAccountActor object`

        - `type: optional "service_account_actor"`

          default: service_account_actor

        - `ip_address: string`

        - `service_account_id: string`

        - `user_agent: string`

      - `ScimDirectorySyncActor object`

        - `type: optional "scim_directory_sync_actor"`

          default: scim_directory_sync_actor

        - `directory_id: string`

        - `workos_event_id: string`

        - `idp_connection_type: optional string or null`

      - `FederatedIdentityActor object`

        A federated external workload authenticated via a verified OIDC token.

        Carries the verified issuer, subject, and audience claims from the
        presented JWT.

        - `type: optional "federated_identity_actor"`

          default: federated_identity_actor

        - `issuer: string`

        - `subject: string`

        - `audience: optional array of string`

        - `ip_address: optional string or null`

        - `user_agent: optional string or null`

      - `FederatedActor object`

        An external identity asserted by a trusted provider — a cloud-provider
        gateway or a customer-registered federation issuer — acting without an
        Anthropic-provisioned account or service account.

        - `type: optional "federated_actor"`

          default: federated_actor

        - `provider: Aws or Azure or Gcp or Oidc`

          - `Aws object`

            Asserting party: the AWS account the organization is bound to.

            - `type: optional "aws"`

              default: aws

            - `account_id: string`

            - `signed_principal: string`

              The AWS-signed ARN of the IAM principal that requested the token.

          - `Azure object`

            Asserting party: the Azure subscription the organization is bound to.

            - `type: optional "azure"`

              default: azure

            - `subscription_id: string`

          - `Gcp object`

            Asserting party: the GCP project the organization is bound to.

            - `type: optional "gcp"`

              default: gcp

            - `project_number: string`

          - `Oidc object`

            Asserting party: a customer-registered OIDC federation issuer.

            - `type: optional "oidc"`

              default: oidc

            - `issuer: optional string or null`

              The federation issuer's URL. Null when the presented credential failed verification.

        - `ip_address: optional string or null`

        - `subject: optional string or null`

          The provider's verified identifier for the caller; its form depends on the provider.

        - `user_agent: optional string or null`

      - `AttestedDeviceActor object`

        An attested mobile device authenticated via Apple App Attest.

        - `type: optional "attested_device_actor"`

          default: attested_device_actor

        - `external_client_id: string`

        - `kid_hash: string`

        - `ip_address: optional string or null`

        - `user_agent: optional string or null`

    - `session_id: string`

      The session that was deleted, e.g. "cse_01HX...".

    - `id: optional string`

      Unique identifier for the activity e.g. 'activity_abcd1234'

    - `created_at: optional string`

      When this activity occurred.

      format: date-time

    - `organization_id: optional string or null`

      Organization ID this activity is associated with

    - `organization_uuid: optional string or null`

      Organization UUID where the activity occurred. Null when the activity is not tied to an organization (for example, login and logout events or calls to the Compliance API).

    - `runner_pool_id: optional string or null`

      The self-hosted runner pool the session was on when it was deleted, e.g. "ccpool_01HX...". Null when the session was not on a self-hosted runner pool, when its pool is not known, and on events recorded before this field was introduced.

  - `CcrSessionFeedbackSubmitted object`

    A user sent feedback on a Claude Code session to Anthropic with part of the session's transcript, or with the ID of a model response in it; not every such report produces this activity.

    - `type: optional "ccr_session_feedback_submitted"`

      default: ccr_session_feedback_submitted

    - `actor: APIActor or UserActor or UnauthenticatedUserActor or 9 more`

      - `APIActor object`

        - `type: optional "api_actor"`

          default: api_actor

        - `api_key_id: string`

        - `ip_address: string`

        - `user_agent: string`

      - `UserActor object`

        - `type: optional "user_actor"`

          default: user_actor

        - `email_address: string`

          format: email

        - `ip_address: string`

        - `user_agent: string`

        - `user_id: string`

      - `UnauthenticatedUserActor object`

        - `type: optional "unauthenticated_user_actor"`

          default: unauthenticated_user_actor

        - `ip_address: string`

        - `user_agent: string`

        - `unauthenticated_email_address: optional string or null`

          format: email

      - `AnthropicActor object`

        - `type: optional "anthropic_actor"`

          default: anthropic_actor

        - `email_address: optional string or null`

          format: email

      - `SystemActor object`

        Automated background processing performed by Anthropic systems, acting
        without a user or customer credential.

        - `type: optional "system_actor"`

          default: system_actor

        - `service: optional string or null`

          Name of the automated process that performed the action, when known.

      - `AgentActor object`

        An agent acting under its own identity rather than a user's.

        - `type: optional "agent_actor"`

          default: agent_actor

        - `agent_id: string`

          The agent's ID, such as "cagt_01HX...".

      - `AdminAPIKeyActor object`

        - `type: optional "admin_api_key_actor"`

          default: admin_api_key_actor

        - `admin_api_key_id: string`

        - `ip_address: string`

        - `user_agent: string`

      - `ServiceAccountActor object`

        - `type: optional "service_account_actor"`

          default: service_account_actor

        - `ip_address: string`

        - `service_account_id: string`

        - `user_agent: string`

      - `ScimDirectorySyncActor object`

        - `type: optional "scim_directory_sync_actor"`

          default: scim_directory_sync_actor

        - `directory_id: string`

        - `workos_event_id: string`

        - `idp_connection_type: optional string or null`

      - `FederatedIdentityActor object`

        A federated external workload authenticated via a verified OIDC token.

        Carries the verified issuer, subject, and audience claims from the
        presented JWT.

        - `type: optional "federated_identity_actor"`

          default: federated_identity_actor

        - `issuer: string`

        - `subject: string`

        - `audience: optional array of string`

        - `ip_address: optional string or null`

        - `user_agent: optional string or null`

      - `FederatedActor object`

        An external identity asserted by a trusted provider — a cloud-provider
        gateway or a customer-registered federation issuer — acting without an
        Anthropic-provisioned account or service account.

        - `type: optional "federated_actor"`

          default: federated_actor

        - `provider: Aws or Azure or Gcp or Oidc`

          - `Aws object`

            Asserting party: the AWS account the organization is bound to.

            - `type: optional "aws"`

              default: aws

            - `account_id: string`

            - `signed_principal: string`

              The AWS-signed ARN of the IAM principal that requested the token.

          - `Azure object`

            Asserting party: the Azure subscription the organization is bound to.

            - `type: optional "azure"`

              default: azure

            - `subscription_id: string`

          - `Gcp object`

            Asserting party: the GCP project the organization is bound to.

            - `type: optional "gcp"`

              default: gcp

            - `project_number: string`

          - `Oidc object`

            Asserting party: a customer-registered OIDC federation issuer.

            - `type: optional "oidc"`

              default: oidc

            - `issuer: optional string or null`

              The federation issuer's URL. Null when the presented credential failed verification.

        - `ip_address: optional string or null`

        - `subject: optional string or null`

          The provider's verified identifier for the caller; its form depends on the provider.

        - `user_agent: optional string or null`

      - `AttestedDeviceActor object`

        An attested mobile device authenticated via Apple App Attest.

        - `type: optional "attested_device_actor"`

          default: attested_device_actor

        - `external_client_id: string`

        - `kid_hash: string`

        - `ip_address: optional string or null`

        - `user_agent: optional string or null`

    - `session_id: string`

      The session that the feedback is about, e.g. "cse_01HX...".

    - `id: optional string`

      Unique identifier for the activity e.g. 'activity_abcd1234'

    - `created_at: optional string`

      When this activity occurred.

      format: date-time

    - `organization_id: optional string or null`

      Organization ID this activity is associated with

    - `organization_uuid: optional string or null`

      Organization UUID where the activity occurred. Null when the activity is not tied to an organization (for example, login and logout events or calls to the Compliance API).

  - `CcrSessionFileAdded object`

    A user added a file to a Claude Code session; not every file added to a session produces this activity.

    - `type: optional "ccr_session_file_added"`

      default: ccr_session_file_added

    - `actor: APIActor or UserActor or UnauthenticatedUserActor or 9 more`

      - `APIActor object`

        - `type: optional "api_actor"`

          default: api_actor

        - `api_key_id: string`

        - `ip_address: string`

        - `user_agent: string`

      - `UserActor object`

        - `type: optional "user_actor"`

          default: user_actor

        - `email_address: string`

          format: email

        - `ip_address: string`

        - `user_agent: string`

        - `user_id: string`

      - `UnauthenticatedUserActor object`

        - `type: optional "unauthenticated_user_actor"`

          default: unauthenticated_user_actor

        - `ip_address: string`

        - `user_agent: string`

        - `unauthenticated_email_address: optional string or null`

          format: email

      - `AnthropicActor object`

        - `type: optional "anthropic_actor"`

          default: anthropic_actor

        - `email_address: optional string or null`

          format: email

      - `SystemActor object`

        Automated background processing performed by Anthropic systems, acting
        without a user or customer credential.

        - `type: optional "system_actor"`

          default: system_actor

        - `service: optional string or null`

          Name of the automated process that performed the action, when known.

      - `AgentActor object`

        An agent acting under its own identity rather than a user's.

        - `type: optional "agent_actor"`

          default: agent_actor

        - `agent_id: string`

          The agent's ID, such as "cagt_01HX...".

      - `AdminAPIKeyActor object`

        - `type: optional "admin_api_key_actor"`

          default: admin_api_key_actor

        - `admin_api_key_id: string`

        - `ip_address: string`

        - `user_agent: string`

      - `ServiceAccountActor object`

        - `type: optional "service_account_actor"`

          default: service_account_actor

        - `ip_address: string`

        - `service_account_id: string`

        - `user_agent: string`

      - `ScimDirectorySyncActor object`

        - `type: optional "scim_directory_sync_actor"`

          default: scim_directory_sync_actor

        - `directory_id: string`

        - `workos_event_id: string`

        - `idp_connection_type: optional string or null`

      - `FederatedIdentityActor object`

        A federated external workload authenticated via a verified OIDC token.

        Carries the verified issuer, subject, and audience claims from the
        presented JWT.

        - `type: optional "federated_identity_actor"`

          default: federated_identity_actor

        - `issuer: string`

        - `subject: string`

        - `audience: optional array of string`

        - `ip_address: optional string or null`

        - `user_agent: optional string or null`

      - `FederatedActor object`

        An external identity asserted by a trusted provider — a cloud-provider
        gateway or a customer-registered federation issuer — acting without an
        Anthropic-provisioned account or service account.

        - `type: optional "federated_actor"`

          default: federated_actor

        - `provider: Aws or Azure or Gcp or Oidc`

          - `Aws object`

            Asserting party: the AWS account the organization is bound to.

            - `type: optional "aws"`

              default: aws

            - `account_id: string`

            - `signed_principal: string`

              The AWS-signed ARN of the IAM principal that requested the token.

          - `Azure object`

            Asserting party: the Azure subscription the organization is bound to.

            - `type: optional "azure"`

              default: azure

            - `subscription_id: string`

          - `Gcp object`

            Asserting party: the GCP project the organization is bound to.

            - `type: optional "gcp"`

              default: gcp

            - `project_number: string`

          - `Oidc object`

            Asserting party: a customer-registered OIDC federation issuer.

            - `type: optional "oidc"`

              default: oidc

            - `issuer: optional string or null`

              The federation issuer's URL. Null when the presented credential failed verification.

        - `ip_address: optional string or null`

        - `subject: optional string or null`

          The provider's verified identifier for the caller; its form depends on the provider.

        - `user_agent: optional string or null`

      - `AttestedDeviceActor object`

        An attested mobile device authenticated via Apple App Attest.

        - `type: optional "attested_device_actor"`

          default: attested_device_actor

        - `external_client_id: string`

        - `kid_hash: string`

        - `ip_address: optional string or null`

        - `user_agent: optional string or null`

    - `session_id: string`

      The session that the file was added to, e.g. "cse_01HX...".

    - `id: optional string`

      Unique identifier for the activity e.g. 'activity_abcd1234'

    - `created_at: optional string`

      When this activity occurred.

      format: date-time

    - `file_id: optional string or null`

      The Files API file that was added, e.g. "file_01HX...". The platform_file_uploaded activity for this file carries the same ID. Omitted when the file was not uploaded through the Files API.

    - `organization_id: optional string or null`

      Organization ID this activity is associated with

    - `organization_uuid: optional string or null`

      Organization UUID where the activity occurred. Null when the activity is not tied to an organization (for example, login and logout events or calls to the Compliance API).

    - `size_bytes: optional number or null`

      Size of the file in bytes. Omitted if it is not known.

  - `CcrSessionTagsUpdated object`

    The tags on a Claude Code session were changed: a value was set or changed for some tag keys, or removed for others.

    - `type: optional "ccr_session_tags_updated"`

      default: ccr_session_tags_updated

    - `actor: APIActor or UserActor or UnauthenticatedUserActor or 9 more`

      - `APIActor object`

        - `type: optional "api_actor"`

          default: api_actor

        - `api_key_id: string`

        - `ip_address: string`

        - `user_agent: string`

      - `UserActor object`

        - `type: optional "user_actor"`

          default: user_actor

        - `email_address: string`

          format: email

        - `ip_address: string`

        - `user_agent: string`

        - `user_id: string`

      - `UnauthenticatedUserActor object`

        - `type: optional "unauthenticated_user_actor"`

          default: unauthenticated_user_actor

        - `ip_address: string`

        - `user_agent: string`

        - `unauthenticated_email_address: optional string or null`

          format: email

      - `AnthropicActor object`

        - `type: optional "anthropic_actor"`

          default: anthropic_actor

        - `email_address: optional string or null`

          format: email

      - `SystemActor object`

        Automated background processing performed by Anthropic systems, acting
        without a user or customer credential.

        - `type: optional "system_actor"`

          default: system_actor

        - `service: optional string or null`

          Name of the automated process that performed the action, when known.

      - `AgentActor object`

        An agent acting under its own identity rather than a user's.

        - `type: optional "agent_actor"`

          default: agent_actor

        - `agent_id: string`

          The agent's ID, such as "cagt_01HX...".

      - `AdminAPIKeyActor object`

        - `type: optional "admin_api_key_actor"`

          default: admin_api_key_actor

        - `admin_api_key_id: string`

        - `ip_address: string`

        - `user_agent: string`

      - `ServiceAccountActor object`

        - `type: optional "service_account_actor"`

          default: service_account_actor

        - `ip_address: string`

        - `service_account_id: string`

        - `user_agent: string`

      - `ScimDirectorySyncActor object`

        - `type: optional "scim_directory_sync_actor"`

          default: scim_directory_sync_actor

        - `directory_id: string`

        - `workos_event_id: string`

        - `idp_connection_type: optional string or null`

      - `FederatedIdentityActor object`

        A federated external workload authenticated via a verified OIDC token.

        Carries the verified issuer, subject, and audience claims from the
        presented JWT.

        - `type: optional "federated_identity_actor"`

          default: federated_identity_actor

        - `issuer: string`

        - `subject: string`

        - `audience: optional array of string`

        - `ip_address: optional string or null`

        - `user_agent: optional string or null`

      - `FederatedActor object`

        An external identity asserted by a trusted provider — a cloud-provider
        gateway or a customer-registered federation issuer — acting without an
        Anthropic-provisioned account or service account.

        - `type: optional "federated_actor"`

          default: federated_actor

        - `provider: Aws or Azure or Gcp or Oidc`

          - `Aws object`

            Asserting party: the AWS account the organization is bound to.

            - `type: optional "aws"`

              default: aws

            - `account_id: string`

            - `signed_principal: string`

              The AWS-signed ARN of the IAM principal that requested the token.

          - `Azure object`

            Asserting party: the Azure subscription the organization is bound to.

            - `type: optional "azure"`

              default: azure

            - `subscription_id: string`

          - `Gcp object`

            Asserting party: the GCP project the organization is bound to.

            - `type: optional "gcp"`

              default: gcp

            - `project_number: string`

          - `Oidc object`

            Asserting party: a customer-registered OIDC federation issuer.

            - `type: optional "oidc"`

              default: oidc

            - `issuer: optional string or null`

              The federation issuer's URL. Null when the presented credential failed verification.

        - `ip_address: optional string or null`

        - `subject: optional string or null`

          The provider's verified identifier for the caller; its form depends on the provider.

        - `user_agent: optional string or null`

      - `AttestedDeviceActor object`

        An attested mobile device authenticated via Apple App Attest.

        - `type: optional "attested_device_actor"`

          default: attested_device_actor

        - `external_client_id: string`

        - `kid_hash: string`

        - `ip_address: optional string or null`

        - `user_agent: optional string or null`

    - `session_id: string`

      The session, e.g. "cse_01HX...".

    - `id: optional string`

      Unique identifier for the activity e.g. 'activity_abcd1234'

    - `created_at: optional string`

      When this activity occurred.

      format: date-time

    - `organization_id: optional string or null`

      Organization ID this activity is associated with

    - `organization_uuid: optional string or null`

      Organization UUID where the activity occurred. Null when the activity is not tied to an organization (for example, login and logout events or calls to the Compliance API).

    - `removed_claude_project_tag_key_ids: optional array of string`

      Tagged IDs of the tag keys whose value was removed from the session.

    - `set_claude_project_tag_key_ids: optional array of string`

      Tagged IDs of the tag keys whose value on the session was set or changed.

  - `CcrSessionUpdated object`

    A Claude Code session's settings were updated.

    - `type: optional "ccr_session_updated"`

      default: ccr_session_updated

    - `actor: APIActor or UserActor or UnauthenticatedUserActor or 9 more`

      - `APIActor object`

        - `type: optional "api_actor"`

          default: api_actor

        - `api_key_id: string`

        - `ip_address: string`

        - `user_agent: string`

      - `UserActor object`

        - `type: optional "user_actor"`

          default: user_actor

        - `email_address: string`

          format: email

        - `ip_address: string`

        - `user_agent: string`

        - `user_id: string`

      - `UnauthenticatedUserActor object`

        - `type: optional "unauthenticated_user_actor"`

          default: unauthenticated_user_actor

        - `ip_address: string`

        - `user_agent: string`

        - `unauthenticated_email_address: optional string or null`

          format: email

      - `AnthropicActor object`

        - `type: optional "anthropic_actor"`

          default: anthropic_actor

        - `email_address: optional string or null`

          format: email

      - `SystemActor object`

        Automated background processing performed by Anthropic systems, acting
        without a user or customer credential.

        - `type: optional "system_actor"`

          default: system_actor

        - `service: optional string or null`

          Name of the automated process that performed the action, when known.

      - `AgentActor object`

        An agent acting under its own identity rather than a user's.

        - `type: optional "agent_actor"`

          default: agent_actor

        - `agent_id: string`

          The agent's ID, such as "cagt_01HX...".

      - `AdminAPIKeyActor object`

        - `type: optional "admin_api_key_actor"`

          default: admin_api_key_actor

        - `admin_api_key_id: string`

        - `ip_address: string`

        - `user_agent: string`

      - `ServiceAccountActor object`

        - `type: optional "service_account_actor"`

          default: service_account_actor

        - `ip_address: string`

        - `service_account_id: string`

        - `user_agent: string`

      - `ScimDirectorySyncActor object`

        - `type: optional "scim_directory_sync_actor"`

          default: scim_directory_sync_actor

        - `directory_id: string`

        - `workos_event_id: string`

        - `idp_connection_type: optional string or null`

      - `FederatedIdentityActor object`

        A federated external workload authenticated via a verified OIDC token.

        Carries the verified issuer, subject, and audience claims from the
        presented JWT.

        - `type: optional "federated_identity_actor"`

          default: federated_identity_actor

        - `issuer: string`

        - `subject: string`

        - `audience: optional array of string`

        - `ip_address: optional string or null`

        - `user_agent: optional string or null`

      - `FederatedActor object`

        An external identity asserted by a trusted provider — a cloud-provider
        gateway or a customer-registered federation issuer — acting without an
        Anthropic-provisioned account or service account.

        - `type: optional "federated_actor"`

          default: federated_actor

        - `provider: Aws or Azure or Gcp or Oidc`

          - `Aws object`

            Asserting party: the AWS account the organization is bound to.

            - `type: optional "aws"`

              default: aws

            - `account_id: string`

            - `signed_principal: string`

              The AWS-signed ARN of the IAM principal that requested the token.

          - `Azure object`

            Asserting party: the Azure subscription the organization is bound to.

            - `type: optional "azure"`

              default: azure

            - `subscription_id: string`

          - `Gcp object`

            Asserting party: the GCP project the organization is bound to.

            - `type: optional "gcp"`

              default: gcp

            - `project_number: string`

          - `Oidc object`

            Asserting party: a customer-registered OIDC federation issuer.

            - `type: optional "oidc"`

              default: oidc

            - `issuer: optional string or null`

              The federation issuer's URL. Null when the presented credential failed verification.

        - `ip_address: optional string or null`

        - `subject: optional string or null`

          The provider's verified identifier for the caller; its form depends on the provider.

        - `user_agent: optional string or null`

      - `AttestedDeviceActor object`

        An attested mobile device authenticated via Apple App Attest.

        - `type: optional "attested_device_actor"`

          default: attested_device_actor

        - `external_client_id: string`

        - `kid_hash: string`

        - `ip_address: optional string or null`

        - `user_agent: optional string or null`

    - `session_id: string`

      The session that was updated, e.g. "cse_01HX...".

    - `id: optional string`

      Unique identifier for the activity e.g. 'activity_abcd1234'

    - `created_at: optional string`

      When this activity occurred.

      format: date-time

    - `organization_id: optional string or null`

      Organization ID this activity is associated with

    - `organization_uuid: optional string or null`

      Organization UUID where the activity occurred. Null when the activity is not tied to an organization (for example, login and logout events or calls to the Compliance API).

    - `runner_pool_id: optional string or null`

      The self-hosted runner pool the session was on when it was updated, e.g. "ccpool_01HX...". Null when the session was not on a self-hosted runner pool, when its pool is not known, and on events recorded before this field was introduced.

    - `updated_fields: optional array of string`

      Names of the fields included in the update, e.g. "add_tags", "remove_tags".

  - `CcrSlackChannelJoined object`

    Claude's Slack app joined a public Slack channel at an organization administrator's request.

    - `type: optional "ccr_slack_channel_joined"`

      default: ccr_slack_channel_joined

    - `actor: APIActor or UserActor or UnauthenticatedUserActor or 9 more`

      - `APIActor object`

        - `type: optional "api_actor"`

          default: api_actor

        - `api_key_id: string`

        - `ip_address: string`

        - `user_agent: string`

      - `UserActor object`

        - `type: optional "user_actor"`

          default: user_actor

        - `email_address: string`

          format: email

        - `ip_address: string`

        - `user_agent: string`

        - `user_id: string`

      - `UnauthenticatedUserActor object`

        - `type: optional "unauthenticated_user_actor"`

          default: unauthenticated_user_actor

        - `ip_address: string`

        - `user_agent: string`

        - `unauthenticated_email_address: optional string or null`

          format: email

      - `AnthropicActor object`

        - `type: optional "anthropic_actor"`

          default: anthropic_actor

        - `email_address: optional string or null`

          format: email

      - `SystemActor object`

        Automated background processing performed by Anthropic systems, acting
        without a user or customer credential.

        - `type: optional "system_actor"`

          default: system_actor

        - `service: optional string or null`

          Name of the automated process that performed the action, when known.

      - `AgentActor object`

        An agent acting under its own identity rather than a user's.

        - `type: optional "agent_actor"`

          default: agent_actor

        - `agent_id: string`

          The agent's ID, such as "cagt_01HX...".

      - `AdminAPIKeyActor object`

        - `type: optional "admin_api_key_actor"`

          default: admin_api_key_actor

        - `admin_api_key_id: string`

        - `ip_address: string`

        - `user_agent: string`

      - `ServiceAccountActor object`

        - `type: optional "service_account_actor"`

          default: service_account_actor

        - `ip_address: string`

        - `service_account_id: string`

        - `user_agent: string`

      - `ScimDirectorySyncActor object`

        - `type: optional "scim_directory_sync_actor"`

          default: scim_directory_sync_actor

        - `directory_id: string`

        - `workos_event_id: string`

        - `idp_connection_type: optional string or null`

      - `FederatedIdentityActor object`

        A federated external workload authenticated via a verified OIDC token.

        Carries the verified issuer, subject, and audience claims from the
        presented JWT.

        - `type: optional "federated_identity_actor"`

          default: federated_identity_actor

        - `issuer: string`

        - `subject: string`

        - `audience: optional array of string`

        - `ip_address: optional string or null`

        - `user_agent: optional string or null`

      - `FederatedActor object`

        An external identity asserted by a trusted provider — a cloud-provider
        gateway or a customer-registered federation issuer — acting without an
        Anthropic-provisioned account or service account.

        - `type: optional "federated_actor"`

          default: federated_actor

        - `provider: Aws or Azure or Gcp or Oidc`

          - `Aws object`

            Asserting party: the AWS account the organization is bound to.

            - `type: optional "aws"`

              default: aws

            - `account_id: string`

            - `signed_principal: string`

              The AWS-signed ARN of the IAM principal that requested the token.

          - `Azure object`

            Asserting party: the Azure subscription the organization is bound to.

            - `type: optional "azure"`

              default: azure

            - `subscription_id: string`

          - `Gcp object`

            Asserting party: the GCP project the organization is bound to.

            - `type: optional "gcp"`

              default: gcp

            - `project_number: string`

          - `Oidc object`

            Asserting party: a customer-registered OIDC federation issuer.

            - `type: optional "oidc"`

              default: oidc

            - `issuer: optional string or null`

              The federation issuer's URL. Null when the presented credential failed verification.

        - `ip_address: optional string or null`

        - `subject: optional string or null`

          The provider's verified identifier for the caller; its form depends on the provider.

        - `user_agent: optional string or null`

      - `AttestedDeviceActor object`

        An attested mobile device authenticated via Apple App Attest.

        - `type: optional "attested_device_actor"`

          default: attested_device_actor

        - `external_client_id: string`

        - `kid_hash: string`

        - `ip_address: optional string or null`

        - `user_agent: optional string or null`

    - `slack_channel_id: string`

      The Slack channel the app joined, e.g. "C01ABC...".

    - `slack_team_id: string`

      The Slack workspace containing the channel, e.g. "T01ABC...".

    - `id: optional string`

      Unique identifier for the activity e.g. 'activity_abcd1234'

    - `created_at: optional string`

      When this activity occurred.

      format: date-time

    - `organization_id: optional string or null`

      Organization ID this activity is associated with

    - `organization_uuid: optional string or null`

      Organization UUID where the activity occurred. Null when the activity is not tied to an organization (for example, login and logout events or calls to the Compliance API).

  - `ClaudeChatSettingsUpdated object`

    User updated the settings for a conversation.

    - `type: optional "claude_chat_settings_updated"`

      default: claude_chat_settings_updated

    - `actor: APIActor or UserActor or UnauthenticatedUserActor or 9 more`

      - `APIActor object`

        - `type: optional "api_actor"`

          default: api_actor

        - `api_key_id: string`

        - `ip_address: string`

        - `user_agent: string`

      - `UserActor object`

        - `type: optional "user_actor"`

          default: user_actor

        - `email_address: string`

          format: email

        - `ip_address: string`

        - `user_agent: string`

        - `user_id: string`

      - `UnauthenticatedUserActor object`

        - `type: optional "unauthenticated_user_actor"`

          default: unauthenticated_user_actor

        - `ip_address: string`

        - `user_agent: string`

        - `unauthenticated_email_address: optional string or null`

          format: email

      - `AnthropicActor object`

        - `type: optional "anthropic_actor"`

          default: anthropic_actor

        - `email_address: optional string or null`

          format: email

      - `SystemActor object`

        Automated background processing performed by Anthropic systems, acting
        without a user or customer credential.

        - `type: optional "system_actor"`

          default: system_actor

        - `service: optional string or null`

          Name of the automated process that performed the action, when known.

      - `AgentActor object`

        An agent acting under its own identity rather than a user's.

        - `type: optional "agent_actor"`

          default: agent_actor

        - `agent_id: string`

          The agent's ID, such as "cagt_01HX...".

      - `AdminAPIKeyActor object`

        - `type: optional "admin_api_key_actor"`

          default: admin_api_key_actor

        - `admin_api_key_id: string`

        - `ip_address: string`

        - `user_agent: string`

      - `ServiceAccountActor object`

        - `type: optional "service_account_actor"`

          default: service_account_actor

        - `ip_address: string`

        - `service_account_id: string`

        - `user_agent: string`

      - `ScimDirectorySyncActor object`

        - `type: optional "scim_directory_sync_actor"`

          default: scim_directory_sync_actor

        - `directory_id: string`

        - `workos_event_id: string`

        - `idp_connection_type: optional string or null`

      - `FederatedIdentityActor object`

        A federated external workload authenticated via a verified OIDC token.

        Carries the verified issuer, subject, and audience claims from the
        presented JWT.

        - `type: optional "federated_identity_actor"`

          default: federated_identity_actor

        - `issuer: string`

        - `subject: string`

        - `audience: optional array of string`

        - `ip_address: optional string or null`

        - `user_agent: optional string or null`

      - `FederatedActor object`

        An external identity asserted by a trusted provider — a cloud-provider
        gateway or a customer-registered federation issuer — acting without an
        Anthropic-provisioned account or service account.

        - `type: optional "federated_actor"`

          default: federated_actor

        - `provider: Aws or Azure or Gcp or Oidc`

          - `Aws object`

            Asserting party: the AWS account the organization is bound to.

            - `type: optional "aws"`

              default: aws

            - `account_id: string`

            - `signed_principal: string`

              The AWS-signed ARN of the IAM principal that requested the token.

          - `Azure object`

            Asserting party: the Azure subscription the organization is bound to.

            - `type: optional "azure"`

              default: azure

            - `subscription_id: string`

          - `Gcp object`

            Asserting party: the GCP project the organization is bound to.

            - `type: optional "gcp"`

              default: gcp

            - `project_number: string`

          - `Oidc object`

            Asserting party: a customer-registered OIDC federation issuer.

            - `type: optional "oidc"`

              default: oidc

            - `issuer: optional string or null`

              The federation issuer's URL. Null when the presented credential failed verification.

        - `ip_address: optional string or null`

        - `subject: optional string or null`

          The provider's verified identifier for the caller; its form depends on the provider.

        - `user_agent: optional string or null`

      - `AttestedDeviceActor object`

        An attested mobile device authenticated via Apple App Attest.

        - `type: optional "attested_device_actor"`

          default: attested_device_actor

        - `external_client_id: string`

        - `kid_hash: string`

        - `ip_address: optional string or null`

        - `user_agent: optional string or null`

    - `claude_chat_id: string`

      Tagged ID of the conversation whose settings were updated, e.g. "claude_chat_01HX...".

    - `id: optional string`

      Unique identifier for the activity e.g. 'activity_abcd1234'

    - `claude_project_id: optional string or null`

      Project ID this chat belongs to, if any

    - `created_at: optional string`

      When this activity occurred.

      format: date-time

    - `organization_id: optional string or null`

      Organization ID this activity is associated with

    - `organization_uuid: optional string or null`

      Organization UUID where the activity occurred. Null when the activity is not tied to an organization (for example, login and logout events or calls to the Compliance API).

  - `ClaudeChatSnapshotCreated object`

    User created/shared a chat snapshot.

    - `type: optional "claude_chat_snapshot_created"`

      default: claude_chat_snapshot_created

    - `actor: APIActor or UserActor or UnauthenticatedUserActor or 9 more`

      - `APIActor object`

        - `type: optional "api_actor"`

          default: api_actor

        - `api_key_id: string`

        - `ip_address: string`

        - `user_agent: string`

      - `UserActor object`

        - `type: optional "user_actor"`

          default: user_actor

        - `email_address: string`

          format: email

        - `ip_address: string`

        - `user_agent: string`

        - `user_id: string`

      - `UnauthenticatedUserActor object`

        - `type: optional "unauthenticated_user_actor"`

          default: unauthenticated_user_actor

        - `ip_address: string`

        - `user_agent: string`

        - `unauthenticated_email_address: optional string or null`

          format: email

      - `AnthropicActor object`

        - `type: optional "anthropic_actor"`

          default: anthropic_actor

        - `email_address: optional string or null`

          format: email

      - `SystemActor object`

        Automated background processing performed by Anthropic systems, acting
        without a user or customer credential.

        - `type: optional "system_actor"`

          default: system_actor

        - `service: optional string or null`

          Name of the automated process that performed the action, when known.

      - `AgentActor object`

        An agent acting under its own identity rather than a user's.

        - `type: optional "agent_actor"`

          default: agent_actor

        - `agent_id: string`

          The agent's ID, such as "cagt_01HX...".

      - `AdminAPIKeyActor object`

        - `type: optional "admin_api_key_actor"`

          default: admin_api_key_actor

        - `admin_api_key_id: string`

        - `ip_address: string`

        - `user_agent: string`

      - `ServiceAccountActor object`

        - `type: optional "service_account_actor"`

          default: service_account_actor

        - `ip_address: string`

        - `service_account_id: string`

        - `user_agent: string`

      - `ScimDirectorySyncActor object`

        - `type: optional "scim_directory_sync_actor"`

          default: scim_directory_sync_actor

        - `directory_id: string`

        - `workos_event_id: string`

        - `idp_connection_type: optional string or null`

      - `FederatedIdentityActor object`

        A federated external workload authenticated via a verified OIDC token.

        Carries the verified issuer, subject, and audience claims from the
        presented JWT.

        - `type: optional "federated_identity_actor"`

          default: federated_identity_actor

        - `issuer: string`

        - `subject: string`

        - `audience: optional array of string`

        - `ip_address: optional string or null`

        - `user_agent: optional string or null`

      - `FederatedActor object`

        An external identity asserted by a trusted provider — a cloud-provider
        gateway or a customer-registered federation issuer — acting without an
        Anthropic-provisioned account or service account.

        - `type: optional "federated_actor"`

          default: federated_actor

        - `provider: Aws or Azure or Gcp or Oidc`

          - `Aws object`

            Asserting party: the AWS account the organization is bound to.

            - `type: optional "aws"`

              default: aws

            - `account_id: string`

            - `signed_principal: string`

              The AWS-signed ARN of the IAM principal that requested the token.

          - `Azure object`

            Asserting party: the Azure subscription the organization is bound to.

            - `type: optional "azure"`

              default: azure

            - `subscription_id: string`

          - `Gcp object`

            Asserting party: the GCP project the organization is bound to.

            - `type: optional "gcp"`

              default: gcp

            - `project_number: string`

          - `Oidc object`

            Asserting party: a customer-registered OIDC federation issuer.

            - `type: optional "oidc"`

              default: oidc

            - `issuer: optional string or null`

              The federation issuer's URL. Null when the presented credential failed verification.

        - `ip_address: optional string or null`

        - `subject: optional string or null`

          The provider's verified identifier for the caller; its form depends on the provider.

        - `user_agent: optional string or null`

      - `AttestedDeviceActor object`

        An attested mobile device authenticated via Apple App Attest.

        - `type: optional "attested_device_actor"`

          default: attested_device_actor

        - `external_client_id: string`

        - `kid_hash: string`

        - `ip_address: optional string or null`

        - `user_agent: optional string or null`

    - `claude_chat_id: string`

    - `claude_chat_snapshot_id: string`

    - `id: optional string`

      Unique identifier for the activity e.g. 'activity_abcd1234'

    - `created_at: optional string`

      When this activity occurred.

      format: date-time

    - `organization_id: optional string or null`

      Organization ID this activity is associated with

    - `organization_uuid: optional string or null`

      Organization UUID where the activity occurred. Null when the activity is not tied to an organization (for example, login and logout events or calls to the Compliance API).

  - `ClaudeChatSnapshotDeleted object`

    User deleted/unshared a chat snapshot.

    - `type: optional "claude_chat_snapshot_deleted"`

      default: claude_chat_snapshot_deleted

    - `actor: APIActor or UserActor or UnauthenticatedUserActor or 9 more`

      - `APIActor object`

        - `type: optional "api_actor"`

          default: api_actor

        - `api_key_id: string`

        - `ip_address: string`

        - `user_agent: string`

      - `UserActor object`

        - `type: optional "user_actor"`

          default: user_actor

        - `email_address: string`

          format: email

        - `ip_address: string`

        - `user_agent: string`

        - `user_id: string`

      - `UnauthenticatedUserActor object`

        - `type: optional "unauthenticated_user_actor"`

          default: unauthenticated_user_actor

        - `ip_address: string`

        - `user_agent: string`

        - `unauthenticated_email_address: optional string or null`

          format: email

      - `AnthropicActor object`

        - `type: optional "anthropic_actor"`

          default: anthropic_actor

        - `email_address: optional string or null`

          format: email

      - `SystemActor object`

        Automated background processing performed by Anthropic systems, acting
        without a user or customer credential.

        - `type: optional "system_actor"`

          default: system_actor

        - `service: optional string or null`

          Name of the automated process that performed the action, when known.

      - `AgentActor object`

        An agent acting under its own identity rather than a user's.

        - `type: optional "agent_actor"`

          default: agent_actor

        - `agent_id: string`

          The agent's ID, such as "cagt_01HX...".

      - `AdminAPIKeyActor object`

        - `type: optional "admin_api_key_actor"`

          default: admin_api_key_actor

        - `admin_api_key_id: string`

        - `ip_address: string`

        - `user_agent: string`

      - `ServiceAccountActor object`

        - `type: optional "service_account_actor"`

          default: service_account_actor

        - `ip_address: string`

        - `service_account_id: string`

        - `user_agent: string`

      - `ScimDirectorySyncActor object`

        - `type: optional "scim_directory_sync_actor"`

          default: scim_directory_sync_actor

        - `directory_id: string`

        - `workos_event_id: string`

        - `idp_connection_type: optional string or null`

      - `FederatedIdentityActor object`

        A federated external workload authenticated via a verified OIDC token.

        Carries the verified issuer, subject, and audience claims from the
        presented JWT.

        - `type: optional "federated_identity_actor"`

          default: federated_identity_actor

        - `issuer: string`

        - `subject: string`

        - `audience: optional array of string`

        - `ip_address: optional string or null`

        - `user_agent: optional string or null`

      - `FederatedActor object`

        An external identity asserted by a trusted provider — a cloud-provider
        gateway or a customer-registered federation issuer — acting without an
        Anthropic-provisioned account or service account.

        - `type: optional "federated_actor"`

          default: federated_actor

        - `provider: Aws or Azure or Gcp or Oidc`

          - `Aws object`

            Asserting party: the AWS account the organization is bound to.

            - `type: optional "aws"`

              default: aws

            - `account_id: string`

            - `signed_principal: string`

              The AWS-signed ARN of the IAM principal that requested the token.

          - `Azure object`

            Asserting party: the Azure subscription the organization is bound to.

            - `type: optional "azure"`

              default: azure

            - `subscription_id: string`

          - `Gcp object`

            Asserting party: the GCP project the organization is bound to.

            - `type: optional "gcp"`

              default: gcp

            - `project_number: string`

          - `Oidc object`

            Asserting party: a customer-registered OIDC federation issuer.

            - `type: optional "oidc"`

              default: oidc

            - `issuer: optional string or null`

              The federation issuer's URL. Null when the presented credential failed verification.

        - `ip_address: optional string or null`

        - `subject: optional string or null`

          The provider's verified identifier for the caller; its form depends on the provider.

        - `user_agent: optional string or null`

      - `AttestedDeviceActor object`

        An attested mobile device authenticated via Apple App Attest.

        - `type: optional "attested_device_actor"`

          default: attested_device_actor

        - `external_client_id: string`

        - `kid_hash: string`

        - `ip_address: optional string or null`

        - `user_agent: optional string or null`

    - `claude_chat_snapshot_id: string`

    - `id: optional string`

      Unique identifier for the activity e.g. 'activity_abcd1234'

    - `claude_chat_id: optional string or null`

    - `created_at: optional string`

      When this activity occurred.

      format: date-time

    - `organization_id: optional string or null`

      Organization ID this activity is associated with

    - `organization_uuid: optional string or null`

      Organization UUID where the activity occurred. Null when the activity is not tied to an organization (for example, login and logout events or calls to the Compliance API).

  - `ClaudeChatSnapshotViewed object`

    User viewed a chat snapshot (authenticated or public/unauthenticated).

    - `type: optional "claude_chat_snapshot_viewed"`

      default: claude_chat_snapshot_viewed

    - `actor: APIActor or UserActor or UnauthenticatedUserActor or 9 more`

      - `APIActor object`

        - `type: optional "api_actor"`

          default: api_actor

        - `api_key_id: string`

        - `ip_address: string`

        - `user_agent: string`

      - `UserActor object`

        - `type: optional "user_actor"`

          default: user_actor

        - `email_address: string`

          format: email

        - `ip_address: string`

        - `user_agent: string`

        - `user_id: string`

      - `UnauthenticatedUserActor object`

        - `type: optional "unauthenticated_user_actor"`

          default: unauthenticated_user_actor

        - `ip_address: string`

        - `user_agent: string`

        - `unauthenticated_email_address: optional string or null`

          format: email

      - `AnthropicActor object`

        - `type: optional "anthropic_actor"`

          default: anthropic_actor

        - `email_address: optional string or null`

          format: email

      - `SystemActor object`

        Automated background processing performed by Anthropic systems, acting
        without a user or customer credential.

        - `type: optional "system_actor"`

          default: system_actor

        - `service: optional string or null`

          Name of the automated process that performed the action, when known.

      - `AgentActor object`

        An agent acting under its own identity rather than a user's.

        - `type: optional "agent_actor"`

          default: agent_actor

        - `agent_id: string`

          The agent's ID, such as "cagt_01HX...".

      - `AdminAPIKeyActor object`

        - `type: optional "admin_api_key_actor"`

          default: admin_api_key_actor

        - `admin_api_key_id: string`

        - `ip_address: string`

        - `user_agent: string`

      - `ServiceAccountActor object`

        - `type: optional "service_account_actor"`

          default: service_account_actor

        - `ip_address: string`

        - `service_account_id: string`

        - `user_agent: string`

      - `ScimDirectorySyncActor object`

        - `type: optional "scim_directory_sync_actor"`

          default: scim_directory_sync_actor

        - `directory_id: string`

        - `workos_event_id: string`

        - `idp_connection_type: optional string or null`

      - `FederatedIdentityActor object`

        A federated external workload authenticated via a verified OIDC token.

        Carries the verified issuer, subject, and audience claims from the
        presented JWT.

        - `type: optional "federated_identity_actor"`

          default: federated_identity_actor

        - `issuer: string`

        - `subject: string`

        - `audience: optional array of string`

        - `ip_address: optional string or null`

        - `user_agent: optional string or null`

      - `FederatedActor object`

        An external identity asserted by a trusted provider — a cloud-provider
        gateway or a customer-registered federation issuer — acting without an
        Anthropic-provisioned account or service account.

        - `type: optional "federated_actor"`

          default: federated_actor

        - `provider: Aws or Azure or Gcp or Oidc`

          - `Aws object`

            Asserting party: the AWS account the organization is bound to.

            - `type: optional "aws"`

              default: aws

            - `account_id: string`

            - `signed_principal: string`

              The AWS-signed ARN of the IAM principal that requested the token.

          - `Azure object`

            Asserting party: the Azure subscription the organization is bound to.

            - `type: optional "azure"`

              default: azure

            - `subscription_id: string`

          - `Gcp object`

            Asserting party: the GCP project the organization is bound to.

            - `type: optional "gcp"`

              default: gcp

            - `project_number: string`

          - `Oidc object`

            Asserting party: a customer-registered OIDC federation issuer.

            - `type: optional "oidc"`

              default: oidc

            - `issuer: optional string or null`

              The federation issuer's URL. Null when the presented credential failed verification.

        - `ip_address: optional string or null`

        - `subject: optional string or null`

          The provider's verified identifier for the caller; its form depends on the provider.

        - `user_agent: optional string or null`

      - `AttestedDeviceActor object`

        An attested mobile device authenticated via Apple App Attest.

        - `type: optional "attested_device_actor"`

          default: attested_device_actor

        - `external_client_id: string`

        - `kid_hash: string`

        - `ip_address: optional string or null`

        - `user_agent: optional string or null`

    - `claude_chat_snapshot_id: string`

    - `id: optional string`

      Unique identifier for the activity e.g. 'activity_abcd1234'

    - `claude_chat_id: optional string or null`

    - `created_at: optional string`

      When this activity occurred.

      format: date-time

    - `organization_id: optional string or null`

      Organization ID this activity is associated with

    - `organization_uuid: optional string or null`

      Organization UUID where the activity occurred. Null when the activity is not tied to an organization (for example, login and logout events or calls to the Compliance API).

  - `ClaudeArtifactConnectorShareCreated object`

    A member turned on Live sharing for one of their connectors on an artifact. The calls they approved run with their access when other people view the artifact, as the organization's sharing settings allow. Results can be saved in the artifact.

    - `type: optional "claude_artifact_connector_share_created"`

      default: claude_artifact_connector_share_created

    - `action: "created" or "replaced" or "unspecified"`

      Whether this share was new (`created`) or took the place of the member's earlier share of this connector on this artifact, with a new set of approved calls (`replaced`). Values may be added over time; treat an unrecognized value as `created`. `unspecified` is never emitted.

      - `"created"`

      - `"replaced"`

      - `"unspecified"`

    - `actor: APIActor or UserActor or UnauthenticatedUserActor or 9 more`

      - `APIActor object`

        - `type: optional "api_actor"`

          default: api_actor

        - `api_key_id: string`

        - `ip_address: string`

        - `user_agent: string`

      - `UserActor object`

        - `type: optional "user_actor"`

          default: user_actor

        - `email_address: string`

          format: email

        - `ip_address: string`

        - `user_agent: string`

        - `user_id: string`

      - `UnauthenticatedUserActor object`

        - `type: optional "unauthenticated_user_actor"`

          default: unauthenticated_user_actor

        - `ip_address: string`

        - `user_agent: string`

        - `unauthenticated_email_address: optional string or null`

          format: email

      - `AnthropicActor object`

        - `type: optional "anthropic_actor"`

          default: anthropic_actor

        - `email_address: optional string or null`

          format: email

      - `SystemActor object`

        Automated background processing performed by Anthropic systems, acting
        without a user or customer credential.

        - `type: optional "system_actor"`

          default: system_actor

        - `service: optional string or null`

          Name of the automated process that performed the action, when known.

      - `AgentActor object`

        An agent acting under its own identity rather than a user's.

        - `type: optional "agent_actor"`

          default: agent_actor

        - `agent_id: string`

          The agent's ID, such as "cagt_01HX...".

      - `AdminAPIKeyActor object`

        - `type: optional "admin_api_key_actor"`

          default: admin_api_key_actor

        - `admin_api_key_id: string`

        - `ip_address: string`

        - `user_agent: string`

      - `ServiceAccountActor object`

        - `type: optional "service_account_actor"`

          default: service_account_actor

        - `ip_address: string`

        - `service_account_id: string`

        - `user_agent: string`

      - `ScimDirectorySyncActor object`

        - `type: optional "scim_directory_sync_actor"`

          default: scim_directory_sync_actor

        - `directory_id: string`

        - `workos_event_id: string`

        - `idp_connection_type: optional string or null`

      - `FederatedIdentityActor object`

        A federated external workload authenticated via a verified OIDC token.

        Carries the verified issuer, subject, and audience claims from the
        presented JWT.

        - `type: optional "federated_identity_actor"`

          default: federated_identity_actor

        - `issuer: string`

        - `subject: string`

        - `audience: optional array of string`

        - `ip_address: optional string or null`

        - `user_agent: optional string or null`

      - `FederatedActor object`

        An external identity asserted by a trusted provider — a cloud-provider
        gateway or a customer-registered federation issuer — acting without an
        Anthropic-provisioned account or service account.

        - `type: optional "federated_actor"`

          default: federated_actor

        - `provider: Aws or Azure or Gcp or Oidc`

          - `Aws object`

            Asserting party: the AWS account the organization is bound to.

            - `type: optional "aws"`

              default: aws

            - `account_id: string`

            - `signed_principal: string`

              The AWS-signed ARN of the IAM principal that requested the token.

          - `Azure object`

            Asserting party: the Azure subscription the organization is bound to.

            - `type: optional "azure"`

              default: azure

            - `subscription_id: string`

          - `Gcp object`

            Asserting party: the GCP project the organization is bound to.

            - `type: optional "gcp"`

              default: gcp

            - `project_number: string`

          - `Oidc object`

            Asserting party: a customer-registered OIDC federation issuer.

            - `type: optional "oidc"`

              default: oidc

            - `issuer: optional string or null`

              The federation issuer's URL. Null when the presented credential failed verification.

        - `ip_address: optional string or null`

        - `subject: optional string or null`

          The provider's verified identifier for the caller; its form depends on the provider.

        - `user_agent: optional string or null`

      - `AttestedDeviceActor object`

        An attested mobile device authenticated via Apple App Attest.

        - `type: optional "attested_device_actor"`

          default: attested_device_actor

        - `external_client_id: string`

        - `kid_hash: string`

        - `ip_address: optional string or null`

        - `user_agent: optional string or null`

    - `approved_call_count: number`

      The number of distinct connector calls the member approved in this share; the calls themselves are not part of this record.

    - `claude_artifact_id: string`

      Tagged ID of the artifact the connector was shared on.

    - `mcp_server_id: string`

      Tagged ID of the member's connector (MCP server) that was shared.

    - `id: optional string`

      Unique identifier for the activity e.g. 'activity_abcd1234'

    - `created_at: optional string`

      When this activity occurred.

      format: date-time

    - `organization_id: optional string or null`

      Organization ID this activity is associated with

    - `organization_uuid: optional string or null`

      Organization UUID where the activity occurred. Null when the activity is not tied to an organization (for example, login and logout events or calls to the Compliance API).

  - `ClaudeArtifactConnectorShareRevoked object`

    A member's share of a connector (MCP server) on an artifact was revoked, so the artifact no longer runs that connector's calls with the member's access; the actor is whoever revoked it, or the system when the sharing member was found to have view access only. A share can also stop working, for a time or for good, with no such record: for example when the artifact is deleted (see claude_published_artifact_deleted), when the member removes the connector or their account is removed, when the sharing member has not opened the artifact for a long time, when the sharing member no longer has direct access to the artifact, or when an administrator turns Live sharing off.

    - `type: optional "claude_artifact_connector_share_revoked"`

      default: claude_artifact_connector_share_revoked

    - `actor: APIActor or UserActor or UnauthenticatedUserActor or 9 more`

      - `APIActor object`

        - `type: optional "api_actor"`

          default: api_actor

        - `api_key_id: string`

        - `ip_address: string`

        - `user_agent: string`

      - `UserActor object`

        - `type: optional "user_actor"`

          default: user_actor

        - `email_address: string`

          format: email

        - `ip_address: string`

        - `user_agent: string`

        - `user_id: string`

      - `UnauthenticatedUserActor object`

        - `type: optional "unauthenticated_user_actor"`

          default: unauthenticated_user_actor

        - `ip_address: string`

        - `user_agent: string`

        - `unauthenticated_email_address: optional string or null`

          format: email

      - `AnthropicActor object`

        - `type: optional "anthropic_actor"`

          default: anthropic_actor

        - `email_address: optional string or null`

          format: email

      - `SystemActor object`

        Automated background processing performed by Anthropic systems, acting
        without a user or customer credential.

        - `type: optional "system_actor"`

          default: system_actor

        - `service: optional string or null`

          Name of the automated process that performed the action, when known.

      - `AgentActor object`

        An agent acting under its own identity rather than a user's.

        - `type: optional "agent_actor"`

          default: agent_actor

        - `agent_id: string`

          The agent's ID, such as "cagt_01HX...".

      - `AdminAPIKeyActor object`

        - `type: optional "admin_api_key_actor"`

          default: admin_api_key_actor

        - `admin_api_key_id: string`

        - `ip_address: string`

        - `user_agent: string`

      - `ServiceAccountActor object`

        - `type: optional "service_account_actor"`

          default: service_account_actor

        - `ip_address: string`

        - `service_account_id: string`

        - `user_agent: string`

      - `ScimDirectorySyncActor object`

        - `type: optional "scim_directory_sync_actor"`

          default: scim_directory_sync_actor

        - `directory_id: string`

        - `workos_event_id: string`

        - `idp_connection_type: optional string or null`

      - `FederatedIdentityActor object`

        A federated external workload authenticated via a verified OIDC token.

        Carries the verified issuer, subject, and audience claims from the
        presented JWT.

        - `type: optional "federated_identity_actor"`

          default: federated_identity_actor

        - `issuer: string`

        - `subject: string`

        - `audience: optional array of string`

        - `ip_address: optional string or null`

        - `user_agent: optional string or null`

      - `FederatedActor object`

        An external identity asserted by a trusted provider — a cloud-provider
        gateway or a customer-registered federation issuer — acting without an
        Anthropic-provisioned account or service account.

        - `type: optional "federated_actor"`

          default: federated_actor

        - `provider: Aws or Azure or Gcp or Oidc`

          - `Aws object`

            Asserting party: the AWS account the organization is bound to.

            - `type: optional "aws"`

              default: aws

            - `account_id: string`

            - `signed_principal: string`

              The AWS-signed ARN of the IAM principal that requested the token.

          - `Azure object`

            Asserting party: the Azure subscription the organization is bound to.

            - `type: optional "azure"`

              default: azure

            - `subscription_id: string`

          - `Gcp object`

            Asserting party: the GCP project the organization is bound to.

            - `type: optional "gcp"`

              default: gcp

            - `project_number: string`

          - `Oidc object`

            Asserting party: a customer-registered OIDC federation issuer.

            - `type: optional "oidc"`

              default: oidc

            - `issuer: optional string or null`

              The federation issuer's URL. Null when the presented credential failed verification.

        - `ip_address: optional string or null`

        - `subject: optional string or null`

          The provider's verified identifier for the caller; its form depends on the provider.

        - `user_agent: optional string or null`

      - `AttestedDeviceActor object`

        An attested mobile device authenticated via Apple App Attest.

        - `type: optional "attested_device_actor"`

          default: attested_device_actor

        - `external_client_id: string`

        - `kid_hash: string`

        - `ip_address: optional string or null`

        - `user_agent: optional string or null`

    - `claude_artifact_id: string`

      Tagged ID of the artifact the connector had been shared on.

    - `mcp_server_id: string`

      Tagged ID of the connector (MCP server) whose share was revoked.

    - `reason: "replaced" or "sharer_lost_edit_access" or "unspecified" or "withdrawn"`

      Why the share was revoked: `withdrawn` (someone who could edit the artifact, or the sharing member, withdrew it), `replaced` (a newer share of a connector of the same name on this artifact took its place, from another member or from the same member after connecting the connector again) or `sharer_lost_edit_access` (the sharing member could still view the artifact but no longer edit it; recorded when the artifact is next opened, which can be later than the change). Values may be added over time; treat an unrecognized value as `withdrawn`. `unspecified` is never emitted.

      - `"replaced"`

      - `"sharer_lost_edit_access"`

      - `"unspecified"`

      - `"withdrawn"`

    - `shared_by_user_id: string`

      Tagged ID of the member whose share it was; the actor is who or what revoked it.

    - `id: optional string`

      Unique identifier for the activity e.g. 'activity_abcd1234'

    - `created_at: optional string`

      When this activity occurred.

      format: date-time

    - `organization_id: optional string or null`

      Organization ID this activity is associated with

    - `organization_uuid: optional string or null`

      Organization UUID where the activity occurred. Null when the activity is not tied to an organization (for example, login and logout events or calls to the Compliance API).

  - `ClaudeArtifactDuplicated object`

    A user duplicated an artifact they could view into a new artifact that they own. The actor is the user who created the copy; the source artifact is not modified.

    - `type: optional "claude_artifact_duplicated"`

      default: claude_artifact_duplicated

    - `actor: APIActor or UserActor or UnauthenticatedUserActor or 9 more`

      - `APIActor object`

        - `type: optional "api_actor"`

          default: api_actor

        - `api_key_id: string`

        - `ip_address: string`

        - `user_agent: string`

      - `UserActor object`

        - `type: optional "user_actor"`

          default: user_actor

        - `email_address: string`

          format: email

        - `ip_address: string`

        - `user_agent: string`

        - `user_id: string`

      - `UnauthenticatedUserActor object`

        - `type: optional "unauthenticated_user_actor"`

          default: unauthenticated_user_actor

        - `ip_address: string`

        - `user_agent: string`

        - `unauthenticated_email_address: optional string or null`

          format: email

      - `AnthropicActor object`

        - `type: optional "anthropic_actor"`

          default: anthropic_actor

        - `email_address: optional string or null`

          format: email

      - `SystemActor object`

        Automated background processing performed by Anthropic systems, acting
        without a user or customer credential.

        - `type: optional "system_actor"`

          default: system_actor

        - `service: optional string or null`

          Name of the automated process that performed the action, when known.

      - `AgentActor object`

        An agent acting under its own identity rather than a user's.

        - `type: optional "agent_actor"`

          default: agent_actor

        - `agent_id: string`

          The agent's ID, such as "cagt_01HX...".

      - `AdminAPIKeyActor object`

        - `type: optional "admin_api_key_actor"`

          default: admin_api_key_actor

        - `admin_api_key_id: string`

        - `ip_address: string`

        - `user_agent: string`

      - `ServiceAccountActor object`

        - `type: optional "service_account_actor"`

          default: service_account_actor

        - `ip_address: string`

        - `service_account_id: string`

        - `user_agent: string`

      - `ScimDirectorySyncActor object`

        - `type: optional "scim_directory_sync_actor"`

          default: scim_directory_sync_actor

        - `directory_id: string`

        - `workos_event_id: string`

        - `idp_connection_type: optional string or null`

      - `FederatedIdentityActor object`

        A federated external workload authenticated via a verified OIDC token.

        Carries the verified issuer, subject, and audience claims from the
        presented JWT.

        - `type: optional "federated_identity_actor"`

          default: federated_identity_actor

        - `issuer: string`

        - `subject: string`

        - `audience: optional array of string`

        - `ip_address: optional string or null`

        - `user_agent: optional string or null`

      - `FederatedActor object`

        An external identity asserted by a trusted provider — a cloud-provider
        gateway or a customer-registered federation issuer — acting without an
        Anthropic-provisioned account or service account.

        - `type: optional "federated_actor"`

          default: federated_actor

        - `provider: Aws or Azure or Gcp or Oidc`

          - `Aws object`

            Asserting party: the AWS account the organization is bound to.

            - `type: optional "aws"`

              default: aws

            - `account_id: string`

            - `signed_principal: string`

              The AWS-signed ARN of the IAM principal that requested the token.

          - `Azure object`

            Asserting party: the Azure subscription the organization is bound to.

            - `type: optional "azure"`

              default: azure

            - `subscription_id: string`

          - `Gcp object`

            Asserting party: the GCP project the organization is bound to.

            - `type: optional "gcp"`

              default: gcp

            - `project_number: string`

          - `Oidc object`

            Asserting party: a customer-registered OIDC federation issuer.

            - `type: optional "oidc"`

              default: oidc

            - `issuer: optional string or null`

              The federation issuer's URL. Null when the presented credential failed verification.

        - `ip_address: optional string or null`

        - `subject: optional string or null`

          The provider's verified identifier for the caller; its form depends on the provider.

        - `user_agent: optional string or null`

      - `AttestedDeviceActor object`

        An attested mobile device authenticated via Apple App Attest.

        - `type: optional "attested_device_actor"`

          default: attested_device_actor

        - `external_client_id: string`

        - `kid_hash: string`

        - `ip_address: optional string or null`

        - `user_agent: optional string or null`

    - `claude_artifact_id: string`

      Tagged ID of the new artifact created by the duplication. It is owned by the actor and is independent of the source artifact.

    - `source_claude_artifact_id: string`

      Tagged ID of the artifact that was copied.

    - `id: optional string`

      Unique identifier for the activity e.g. 'activity_abcd1234'

    - `created_at: optional string`

      When this activity occurred.

      format: date-time

    - `organization_id: optional string or null`

      Organization ID this activity is associated with

    - `organization_uuid: optional string or null`

      Organization UUID where the activity occurred. Null when the activity is not tied to an organization (for example, login and logout events or calls to the Compliance API).

    - `source_claude_artifact_version_id: optional string or null`

      The version of the source artifact that was copied into the new artifact.

  - `ClaudeArtifactExported object`

    A person exported a Claude Docs document from its page on claude.ai, saved a file from an artifact's page, or sent a Claude Docs, Sheets or Slides file to Google Drive, or Claude or an artifact's code exported a document through the Claude Docs connector; one export can record more than one activity, and some exports by an artifact's code are not recorded.

    - `type: optional "claude_artifact_exported"`

      default: claude_artifact_exported

    - `actor: APIActor or UserActor or UnauthenticatedUserActor or 9 more`

      - `APIActor object`

        - `type: optional "api_actor"`

          default: api_actor

        - `api_key_id: string`

        - `ip_address: string`

        - `user_agent: string`

      - `UserActor object`

        - `type: optional "user_actor"`

          default: user_actor

        - `email_address: string`

          format: email

        - `ip_address: string`

        - `user_agent: string`

        - `user_id: string`

      - `UnauthenticatedUserActor object`

        - `type: optional "unauthenticated_user_actor"`

          default: unauthenticated_user_actor

        - `ip_address: string`

        - `user_agent: string`

        - `unauthenticated_email_address: optional string or null`

          format: email

      - `AnthropicActor object`

        - `type: optional "anthropic_actor"`

          default: anthropic_actor

        - `email_address: optional string or null`

          format: email

      - `SystemActor object`

        Automated background processing performed by Anthropic systems, acting
        without a user or customer credential.

        - `type: optional "system_actor"`

          default: system_actor

        - `service: optional string or null`

          Name of the automated process that performed the action, when known.

      - `AgentActor object`

        An agent acting under its own identity rather than a user's.

        - `type: optional "agent_actor"`

          default: agent_actor

        - `agent_id: string`

          The agent's ID, such as "cagt_01HX...".

      - `AdminAPIKeyActor object`

        - `type: optional "admin_api_key_actor"`

          default: admin_api_key_actor

        - `admin_api_key_id: string`

        - `ip_address: string`

        - `user_agent: string`

      - `ServiceAccountActor object`

        - `type: optional "service_account_actor"`

          default: service_account_actor

        - `ip_address: string`

        - `service_account_id: string`

        - `user_agent: string`

      - `ScimDirectorySyncActor object`

        - `type: optional "scim_directory_sync_actor"`

          default: scim_directory_sync_actor

        - `directory_id: string`

        - `workos_event_id: string`

        - `idp_connection_type: optional string or null`

      - `FederatedIdentityActor object`

        A federated external workload authenticated via a verified OIDC token.

        Carries the verified issuer, subject, and audience claims from the
        presented JWT.

        - `type: optional "federated_identity_actor"`

          default: federated_identity_actor

        - `issuer: string`

        - `subject: string`

        - `audience: optional array of string`

        - `ip_address: optional string or null`

        - `user_agent: optional string or null`

      - `FederatedActor object`

        An external identity asserted by a trusted provider — a cloud-provider
        gateway or a customer-registered federation issuer — acting without an
        Anthropic-provisioned account or service account.

        - `type: optional "federated_actor"`

          default: federated_actor

        - `provider: Aws or Azure or Gcp or Oidc`

          - `Aws object`

            Asserting party: the AWS account the organization is bound to.

            - `type: optional "aws"`

              default: aws

            - `account_id: string`

            - `signed_principal: string`

              The AWS-signed ARN of the IAM principal that requested the token.

          - `Azure object`

            Asserting party: the Azure subscription the organization is bound to.

            - `type: optional "azure"`

              default: azure

            - `subscription_id: string`

          - `Gcp object`

            Asserting party: the GCP project the organization is bound to.

            - `type: optional "gcp"`

              default: gcp

            - `project_number: string`

          - `Oidc object`

            Asserting party: a customer-registered OIDC federation issuer.

            - `type: optional "oidc"`

              default: oidc

            - `issuer: optional string or null`

              The federation issuer's URL. Null when the presented credential failed verification.

        - `ip_address: optional string or null`

        - `subject: optional string or null`

          The provider's verified identifier for the caller; its form depends on the provider.

        - `user_agent: optional string or null`

      - `AttestedDeviceActor object`

        An attested mobile device authenticated via Apple App Attest.

        - `type: optional "attested_device_actor"`

          default: attested_device_actor

        - `external_client_id: string`

        - `kid_hash: string`

        - `ip_address: optional string or null`

        - `user_agent: optional string or null`

    - `claude_artifact_id: string`

      Tagged ID of the artifact. The title, the file name and the contents are not recorded.

    - `export_format: "csv" or "docx" or "html" or 9 more`

      The format of the export. "unspecified" is any other format. Values may be added over time.

      - `"csv"`

      - `"docx"`

      - `"html"`

      - `"image"`

      - `"markdown"`

      - `"pdf"`

      - `"pptx"`

      - `"text"`

      - `"unspecified"`

      - `"video"`

      - `"xlsx"`

      - `"zip"`

    - `id: optional string`

      Unique identifier for the activity e.g. 'activity_abcd1234'

    - `acted_through: optional "claude_tool" or "unspecified" or null`

      The value is `claude_tool` if Claude made the export. In that case, `actor` identifies the person Claude acted for or the agent Claude acted as. The value is null if the export came from an artifact's page or code. This field is always present. Values may be added over time.

      - `"claude_tool"`

      - `"unspecified"`

    - `actor_outside_organization: optional boolean or null`

      True when the person, such as someone invited to the artifact by email, belongs to a different organization than the artifact owner's organization, where this activity is recorded. Always present.

    - `created_at: optional string`

      When this activity occurred.

      format: date-time

    - `export_destination: optional "device" or "google_drive" or "notion" or "unspecified" or null`

      Where the export went. "unspecified" is a Claude Docs document that was served as a file or as Markdown to copy, which may never have been saved. Always present. Values may be added over time.

      - `"device"`

      - `"google_drive"`

      - `"notion"`

      - `"unspecified"`

    - `organization_id: optional string or null`

      Organization ID this activity is associated with

    - `organization_uuid: optional string or null`

      Organization UUID where the activity occurred. Null when the activity is not tied to an organization (for example, login and logout events or calls to the Compliance API).

    - `size_bytes: optional number or null`

      The size of the exported file in bytes, or null when it is not known.

  - `ClaudeArtifactExternalSharingPermissionUpdated object`

    An organization admin allowed one artifact to be shared outside the organization by link while the organization-wide external sharing setting was off, or revoked that permission.

    - `type: optional "claude_artifact_external_sharing_permission_updated"`

      default: claude_artifact_external_sharing_permission_updated

    - `action: "allowed" or "revoked" or "unspecified"`

      Whether the permission was allowed or revoked.

      - `"allowed"`

      - `"revoked"`

      - `"unspecified"`

    - `actor: APIActor or UserActor or UnauthenticatedUserActor or 9 more`

      - `APIActor object`

        - `type: optional "api_actor"`

          default: api_actor

        - `api_key_id: string`

        - `ip_address: string`

        - `user_agent: string`

      - `UserActor object`

        - `type: optional "user_actor"`

          default: user_actor

        - `email_address: string`

          format: email

        - `ip_address: string`

        - `user_agent: string`

        - `user_id: string`

      - `UnauthenticatedUserActor object`

        - `type: optional "unauthenticated_user_actor"`

          default: unauthenticated_user_actor

        - `ip_address: string`

        - `user_agent: string`

        - `unauthenticated_email_address: optional string or null`

          format: email

      - `AnthropicActor object`

        - `type: optional "anthropic_actor"`

          default: anthropic_actor

        - `email_address: optional string or null`

          format: email

      - `SystemActor object`

        Automated background processing performed by Anthropic systems, acting
        without a user or customer credential.

        - `type: optional "system_actor"`

          default: system_actor

        - `service: optional string or null`

          Name of the automated process that performed the action, when known.

      - `AgentActor object`

        An agent acting under its own identity rather than a user's.

        - `type: optional "agent_actor"`

          default: agent_actor

        - `agent_id: string`

          The agent's ID, such as "cagt_01HX...".

      - `AdminAPIKeyActor object`

        - `type: optional "admin_api_key_actor"`

          default: admin_api_key_actor

        - `admin_api_key_id: string`

        - `ip_address: string`

        - `user_agent: string`

      - `ServiceAccountActor object`

        - `type: optional "service_account_actor"`

          default: service_account_actor

        - `ip_address: string`

        - `service_account_id: string`

        - `user_agent: string`

      - `ScimDirectorySyncActor object`

        - `type: optional "scim_directory_sync_actor"`

          default: scim_directory_sync_actor

        - `directory_id: string`

        - `workos_event_id: string`

        - `idp_connection_type: optional string or null`

      - `FederatedIdentityActor object`

        A federated external workload authenticated via a verified OIDC token.

        Carries the verified issuer, subject, and audience claims from the
        presented JWT.

        - `type: optional "federated_identity_actor"`

          default: federated_identity_actor

        - `issuer: string`

        - `subject: string`

        - `audience: optional array of string`

        - `ip_address: optional string or null`

        - `user_agent: optional string or null`

      - `FederatedActor object`

        An external identity asserted by a trusted provider — a cloud-provider
        gateway or a customer-registered federation issuer — acting without an
        Anthropic-provisioned account or service account.

        - `type: optional "federated_actor"`

          default: federated_actor

        - `provider: Aws or Azure or Gcp or Oidc`

          - `Aws object`

            Asserting party: the AWS account the organization is bound to.

            - `type: optional "aws"`

              default: aws

            - `account_id: string`

            - `signed_principal: string`

              The AWS-signed ARN of the IAM principal that requested the token.

          - `Azure object`

            Asserting party: the Azure subscription the organization is bound to.

            - `type: optional "azure"`

              default: azure

            - `subscription_id: string`

          - `Gcp object`

            Asserting party: the GCP project the organization is bound to.

            - `type: optional "gcp"`

              default: gcp

            - `project_number: string`

          - `Oidc object`

            Asserting party: a customer-registered OIDC federation issuer.

            - `type: optional "oidc"`

              default: oidc

            - `issuer: optional string or null`

              The federation issuer's URL. Null when the presented credential failed verification.

        - `ip_address: optional string or null`

        - `subject: optional string or null`

          The provider's verified identifier for the caller; its form depends on the provider.

        - `user_agent: optional string or null`

      - `AttestedDeviceActor object`

        An attested mobile device authenticated via Apple App Attest.

        - `type: optional "attested_device_actor"`

          default: attested_device_actor

        - `external_client_id: string`

        - `kid_hash: string`

        - `ip_address: optional string or null`

        - `user_agent: optional string or null`

    - `claude_artifact_id: string`

      Tagged ID of the artifact.

    - `id: optional string`

      Unique identifier for the activity e.g. 'activity_abcd1234'

    - `created_at: optional string`

      When this activity occurred.

      format: date-time

    - `organization_id: optional string or null`

      Organization ID this activity is associated with

    - `organization_uuid: optional string or null`

      Organization UUID where the activity occurred. Null when the activity is not tied to an organization (for example, login and logout events or calls to the Compliance API).

  - `ClaudeArtifactFolderCreated object`

    A folder for artifacts was created, inside another folder or in none.

    - `type: optional "claude_artifact_folder_created"`

      default: claude_artifact_folder_created

    - `actor: APIActor or UserActor or UnauthenticatedUserActor or 9 more`

      - `APIActor object`

        - `type: optional "api_actor"`

          default: api_actor

        - `api_key_id: string`

        - `ip_address: string`

        - `user_agent: string`

      - `UserActor object`

        - `type: optional "user_actor"`

          default: user_actor

        - `email_address: string`

          format: email

        - `ip_address: string`

        - `user_agent: string`

        - `user_id: string`

      - `UnauthenticatedUserActor object`

        - `type: optional "unauthenticated_user_actor"`

          default: unauthenticated_user_actor

        - `ip_address: string`

        - `user_agent: string`

        - `unauthenticated_email_address: optional string or null`

          format: email

      - `AnthropicActor object`

        - `type: optional "anthropic_actor"`

          default: anthropic_actor

        - `email_address: optional string or null`

          format: email

      - `SystemActor object`

        Automated background processing performed by Anthropic systems, acting
        without a user or customer credential.

        - `type: optional "system_actor"`

          default: system_actor

        - `service: optional string or null`

          Name of the automated process that performed the action, when known.

      - `AgentActor object`

        An agent acting under its own identity rather than a user's.

        - `type: optional "agent_actor"`

          default: agent_actor

        - `agent_id: string`

          The agent's ID, such as "cagt_01HX...".

      - `AdminAPIKeyActor object`

        - `type: optional "admin_api_key_actor"`

          default: admin_api_key_actor

        - `admin_api_key_id: string`

        - `ip_address: string`

        - `user_agent: string`

      - `ServiceAccountActor object`

        - `type: optional "service_account_actor"`

          default: service_account_actor

        - `ip_address: string`

        - `service_account_id: string`

        - `user_agent: string`

      - `ScimDirectorySyncActor object`

        - `type: optional "scim_directory_sync_actor"`

          default: scim_directory_sync_actor

        - `directory_id: string`

        - `workos_event_id: string`

        - `idp_connection_type: optional string or null`

      - `FederatedIdentityActor object`

        A federated external workload authenticated via a verified OIDC token.

        Carries the verified issuer, subject, and audience claims from the
        presented JWT.

        - `type: optional "federated_identity_actor"`

          default: federated_identity_actor

        - `issuer: string`

        - `subject: string`

        - `audience: optional array of string`

        - `ip_address: optional string or null`

        - `user_agent: optional string or null`

      - `FederatedActor object`

        An external identity asserted by a trusted provider — a cloud-provider
        gateway or a customer-registered federation issuer — acting without an
        Anthropic-provisioned account or service account.

        - `type: optional "federated_actor"`

          default: federated_actor

        - `provider: Aws or Azure or Gcp or Oidc`

          - `Aws object`

            Asserting party: the AWS account the organization is bound to.

            - `type: optional "aws"`

              default: aws

            - `account_id: string`

            - `signed_principal: string`

              The AWS-signed ARN of the IAM principal that requested the token.

          - `Azure object`

            Asserting party: the Azure subscription the organization is bound to.

            - `type: optional "azure"`

              default: azure

            - `subscription_id: string`

          - `Gcp object`

            Asserting party: the GCP project the organization is bound to.

            - `type: optional "gcp"`

              default: gcp

            - `project_number: string`

          - `Oidc object`

            Asserting party: a customer-registered OIDC federation issuer.

            - `type: optional "oidc"`

              default: oidc

            - `issuer: optional string or null`

              The federation issuer's URL. Null when the presented credential failed verification.

        - `ip_address: optional string or null`

        - `subject: optional string or null`

          The provider's verified identifier for the caller; its form depends on the provider.

        - `user_agent: optional string or null`

      - `AttestedDeviceActor object`

        An attested mobile device authenticated via Apple App Attest.

        - `type: optional "attested_device_actor"`

          default: attested_device_actor

        - `external_client_id: string`

        - `kid_hash: string`

        - `ip_address: optional string or null`

        - `user_agent: optional string or null`

    - `claude_artifact_folder_id: string`

      Tagged ID ("cfld_...") of the folder that was created.

    - `id: optional string`

      Unique identifier for the activity e.g. 'activity_abcd1234'

    - `created_at: optional string`

      When this activity occurred.

      format: date-time

    - `organization_id: optional string or null`

      Organization ID this activity is associated with

    - `organization_uuid: optional string or null`

      Organization UUID where the activity occurred. Null when the activity is not tied to an organization (for example, login and logout events or calls to the Compliance API).

    - `parent_claude_artifact_folder_id: optional string or null`

      Tagged ID ("cfld_...") of the folder that the new folder was created directly inside; absent when it was created in no other folder.

  - `ClaudeArtifactFolderMoved object`

    A folder for artifacts was moved into, out of or between other folders, by its owner or by someone else, whether or not a folder is shared; the artifacts and folders inside it moved with it and were not recorded as moves of their own.

    - `type: optional "claude_artifact_folder_moved"`

      default: claude_artifact_folder_moved

    - `actor: APIActor or UserActor or UnauthenticatedUserActor or 9 more`

      - `APIActor object`

        - `type: optional "api_actor"`

          default: api_actor

        - `api_key_id: string`

        - `ip_address: string`

        - `user_agent: string`

      - `UserActor object`

        - `type: optional "user_actor"`

          default: user_actor

        - `email_address: string`

          format: email

        - `ip_address: string`

        - `user_agent: string`

        - `user_id: string`

      - `UnauthenticatedUserActor object`

        - `type: optional "unauthenticated_user_actor"`

          default: unauthenticated_user_actor

        - `ip_address: string`

        - `user_agent: string`

        - `unauthenticated_email_address: optional string or null`

          format: email

      - `AnthropicActor object`

        - `type: optional "anthropic_actor"`

          default: anthropic_actor

        - `email_address: optional string or null`

          format: email

      - `SystemActor object`

        Automated background processing performed by Anthropic systems, acting
        without a user or customer credential.

        - `type: optional "system_actor"`

          default: system_actor

        - `service: optional string or null`

          Name of the automated process that performed the action, when known.

      - `AgentActor object`

        An agent acting under its own identity rather than a user's.

        - `type: optional "agent_actor"`

          default: agent_actor

        - `agent_id: string`

          The agent's ID, such as "cagt_01HX...".

      - `AdminAPIKeyActor object`

        - `type: optional "admin_api_key_actor"`

          default: admin_api_key_actor

        - `admin_api_key_id: string`

        - `ip_address: string`

        - `user_agent: string`

      - `ServiceAccountActor object`

        - `type: optional "service_account_actor"`

          default: service_account_actor

        - `ip_address: string`

        - `service_account_id: string`

        - `user_agent: string`

      - `ScimDirectorySyncActor object`

        - `type: optional "scim_directory_sync_actor"`

          default: scim_directory_sync_actor

        - `directory_id: string`

        - `workos_event_id: string`

        - `idp_connection_type: optional string or null`

      - `FederatedIdentityActor object`

        A federated external workload authenticated via a verified OIDC token.

        Carries the verified issuer, subject, and audience claims from the
        presented JWT.

        - `type: optional "federated_identity_actor"`

          default: federated_identity_actor

        - `issuer: string`

        - `subject: string`

        - `audience: optional array of string`

        - `ip_address: optional string or null`

        - `user_agent: optional string or null`

      - `FederatedActor object`

        An external identity asserted by a trusted provider — a cloud-provider
        gateway or a customer-registered federation issuer — acting without an
        Anthropic-provisioned account or service account.

        - `type: optional "federated_actor"`

          default: federated_actor

        - `provider: Aws or Azure or Gcp or Oidc`

          - `Aws object`

            Asserting party: the AWS account the organization is bound to.

            - `type: optional "aws"`

              default: aws

            - `account_id: string`

            - `signed_principal: string`

              The AWS-signed ARN of the IAM principal that requested the token.

          - `Azure object`

            Asserting party: the Azure subscription the organization is bound to.

            - `type: optional "azure"`

              default: azure

            - `subscription_id: string`

          - `Gcp object`

            Asserting party: the GCP project the organization is bound to.

            - `type: optional "gcp"`

              default: gcp

            - `project_number: string`

          - `Oidc object`

            Asserting party: a customer-registered OIDC federation issuer.

            - `type: optional "oidc"`

              default: oidc

            - `issuer: optional string or null`

              The federation issuer's URL. Null when the presented credential failed verification.

        - `ip_address: optional string or null`

        - `subject: optional string or null`

          The provider's verified identifier for the caller; its form depends on the provider.

        - `user_agent: optional string or null`

      - `AttestedDeviceActor object`

        An attested mobile device authenticated via Apple App Attest.

        - `type: optional "attested_device_actor"`

          default: attested_device_actor

        - `external_client_id: string`

        - `kid_hash: string`

        - `ip_address: optional string or null`

        - `user_agent: optional string or null`

    - `claude_artifact_folder_id: string`

      Tagged ID ("cfld_...") of the folder that was moved.

    - `id: optional string`

      Unique identifier for the activity e.g. 'activity_abcd1234'

    - `created_at: optional string`

      When this activity occurred.

      format: date-time

    - `member_gained_count: optional number or null`

      The number of people with whom a folder containing the moved folder, directly or through other folders, was individually shared after the move and none was before; people who gained access only another way, such as through a group or organization-wide sharing, are not counted, so zero does not mean that nobody gained access, and those counted can already have had access another way, for example through the moved folder's own sharing; absent when it could not be determined.

    - `member_lost_count: optional number or null`

      The number of people with whom a folder containing the moved folder, directly or through other folders, was individually shared before the move and none was after; people who had access only another way, such as through a group or organization-wide sharing, are not counted, so zero does not mean that nobody lost access, and those counted can still have access another way, for example through the moved folder's own sharing; absent when it could not be determined.

    - `member_lowered_count: optional number or null`

      The number of people with whom a folder containing the moved folder, directly or through other folders, was individually shared both before and after the move, at a lower access level after than before; a person's level is the highest that any of those folders gave them, and the moved folder's own sharing is not compared; absent when it could not be determined.

    - `member_raised_count: optional number or null`

      The number of people with whom a folder containing the moved folder, directly or through other folders, was individually shared both before and after the move, at a higher access level after than before; a person's level is the highest that any of those folders gave them, and the moved folder's own sharing is not compared; absent when it could not be determined.

    - `moved_by_owner: optional boolean or null`

      True when the person who moved the folder was its owner, false when it was someone else.

    - `organization_id: optional string or null`

      Organization ID this activity is associated with

    - `organization_sharing_change: optional "gained" or "lost" or "lowered" or 3 more or null`

      How the move changed the sharing with the whole organization of the folders containing the moved folder, directly or through other folders, by the highest access level that any of them gave the whole organization before and after the move: `gained` when none gave any before and one did after, `lost` when one did before and none did after, `raised` or `lowered` when that level was higher or lower after the move, `unchanged` when it was the same or none gave any; this follows the sharing saved on those folders, which can differ from who can open them, for example while sharing with the whole organization is turned off; the moved folder's own sharing is not compared; absent when it could not be determined.

      - `"gained"`

      - `"lost"`

      - `"lowered"`

      - `"raised"`

      - `"unchanged"`

      - `"unspecified"`

    - `organization_uuid: optional string or null`

      Organization UUID where the activity occurred. Null when the activity is not tied to an organization (for example, login and logout events or calls to the Compliance API).

    - `parent_claude_artifact_folder_id: optional string or null`

      Tagged ID ("cfld_...") of the folder that directly contained the moved folder after the move; absent when the moved folder was left in no other folder.

    - `previous_parent_claude_artifact_folder_id: optional string or null`

      Tagged ID ("cfld_...") of the folder that directly contained the moved folder before the move; absent when the moved folder was in no other folder, or when that could not be determined.

  - `ClaudeArtifactInviteAccepted object`

    Someone outside the organization signed in with a verified account and accepted an invitation to an artifact, and can now open it; recorded in the artifact owner's organization. The person who accepted is identified by `invitee_user_id`.

    - `type: optional "claude_artifact_invite_accepted"`

      default: claude_artifact_invite_accepted

    - `actor: APIActor or UserActor or UnauthenticatedUserActor or 9 more`

      - `APIActor object`

        - `type: optional "api_actor"`

          default: api_actor

        - `api_key_id: string`

        - `ip_address: string`

        - `user_agent: string`

      - `UserActor object`

        - `type: optional "user_actor"`

          default: user_actor

        - `email_address: string`

          format: email

        - `ip_address: string`

        - `user_agent: string`

        - `user_id: string`

      - `UnauthenticatedUserActor object`

        - `type: optional "unauthenticated_user_actor"`

          default: unauthenticated_user_actor

        - `ip_address: string`

        - `user_agent: string`

        - `unauthenticated_email_address: optional string or null`

          format: email

      - `AnthropicActor object`

        - `type: optional "anthropic_actor"`

          default: anthropic_actor

        - `email_address: optional string or null`

          format: email

      - `SystemActor object`

        Automated background processing performed by Anthropic systems, acting
        without a user or customer credential.

        - `type: optional "system_actor"`

          default: system_actor

        - `service: optional string or null`

          Name of the automated process that performed the action, when known.

      - `AgentActor object`

        An agent acting under its own identity rather than a user's.

        - `type: optional "agent_actor"`

          default: agent_actor

        - `agent_id: string`

          The agent's ID, such as "cagt_01HX...".

      - `AdminAPIKeyActor object`

        - `type: optional "admin_api_key_actor"`

          default: admin_api_key_actor

        - `admin_api_key_id: string`

        - `ip_address: string`

        - `user_agent: string`

      - `ServiceAccountActor object`

        - `type: optional "service_account_actor"`

          default: service_account_actor

        - `ip_address: string`

        - `service_account_id: string`

        - `user_agent: string`

      - `ScimDirectorySyncActor object`

        - `type: optional "scim_directory_sync_actor"`

          default: scim_directory_sync_actor

        - `directory_id: string`

        - `workos_event_id: string`

        - `idp_connection_type: optional string or null`

      - `FederatedIdentityActor object`

        A federated external workload authenticated via a verified OIDC token.

        Carries the verified issuer, subject, and audience claims from the
        presented JWT.

        - `type: optional "federated_identity_actor"`

          default: federated_identity_actor

        - `issuer: string`

        - `subject: string`

        - `audience: optional array of string`

        - `ip_address: optional string or null`

        - `user_agent: optional string or null`

      - `FederatedActor object`

        An external identity asserted by a trusted provider — a cloud-provider
        gateway or a customer-registered federation issuer — acting without an
        Anthropic-provisioned account or service account.

        - `type: optional "federated_actor"`

          default: federated_actor

        - `provider: Aws or Azure or Gcp or Oidc`

          - `Aws object`

            Asserting party: the AWS account the organization is bound to.

            - `type: optional "aws"`

              default: aws

            - `account_id: string`

            - `signed_principal: string`

              The AWS-signed ARN of the IAM principal that requested the token.

          - `Azure object`

            Asserting party: the Azure subscription the organization is bound to.

            - `type: optional "azure"`

              default: azure

            - `subscription_id: string`

          - `Gcp object`

            Asserting party: the GCP project the organization is bound to.

            - `type: optional "gcp"`

              default: gcp

            - `project_number: string`

          - `Oidc object`

            Asserting party: a customer-registered OIDC federation issuer.

            - `type: optional "oidc"`

              default: oidc

            - `issuer: optional string or null`

              The federation issuer's URL. Null when the presented credential failed verification.

        - `ip_address: optional string or null`

        - `subject: optional string or null`

          The provider's verified identifier for the caller; its form depends on the provider.

        - `user_agent: optional string or null`

      - `AttestedDeviceActor object`

        An attested mobile device authenticated via Apple App Attest.

        - `type: optional "attested_device_actor"`

          default: attested_device_actor

        - `external_client_id: string`

        - `kid_hash: string`

        - `ip_address: optional string or null`

        - `user_agent: optional string or null`

    - `claude_artifact_id: string`

      Tagged ID of the artifact the invitation is for.

    - `claude_artifact_invite_id: string`

      Tagged ID of the invitation that was accepted.

    - `invitee_email: string`

      Email address the invitation was sent to. If it was accepted with an account that has a different address, this is a placeholder ending in `@accepted-by-link.invalid`, and the created activity with the same invitation ID has the address.

    - `invitee_user_id: string`

      Tagged user ID of the account outside the organization that accepted the invitation.

    - `role: string`

      The access level the invitation grants, for example `reader`.

    - `id: optional string`

      Unique identifier for the activity e.g. 'activity_abcd1234'

    - `created_at: optional string`

      When this activity occurred.

      format: date-time

    - `organization_id: optional string or null`

      Organization ID this activity is associated with

    - `organization_uuid: optional string or null`

      Organization UUID where the activity occurred. Null when the activity is not tied to an organization (for example, login and logout events or calls to the Compliance API).

  - `ClaudeArtifactInviteCreated object`

    A member invited (or re-invited) an email address outside the organization to an artifact; recorded in the artifact owner's organization with the inviting member as the actor.

    - `type: optional "claude_artifact_invite_created"`

      default: claude_artifact_invite_created

    - `actor: APIActor or UserActor or UnauthenticatedUserActor or 9 more`

      - `APIActor object`

        - `type: optional "api_actor"`

          default: api_actor

        - `api_key_id: string`

        - `ip_address: string`

        - `user_agent: string`

      - `UserActor object`

        - `type: optional "user_actor"`

          default: user_actor

        - `email_address: string`

          format: email

        - `ip_address: string`

        - `user_agent: string`

        - `user_id: string`

      - `UnauthenticatedUserActor object`

        - `type: optional "unauthenticated_user_actor"`

          default: unauthenticated_user_actor

        - `ip_address: string`

        - `user_agent: string`

        - `unauthenticated_email_address: optional string or null`

          format: email

      - `AnthropicActor object`

        - `type: optional "anthropic_actor"`

          default: anthropic_actor

        - `email_address: optional string or null`

          format: email

      - `SystemActor object`

        Automated background processing performed by Anthropic systems, acting
        without a user or customer credential.

        - `type: optional "system_actor"`

          default: system_actor

        - `service: optional string or null`

          Name of the automated process that performed the action, when known.

      - `AgentActor object`

        An agent acting under its own identity rather than a user's.

        - `type: optional "agent_actor"`

          default: agent_actor

        - `agent_id: string`

          The agent's ID, such as "cagt_01HX...".

      - `AdminAPIKeyActor object`

        - `type: optional "admin_api_key_actor"`

          default: admin_api_key_actor

        - `admin_api_key_id: string`

        - `ip_address: string`

        - `user_agent: string`

      - `ServiceAccountActor object`

        - `type: optional "service_account_actor"`

          default: service_account_actor

        - `ip_address: string`

        - `service_account_id: string`

        - `user_agent: string`

      - `ScimDirectorySyncActor object`

        - `type: optional "scim_directory_sync_actor"`

          default: scim_directory_sync_actor

        - `directory_id: string`

        - `workos_event_id: string`

        - `idp_connection_type: optional string or null`

      - `FederatedIdentityActor object`

        A federated external workload authenticated via a verified OIDC token.

        Carries the verified issuer, subject, and audience claims from the
        presented JWT.

        - `type: optional "federated_identity_actor"`

          default: federated_identity_actor

        - `issuer: string`

        - `subject: string`

        - `audience: optional array of string`

        - `ip_address: optional string or null`

        - `user_agent: optional string or null`

      - `FederatedActor object`

        An external identity asserted by a trusted provider — a cloud-provider
        gateway or a customer-registered federation issuer — acting without an
        Anthropic-provisioned account or service account.

        - `type: optional "federated_actor"`

          default: federated_actor

        - `provider: Aws or Azure or Gcp or Oidc`

          - `Aws object`

            Asserting party: the AWS account the organization is bound to.

            - `type: optional "aws"`

              default: aws

            - `account_id: string`

            - `signed_principal: string`

              The AWS-signed ARN of the IAM principal that requested the token.

          - `Azure object`

            Asserting party: the Azure subscription the organization is bound to.

            - `type: optional "azure"`

              default: azure

            - `subscription_id: string`

          - `Gcp object`

            Asserting party: the GCP project the organization is bound to.

            - `type: optional "gcp"`

              default: gcp

            - `project_number: string`

          - `Oidc object`

            Asserting party: a customer-registered OIDC federation issuer.

            - `type: optional "oidc"`

              default: oidc

            - `issuer: optional string or null`

              The federation issuer's URL. Null when the presented credential failed verification.

        - `ip_address: optional string or null`

        - `subject: optional string or null`

          The provider's verified identifier for the caller; its form depends on the provider.

        - `user_agent: optional string or null`

      - `AttestedDeviceActor object`

        An attested mobile device authenticated via Apple App Attest.

        - `type: optional "attested_device_actor"`

          default: attested_device_actor

        - `external_client_id: string`

        - `kid_hash: string`

        - `ip_address: optional string or null`

        - `user_agent: optional string or null`

    - `claude_artifact_id: string`

      Tagged ID of the artifact the invitation is for.

    - `claude_artifact_invite_id: string`

      Tagged ID of the invitation; the same ID appears on the accepted, role-updated and revoked activities for this invitation, including a later re-invitation of the same address, unless it was accepted with an account that has a different address.

    - `invitee_email: string`

      Email address the invitation was sent to.

    - `role: string`

      The access level the invitation grants, for example `reader`.

    - `id: optional string`

      Unique identifier for the activity e.g. 'activity_abcd1234'

    - `created_at: optional string`

      When this activity occurred.

      format: date-time

    - `organization_id: optional string or null`

      Organization ID this activity is associated with

    - `organization_uuid: optional string or null`

      Organization UUID where the activity occurred. Null when the activity is not tied to an organization (for example, login and logout events or calls to the Compliance API).

  - `ClaudeArtifactInviteRevoked object`

    A member withdrew an invitation to an artifact for someone outside the organization, removing any access that invitation had granted; recorded in the artifact owner's organization with that member as the actor.

    - `type: optional "claude_artifact_invite_revoked"`

      default: claude_artifact_invite_revoked

    - `actor: APIActor or UserActor or UnauthenticatedUserActor or 9 more`

      - `APIActor object`

        - `type: optional "api_actor"`

          default: api_actor

        - `api_key_id: string`

        - `ip_address: string`

        - `user_agent: string`

      - `UserActor object`

        - `type: optional "user_actor"`

          default: user_actor

        - `email_address: string`

          format: email

        - `ip_address: string`

        - `user_agent: string`

        - `user_id: string`

      - `UnauthenticatedUserActor object`

        - `type: optional "unauthenticated_user_actor"`

          default: unauthenticated_user_actor

        - `ip_address: string`

        - `user_agent: string`

        - `unauthenticated_email_address: optional string or null`

          format: email

      - `AnthropicActor object`

        - `type: optional "anthropic_actor"`

          default: anthropic_actor

        - `email_address: optional string or null`

          format: email

      - `SystemActor object`

        Automated background processing performed by Anthropic systems, acting
        without a user or customer credential.

        - `type: optional "system_actor"`

          default: system_actor

        - `service: optional string or null`

          Name of the automated process that performed the action, when known.

      - `AgentActor object`

        An agent acting under its own identity rather than a user's.

        - `type: optional "agent_actor"`

          default: agent_actor

        - `agent_id: string`

          The agent's ID, such as "cagt_01HX...".

      - `AdminAPIKeyActor object`

        - `type: optional "admin_api_key_actor"`

          default: admin_api_key_actor

        - `admin_api_key_id: string`

        - `ip_address: string`

        - `user_agent: string`

      - `ServiceAccountActor object`

        - `type: optional "service_account_actor"`

          default: service_account_actor

        - `ip_address: string`

        - `service_account_id: string`

        - `user_agent: string`

      - `ScimDirectorySyncActor object`

        - `type: optional "scim_directory_sync_actor"`

          default: scim_directory_sync_actor

        - `directory_id: string`

        - `workos_event_id: string`

        - `idp_connection_type: optional string or null`

      - `FederatedIdentityActor object`

        A federated external workload authenticated via a verified OIDC token.

        Carries the verified issuer, subject, and audience claims from the
        presented JWT.

        - `type: optional "federated_identity_actor"`

          default: federated_identity_actor

        - `issuer: string`

        - `subject: string`

        - `audience: optional array of string`

        - `ip_address: optional string or null`

        - `user_agent: optional string or null`

      - `FederatedActor object`

        An external identity asserted by a trusted provider — a cloud-provider
        gateway or a customer-registered federation issuer — acting without an
        Anthropic-provisioned account or service account.

        - `type: optional "federated_actor"`

          default: federated_actor

        - `provider: Aws or Azure or Gcp or Oidc`

          - `Aws object`

            Asserting party: the AWS account the organization is bound to.

            - `type: optional "aws"`

              default: aws

            - `account_id: string`

            - `signed_principal: string`

              The AWS-signed ARN of the IAM principal that requested the token.

          - `Azure object`

            Asserting party: the Azure subscription the organization is bound to.

            - `type: optional "azure"`

              default: azure

            - `subscription_id: string`

          - `Gcp object`

            Asserting party: the GCP project the organization is bound to.

            - `type: optional "gcp"`

              default: gcp

            - `project_number: string`

          - `Oidc object`

            Asserting party: a customer-registered OIDC federation issuer.

            - `type: optional "oidc"`

              default: oidc

            - `issuer: optional string or null`

              The federation issuer's URL. Null when the presented credential failed verification.

        - `ip_address: optional string or null`

        - `subject: optional string or null`

          The provider's verified identifier for the caller; its form depends on the provider.

        - `user_agent: optional string or null`

      - `AttestedDeviceActor object`

        An attested mobile device authenticated via Apple App Attest.

        - `type: optional "attested_device_actor"`

          default: attested_device_actor

        - `external_client_id: string`

        - `kid_hash: string`

        - `ip_address: optional string or null`

        - `user_agent: optional string or null`

    - `claude_artifact_id: string`

      Tagged ID of the artifact the invitation was for.

    - `claude_artifact_invite_id: string`

      Tagged ID of the invitation that was withdrawn.

    - `invitee_email: string`

      Email address the invitation was sent to. If it was accepted with an account that has a different address, this is a placeholder ending in `@accepted-by-link.invalid`, and the created activity with the same invitation ID has the address.

    - `role: string`

      The access level the invitation granted, for example `reader`.

    - `id: optional string`

      Unique identifier for the activity e.g. 'activity_abcd1234'

    - `created_at: optional string`

      When this activity occurred.

      format: date-time

    - `invitee_user_id: optional string or null`

      Tagged user ID of the account outside the organization that had accepted the invitation; absent when it was withdrawn before anyone accepted.

    - `organization_id: optional string or null`

      Organization ID this activity is associated with

    - `organization_uuid: optional string or null`

      Organization UUID where the activity occurred. Null when the activity is not tied to an organization (for example, login and logout events or calls to the Compliance API).

  - `ClaudeArtifactInviteRoleUpdated object`

    A member changed the access level of an email invitation to an artifact for someone outside the organization, whether the invitation was still pending or had been accepted; recorded in the artifact owner's organization with that member as the actor.

    - `type: optional "claude_artifact_invite_role_updated"`

      default: claude_artifact_invite_role_updated

    - `actor: APIActor or UserActor or UnauthenticatedUserActor or 9 more`

      - `APIActor object`

        - `type: optional "api_actor"`

          default: api_actor

        - `api_key_id: string`

        - `ip_address: string`

        - `user_agent: string`

      - `UserActor object`

        - `type: optional "user_actor"`

          default: user_actor

        - `email_address: string`

          format: email

        - `ip_address: string`

        - `user_agent: string`

        - `user_id: string`

      - `UnauthenticatedUserActor object`

        - `type: optional "unauthenticated_user_actor"`

          default: unauthenticated_user_actor

        - `ip_address: string`

        - `user_agent: string`

        - `unauthenticated_email_address: optional string or null`

          format: email

      - `AnthropicActor object`

        - `type: optional "anthropic_actor"`

          default: anthropic_actor

        - `email_address: optional string or null`

          format: email

      - `SystemActor object`

        Automated background processing performed by Anthropic systems, acting
        without a user or customer credential.

        - `type: optional "system_actor"`

          default: system_actor

        - `service: optional string or null`

          Name of the automated process that performed the action, when known.

      - `AgentActor object`

        An agent acting under its own identity rather than a user's.

        - `type: optional "agent_actor"`

          default: agent_actor

        - `agent_id: string`

          The agent's ID, such as "cagt_01HX...".

      - `AdminAPIKeyActor object`

        - `type: optional "admin_api_key_actor"`

          default: admin_api_key_actor

        - `admin_api_key_id: string`

        - `ip_address: string`

        - `user_agent: string`

      - `ServiceAccountActor object`

        - `type: optional "service_account_actor"`

          default: service_account_actor

        - `ip_address: string`

        - `service_account_id: string`

        - `user_agent: string`

      - `ScimDirectorySyncActor object`

        - `type: optional "scim_directory_sync_actor"`

          default: scim_directory_sync_actor

        - `directory_id: string`

        - `workos_event_id: string`

        - `idp_connection_type: optional string or null`

      - `FederatedIdentityActor object`

        A federated external workload authenticated via a verified OIDC token.

        Carries the verified issuer, subject, and audience claims from the
        presented JWT.

        - `type: optional "federated_identity_actor"`

          default: federated_identity_actor

        - `issuer: string`

        - `subject: string`

        - `audience: optional array of string`

        - `ip_address: optional string or null`

        - `user_agent: optional string or null`

      - `FederatedActor object`

        An external identity asserted by a trusted provider — a cloud-provider
        gateway or a customer-registered federation issuer — acting without an
        Anthropic-provisioned account or service account.

        - `type: optional "federated_actor"`

          default: federated_actor

        - `provider: Aws or Azure or Gcp or Oidc`

          - `Aws object`

            Asserting party: the AWS account the organization is bound to.

            - `type: optional "aws"`

              default: aws

            - `account_id: string`

            - `signed_principal: string`

              The AWS-signed ARN of the IAM principal that requested the token.

          - `Azure object`

            Asserting party: the Azure subscription the organization is bound to.

            - `type: optional "azure"`

              default: azure

            - `subscription_id: string`

          - `Gcp object`

            Asserting party: the GCP project the organization is bound to.

            - `type: optional "gcp"`

              default: gcp

            - `project_number: string`

          - `Oidc object`

            Asserting party: a customer-registered OIDC federation issuer.

            - `type: optional "oidc"`

              default: oidc

            - `issuer: optional string or null`

              The federation issuer's URL. Null when the presented credential failed verification.

        - `ip_address: optional string or null`

        - `subject: optional string or null`

          The provider's verified identifier for the caller; its form depends on the provider.

        - `user_agent: optional string or null`

      - `AttestedDeviceActor object`

        An attested mobile device authenticated via Apple App Attest.

        - `type: optional "attested_device_actor"`

          default: attested_device_actor

        - `external_client_id: string`

        - `kid_hash: string`

        - `ip_address: optional string or null`

        - `user_agent: optional string or null`

    - `claude_artifact_id: string`

      Tagged ID of the artifact the invitation is for.

    - `claude_artifact_invite_id: string`

      Tagged ID of the invitation whose access level was changed.

    - `invitee_email: string`

      Email address the invitation was sent to. If it was accepted with an account that has a different address, this is a placeholder ending in `@accepted-by-link.invalid`, and the created activity with the same invitation ID has the address.

    - `role: string`

      The access level the invitation grants after the change, for example `reader`.

    - `id: optional string`

      Unique identifier for the activity e.g. 'activity_abcd1234'

    - `created_at: optional string`

      When this activity occurred.

      format: date-time

    - `invitee_user_id: optional string or null`

      Tagged user ID of the account outside the organization that had accepted the invitation; absent while the invitation is pending.

    - `organization_id: optional string or null`

      Organization ID this activity is associated with

    - `organization_uuid: optional string or null`

      Organization UUID where the activity occurred. Null when the activity is not tied to an organization (for example, login and logout events or calls to the Compliance API).

    - `previous_role: optional string or null`

      The access level the invitation granted before the change, for example `commenter`.

  - `ClaudeArtifactListingLockUpdated object`

    An organization admin locked an artifact as unlisted, so that its owner cannot list it again, or removed the lock. A lock does not change who can open the artifact.

    - `type: optional "claude_artifact_listing_lock_updated"`

      default: claude_artifact_listing_lock_updated

    - `action: "locked" or "unlocked" or "unspecified"`

      Whether the artifact was locked or unlocked.

      - `"locked"`

      - `"unlocked"`

      - `"unspecified"`

    - `actor: APIActor or UserActor or UnauthenticatedUserActor or 9 more`

      - `APIActor object`

        - `type: optional "api_actor"`

          default: api_actor

        - `api_key_id: string`

        - `ip_address: string`

        - `user_agent: string`

      - `UserActor object`

        - `type: optional "user_actor"`

          default: user_actor

        - `email_address: string`

          format: email

        - `ip_address: string`

        - `user_agent: string`

        - `user_id: string`

      - `UnauthenticatedUserActor object`

        - `type: optional "unauthenticated_user_actor"`

          default: unauthenticated_user_actor

        - `ip_address: string`

        - `user_agent: string`

        - `unauthenticated_email_address: optional string or null`

          format: email

      - `AnthropicActor object`

        - `type: optional "anthropic_actor"`

          default: anthropic_actor

        - `email_address: optional string or null`

          format: email

      - `SystemActor object`

        Automated background processing performed by Anthropic systems, acting
        without a user or customer credential.

        - `type: optional "system_actor"`

          default: system_actor

        - `service: optional string or null`

          Name of the automated process that performed the action, when known.

      - `AgentActor object`

        An agent acting under its own identity rather than a user's.

        - `type: optional "agent_actor"`

          default: agent_actor

        - `agent_id: string`

          The agent's ID, such as "cagt_01HX...".

      - `AdminAPIKeyActor object`

        - `type: optional "admin_api_key_actor"`

          default: admin_api_key_actor

        - `admin_api_key_id: string`

        - `ip_address: string`

        - `user_agent: string`

      - `ServiceAccountActor object`

        - `type: optional "service_account_actor"`

          default: service_account_actor

        - `ip_address: string`

        - `service_account_id: string`

        - `user_agent: string`

      - `ScimDirectorySyncActor object`

        - `type: optional "scim_directory_sync_actor"`

          default: scim_directory_sync_actor

        - `directory_id: string`

        - `workos_event_id: string`

        - `idp_connection_type: optional string or null`

      - `FederatedIdentityActor object`

        A federated external workload authenticated via a verified OIDC token.

        Carries the verified issuer, subject, and audience claims from the
        presented JWT.

        - `type: optional "federated_identity_actor"`

          default: federated_identity_actor

        - `issuer: string`

        - `subject: string`

        - `audience: optional array of string`

        - `ip_address: optional string or null`

        - `user_agent: optional string or null`

      - `FederatedActor object`

        An external identity asserted by a trusted provider — a cloud-provider
        gateway or a customer-registered federation issuer — acting without an
        Anthropic-provisioned account or service account.

        - `type: optional "federated_actor"`

          default: federated_actor

        - `provider: Aws or Azure or Gcp or Oidc`

          - `Aws object`

            Asserting party: the AWS account the organization is bound to.

            - `type: optional "aws"`

              default: aws

            - `account_id: string`

            - `signed_principal: string`

              The AWS-signed ARN of the IAM principal that requested the token.

          - `Azure object`

            Asserting party: the Azure subscription the organization is bound to.

            - `type: optional "azure"`

              default: azure

            - `subscription_id: string`

          - `Gcp object`

            Asserting party: the GCP project the organization is bound to.

            - `type: optional "gcp"`

              default: gcp

            - `project_number: string`

          - `Oidc object`

            Asserting party: a customer-registered OIDC federation issuer.

            - `type: optional "oidc"`

              default: oidc

            - `issuer: optional string or null`

              The federation issuer's URL. Null when the presented credential failed verification.

        - `ip_address: optional string or null`

        - `subject: optional string or null`

          The provider's verified identifier for the caller; its form depends on the provider.

        - `user_agent: optional string or null`

      - `AttestedDeviceActor object`

        An attested mobile device authenticated via Apple App Attest.

        - `type: optional "attested_device_actor"`

          default: attested_device_actor

        - `external_client_id: string`

        - `kid_hash: string`

        - `ip_address: optional string or null`

        - `user_agent: optional string or null`

    - `claude_artifact_id: string`

      Tagged ID of the artifact that was locked or unlocked.

    - `id: optional string`

      Unique identifier for the activity e.g. 'activity_abcd1234'

    - `created_at: optional string`

      When this activity occurred.

      format: date-time

    - `organization_id: optional string or null`

      Organization ID this activity is associated with

    - `organization_uuid: optional string or null`

      Organization UUID where the activity occurred. Null when the activity is not tied to an organization (for example, login and logout events or calls to the Compliance API).

  - `ClaudeArtifactMoved object`

    An artifact was moved into, out of or between folders, by its owner or by someone else, whether or not a folder is shared; an artifact that leaves its folder as part of another event, such as its own deletion or the erasure of an account, might not be recorded as a move.

    - `type: optional "claude_artifact_moved"`

      default: claude_artifact_moved

    - `actor: APIActor or UserActor or UnauthenticatedUserActor or 9 more`

      - `APIActor object`

        - `type: optional "api_actor"`

          default: api_actor

        - `api_key_id: string`

        - `ip_address: string`

        - `user_agent: string`

      - `UserActor object`

        - `type: optional "user_actor"`

          default: user_actor

        - `email_address: string`

          format: email

        - `ip_address: string`

        - `user_agent: string`

        - `user_id: string`

      - `UnauthenticatedUserActor object`

        - `type: optional "unauthenticated_user_actor"`

          default: unauthenticated_user_actor

        - `ip_address: string`

        - `user_agent: string`

        - `unauthenticated_email_address: optional string or null`

          format: email

      - `AnthropicActor object`

        - `type: optional "anthropic_actor"`

          default: anthropic_actor

        - `email_address: optional string or null`

          format: email

      - `SystemActor object`

        Automated background processing performed by Anthropic systems, acting
        without a user or customer credential.

        - `type: optional "system_actor"`

          default: system_actor

        - `service: optional string or null`

          Name of the automated process that performed the action, when known.

      - `AgentActor object`

        An agent acting under its own identity rather than a user's.

        - `type: optional "agent_actor"`

          default: agent_actor

        - `agent_id: string`

          The agent's ID, such as "cagt_01HX...".

      - `AdminAPIKeyActor object`

        - `type: optional "admin_api_key_actor"`

          default: admin_api_key_actor

        - `admin_api_key_id: string`

        - `ip_address: string`

        - `user_agent: string`

      - `ServiceAccountActor object`

        - `type: optional "service_account_actor"`

          default: service_account_actor

        - `ip_address: string`

        - `service_account_id: string`

        - `user_agent: string`

      - `ScimDirectorySyncActor object`

        - `type: optional "scim_directory_sync_actor"`

          default: scim_directory_sync_actor

        - `directory_id: string`

        - `workos_event_id: string`

        - `idp_connection_type: optional string or null`

      - `FederatedIdentityActor object`

        A federated external workload authenticated via a verified OIDC token.

        Carries the verified issuer, subject, and audience claims from the
        presented JWT.

        - `type: optional "federated_identity_actor"`

          default: federated_identity_actor

        - `issuer: string`

        - `subject: string`

        - `audience: optional array of string`

        - `ip_address: optional string or null`

        - `user_agent: optional string or null`

      - `FederatedActor object`

        An external identity asserted by a trusted provider — a cloud-provider
        gateway or a customer-registered federation issuer — acting without an
        Anthropic-provisioned account or service account.

        - `type: optional "federated_actor"`

          default: federated_actor

        - `provider: Aws or Azure or Gcp or Oidc`

          - `Aws object`

            Asserting party: the AWS account the organization is bound to.

            - `type: optional "aws"`

              default: aws

            - `account_id: string`

            - `signed_principal: string`

              The AWS-signed ARN of the IAM principal that requested the token.

          - `Azure object`

            Asserting party: the Azure subscription the organization is bound to.

            - `type: optional "azure"`

              default: azure

            - `subscription_id: string`

          - `Gcp object`

            Asserting party: the GCP project the organization is bound to.

            - `type: optional "gcp"`

              default: gcp

            - `project_number: string`

          - `Oidc object`

            Asserting party: a customer-registered OIDC federation issuer.

            - `type: optional "oidc"`

              default: oidc

            - `issuer: optional string or null`

              The federation issuer's URL. Null when the presented credential failed verification.

        - `ip_address: optional string or null`

        - `subject: optional string or null`

          The provider's verified identifier for the caller; its form depends on the provider.

        - `user_agent: optional string or null`

      - `AttestedDeviceActor object`

        An attested mobile device authenticated via Apple App Attest.

        - `type: optional "attested_device_actor"`

          default: attested_device_actor

        - `external_client_id: string`

        - `kid_hash: string`

        - `ip_address: optional string or null`

        - `user_agent: optional string or null`

    - `claude_artifact_id: string`

      Tagged ID of the artifact that was moved.

    - `id: optional string`

      Unique identifier for the activity e.g. 'activity_abcd1234'

    - `created_at: optional string`

      When this activity occurred.

      format: date-time

    - `member_gained_count: optional number or null`

      The number of people with whom the folder holding the artifact, or a folder containing that folder, was individually shared after the move and none was before; people reached only through a group or organization-wide sharing are not counted, so zero does not mean that nobody gained access, and all four counts are absent when they could not be determined.

    - `member_lost_count: optional number or null`

      The number of people with whom the folder holding the artifact, or a folder containing that folder, was individually shared before the move and none was after; people who had access only through a group or organization-wide sharing are not counted, so zero does not mean that nobody lost access, and those counted may still have access to the artifact another way.

    - `member_lowered_count: optional number or null`

      The number of people whose individually shared access level, through the folder holding the artifact and the folders containing that folder, was lower after the move than before.

    - `member_raised_count: optional number or null`

      The number of people whose individually shared access level, through the folder holding the artifact and the folders containing that folder, was higher after the move than before.

    - `moved_by_owner: optional boolean or null`

      True when the person who moved the artifact was its owner, false when it was someone else.

    - `organization_id: optional string or null`

      Organization ID this activity is associated with

    - `organization_uuid: optional string or null`

      Organization UUID where the activity occurred. Null when the activity is not tied to an organization (for example, login and logout events or calls to the Compliance API).

    - `parent_claude_artifact_folder_id: optional string or null`

      Tagged ID ("cfld_...") of the folder the artifact was in after the move; absent when it was left in no folder.

    - `previous_parent_claude_artifact_folder_id: optional string or null`

      Tagged ID ("cfld_...") of the folder the artifact was in before the move; absent when it was in no folder, or when that could not be determined.

  - `ClaudeArtifactOrganizationPinUpdated object`

    An artifact was pinned so that members see it first among the organization's shared artifacts, or the pin was removed. Pinning does not change who can open the artifact.

    - `type: optional "claude_artifact_organization_pin_updated"`

      default: claude_artifact_organization_pin_updated

    - `action: "pinned" or "unpinned" or "unspecified"`

      Whether the artifact was pinned or unpinned.

      - `"pinned"`

      - `"unpinned"`

      - `"unspecified"`

    - `actor: APIActor or UserActor or UnauthenticatedUserActor or 9 more`

      - `APIActor object`

        - `type: optional "api_actor"`

          default: api_actor

        - `api_key_id: string`

        - `ip_address: string`

        - `user_agent: string`

      - `UserActor object`

        - `type: optional "user_actor"`

          default: user_actor

        - `email_address: string`

          format: email

        - `ip_address: string`

        - `user_agent: string`

        - `user_id: string`

      - `UnauthenticatedUserActor object`

        - `type: optional "unauthenticated_user_actor"`

          default: unauthenticated_user_actor

        - `ip_address: string`

        - `user_agent: string`

        - `unauthenticated_email_address: optional string or null`

          format: email

      - `AnthropicActor object`

        - `type: optional "anthropic_actor"`

          default: anthropic_actor

        - `email_address: optional string or null`

          format: email

      - `SystemActor object`

        Automated background processing performed by Anthropic systems, acting
        without a user or customer credential.

        - `type: optional "system_actor"`

          default: system_actor

        - `service: optional string or null`

          Name of the automated process that performed the action, when known.

      - `AgentActor object`

        An agent acting under its own identity rather than a user's.

        - `type: optional "agent_actor"`

          default: agent_actor

        - `agent_id: string`

          The agent's ID, such as "cagt_01HX...".

      - `AdminAPIKeyActor object`

        - `type: optional "admin_api_key_actor"`

          default: admin_api_key_actor

        - `admin_api_key_id: string`

        - `ip_address: string`

        - `user_agent: string`

      - `ServiceAccountActor object`

        - `type: optional "service_account_actor"`

          default: service_account_actor

        - `ip_address: string`

        - `service_account_id: string`

        - `user_agent: string`

      - `ScimDirectorySyncActor object`

        - `type: optional "scim_directory_sync_actor"`

          default: scim_directory_sync_actor

        - `directory_id: string`

        - `workos_event_id: string`

        - `idp_connection_type: optional string or null`

      - `FederatedIdentityActor object`

        A federated external workload authenticated via a verified OIDC token.

        Carries the verified issuer, subject, and audience claims from the
        presented JWT.

        - `type: optional "federated_identity_actor"`

          default: federated_identity_actor

        - `issuer: string`

        - `subject: string`

        - `audience: optional array of string`

        - `ip_address: optional string or null`

        - `user_agent: optional string or null`

      - `FederatedActor object`

        An external identity asserted by a trusted provider — a cloud-provider
        gateway or a customer-registered federation issuer — acting without an
        Anthropic-provisioned account or service account.

        - `type: optional "federated_actor"`

          default: federated_actor

        - `provider: Aws or Azure or Gcp or Oidc`

          - `Aws object`

            Asserting party: the AWS account the organization is bound to.

            - `type: optional "aws"`

              default: aws

            - `account_id: string`

            - `signed_principal: string`

              The AWS-signed ARN of the IAM principal that requested the token.

          - `Azure object`

            Asserting party: the Azure subscription the organization is bound to.

            - `type: optional "azure"`

              default: azure

            - `subscription_id: string`

          - `Gcp object`

            Asserting party: the GCP project the organization is bound to.

            - `type: optional "gcp"`

              default: gcp

            - `project_number: string`

          - `Oidc object`

            Asserting party: a customer-registered OIDC federation issuer.

            - `type: optional "oidc"`

              default: oidc

            - `issuer: optional string or null`

              The federation issuer's URL. Null when the presented credential failed verification.

        - `ip_address: optional string or null`

        - `subject: optional string or null`

          The provider's verified identifier for the caller; its form depends on the provider.

        - `user_agent: optional string or null`

      - `AttestedDeviceActor object`

        An attested mobile device authenticated via Apple App Attest.

        - `type: optional "attested_device_actor"`

          default: attested_device_actor

        - `external_client_id: string`

        - `kid_hash: string`

        - `ip_address: optional string or null`

        - `user_agent: optional string or null`

    - `claude_artifact_id: string`

      Tagged ID of the artifact that was pinned or unpinned.

    - `id: optional string`

      Unique identifier for the activity e.g. 'activity_abcd1234'

    - `created_at: optional string`

      When this activity occurred.

      format: date-time

    - `group_id: optional string or null`

      Tagged ID of the group the pin is for; absent when it is for the whole organization.

    - `organization_id: optional string or null`

      Organization ID this activity is associated with

    - `organization_uuid: optional string or null`

      Organization UUID where the activity occurred. Null when the activity is not tied to an organization (for example, login and logout events or calls to the Compliance API).

  - `ClaudeArtifactPartnerSendRequested object`

    A member used "Send to" on an artifact to ask Claude to make a copy in a partner application, whether or not Claude made it; the member's Claude app reports these requests, and some may not be recorded.

    - `type: optional "claude_artifact_partner_send_requested"`

      default: claude_artifact_partner_send_requested

    - `actor: APIActor or UserActor or UnauthenticatedUserActor or 9 more`

      - `APIActor object`

        - `type: optional "api_actor"`

          default: api_actor

        - `api_key_id: string`

        - `ip_address: string`

        - `user_agent: string`

      - `UserActor object`

        - `type: optional "user_actor"`

          default: user_actor

        - `email_address: string`

          format: email

        - `ip_address: string`

        - `user_agent: string`

        - `user_id: string`

      - `UnauthenticatedUserActor object`

        - `type: optional "unauthenticated_user_actor"`

          default: unauthenticated_user_actor

        - `ip_address: string`

        - `user_agent: string`

        - `unauthenticated_email_address: optional string or null`

          format: email

      - `AnthropicActor object`

        - `type: optional "anthropic_actor"`

          default: anthropic_actor

        - `email_address: optional string or null`

          format: email

      - `SystemActor object`

        Automated background processing performed by Anthropic systems, acting
        without a user or customer credential.

        - `type: optional "system_actor"`

          default: system_actor

        - `service: optional string or null`

          Name of the automated process that performed the action, when known.

      - `AgentActor object`

        An agent acting under its own identity rather than a user's.

        - `type: optional "agent_actor"`

          default: agent_actor

        - `agent_id: string`

          The agent's ID, such as "cagt_01HX...".

      - `AdminAPIKeyActor object`

        - `type: optional "admin_api_key_actor"`

          default: admin_api_key_actor

        - `admin_api_key_id: string`

        - `ip_address: string`

        - `user_agent: string`

      - `ServiceAccountActor object`

        - `type: optional "service_account_actor"`

          default: service_account_actor

        - `ip_address: string`

        - `service_account_id: string`

        - `user_agent: string`

      - `ScimDirectorySyncActor object`

        - `type: optional "scim_directory_sync_actor"`

          default: scim_directory_sync_actor

        - `directory_id: string`

        - `workos_event_id: string`

        - `idp_connection_type: optional string or null`

      - `FederatedIdentityActor object`

        A federated external workload authenticated via a verified OIDC token.

        Carries the verified issuer, subject, and audience claims from the
        presented JWT.

        - `type: optional "federated_identity_actor"`

          default: federated_identity_actor

        - `issuer: string`

        - `subject: string`

        - `audience: optional array of string`

        - `ip_address: optional string or null`

        - `user_agent: optional string or null`

      - `FederatedActor object`

        An external identity asserted by a trusted provider — a cloud-provider
        gateway or a customer-registered federation issuer — acting without an
        Anthropic-provisioned account or service account.

        - `type: optional "federated_actor"`

          default: federated_actor

        - `provider: Aws or Azure or Gcp or Oidc`

          - `Aws object`

            Asserting party: the AWS account the organization is bound to.

            - `type: optional "aws"`

              default: aws

            - `account_id: string`

            - `signed_principal: string`

              The AWS-signed ARN of the IAM principal that requested the token.

          - `Azure object`

            Asserting party: the Azure subscription the organization is bound to.

            - `type: optional "azure"`

              default: azure

            - `subscription_id: string`

          - `Gcp object`

            Asserting party: the GCP project the organization is bound to.

            - `type: optional "gcp"`

              default: gcp

            - `project_number: string`

          - `Oidc object`

            Asserting party: a customer-registered OIDC federation issuer.

            - `type: optional "oidc"`

              default: oidc

            - `issuer: optional string or null`

              The federation issuer's URL. Null when the presented credential failed verification.

        - `ip_address: optional string or null`

        - `subject: optional string or null`

          The provider's verified identifier for the caller; its form depends on the provider.

        - `user_agent: optional string or null`

      - `AttestedDeviceActor object`

        An attested mobile device authenticated via Apple App Attest.

        - `type: optional "attested_device_actor"`

          default: attested_device_actor

        - `external_client_id: string`

        - `kid_hash: string`

        - `ip_address: optional string or null`

        - `user_agent: optional string or null`

    - `claude_artifact_id: string`

      Tagged ID of the artifact.

    - `partner_mcp_directory_server_id: string`

      Tagged ID of the partner's MCP directory listing (the listing's public ID), as reported by the member's Claude app. It is not independently verified.

    - `id: optional string`

      Unique identifier for the activity e.g. 'activity_abcd1234'

    - `created_at: optional string`

      When this activity occurred.

      format: date-time

    - `organization_id: optional string or null`

      Organization ID this activity is associated with

    - `organization_uuid: optional string or null`

      Organization UUID where the activity occurred. Null when the activity is not tied to an organization (for example, login and logout events or calls to the Compliance API).

  - `ClaudeArtifactSentToPartner object`

    A member sent an export of an artifact to a partner application ("Send to …" on the artifact; a partner is a third-party application listed in Claude's connector directory): a file exported from the artifact was made available over a temporary link for the chosen partner to fetch. One activity is recorded per send, in the artifact owner's organization with the sending member as actor, whether or not the partner then retrieved the file; the partner's own import of the file is not part of this record. The file's name and contents are not recorded.

    - `type: optional "claude_artifact_sent_to_partner"`

      default: claude_artifact_sent_to_partner

    - `actor: APIActor or UserActor or UnauthenticatedUserActor or 9 more`

      - `APIActor object`

        - `type: optional "api_actor"`

          default: api_actor

        - `api_key_id: string`

        - `ip_address: string`

        - `user_agent: string`

      - `UserActor object`

        - `type: optional "user_actor"`

          default: user_actor

        - `email_address: string`

          format: email

        - `ip_address: string`

        - `user_agent: string`

        - `user_id: string`

      - `UnauthenticatedUserActor object`

        - `type: optional "unauthenticated_user_actor"`

          default: unauthenticated_user_actor

        - `ip_address: string`

        - `user_agent: string`

        - `unauthenticated_email_address: optional string or null`

          format: email

      - `AnthropicActor object`

        - `type: optional "anthropic_actor"`

          default: anthropic_actor

        - `email_address: optional string or null`

          format: email

      - `SystemActor object`

        Automated background processing performed by Anthropic systems, acting
        without a user or customer credential.

        - `type: optional "system_actor"`

          default: system_actor

        - `service: optional string or null`

          Name of the automated process that performed the action, when known.

      - `AgentActor object`

        An agent acting under its own identity rather than a user's.

        - `type: optional "agent_actor"`

          default: agent_actor

        - `agent_id: string`

          The agent's ID, such as "cagt_01HX...".

      - `AdminAPIKeyActor object`

        - `type: optional "admin_api_key_actor"`

          default: admin_api_key_actor

        - `admin_api_key_id: string`

        - `ip_address: string`

        - `user_agent: string`

      - `ServiceAccountActor object`

        - `type: optional "service_account_actor"`

          default: service_account_actor

        - `ip_address: string`

        - `service_account_id: string`

        - `user_agent: string`

      - `ScimDirectorySyncActor object`

        - `type: optional "scim_directory_sync_actor"`

          default: scim_directory_sync_actor

        - `directory_id: string`

        - `workos_event_id: string`

        - `idp_connection_type: optional string or null`

      - `FederatedIdentityActor object`

        A federated external workload authenticated via a verified OIDC token.

        Carries the verified issuer, subject, and audience claims from the
        presented JWT.

        - `type: optional "federated_identity_actor"`

          default: federated_identity_actor

        - `issuer: string`

        - `subject: string`

        - `audience: optional array of string`

        - `ip_address: optional string or null`

        - `user_agent: optional string or null`

      - `FederatedActor object`

        An external identity asserted by a trusted provider — a cloud-provider
        gateway or a customer-registered federation issuer — acting without an
        Anthropic-provisioned account or service account.

        - `type: optional "federated_actor"`

          default: federated_actor

        - `provider: Aws or Azure or Gcp or Oidc`

          - `Aws object`

            Asserting party: the AWS account the organization is bound to.

            - `type: optional "aws"`

              default: aws

            - `account_id: string`

            - `signed_principal: string`

              The AWS-signed ARN of the IAM principal that requested the token.

          - `Azure object`

            Asserting party: the Azure subscription the organization is bound to.

            - `type: optional "azure"`

              default: azure

            - `subscription_id: string`

          - `Gcp object`

            Asserting party: the GCP project the organization is bound to.

            - `type: optional "gcp"`

              default: gcp

            - `project_number: string`

          - `Oidc object`

            Asserting party: a customer-registered OIDC federation issuer.

            - `type: optional "oidc"`

              default: oidc

            - `issuer: optional string or null`

              The federation issuer's URL. Null when the presented credential failed verification.

        - `ip_address: optional string or null`

        - `subject: optional string or null`

          The provider's verified identifier for the caller; its form depends on the provider.

        - `user_agent: optional string or null`

      - `AttestedDeviceActor object`

        An attested mobile device authenticated via Apple App Attest.

        - `type: optional "attested_device_actor"`

          default: attested_device_actor

        - `external_client_id: string`

        - `kid_hash: string`

        - `ip_address: optional string or null`

        - `user_agent: optional string or null`

    - `claude_artifact_id: string`

      Tagged ID of the artifact the file was exported from.

    - `claude_artifact_send_id: string`

      Tagged ID of this send; a new one for every link created, so two sends of the same artifact to the same partner are distinct.

    - `claude_artifact_version_id: string`

      The version of the artifact served to the member when they sent it.

    - `mime_type: string`

      MIME type of the exported file, for example `text/html`.

    - `size_bytes: number`

      Size of the exported file in bytes.

    - `id: optional string`

      Unique identifier for the activity e.g. 'activity_abcd1234'

    - `created_at: optional string`

      When this activity occurred.

      format: date-time

    - `organization_id: optional string or null`

      Organization ID this activity is associated with

    - `organization_uuid: optional string or null`

      Organization UUID where the activity occurred. Null when the activity is not tied to an organization (for example, login and logout events or calls to the Compliance API).

    - `partner_mcp_directory_server_id: optional string or null`

      Tagged ID of the partner's MCP directory listing (the listing's public ID), as reported by the member's Claude app when it sent the file. It is not independently verified, and is absent when the app did not report a valid listing ID.

  - `ClaudeArtifactTypeDefaultUpdated object`

    An organization's default artifact for an artifact type (for example, its default design system) was set or cleared. Neither artifact named is itself modified.

    - `type: optional "claude_artifact_type_default_updated"`

      default: claude_artifact_type_default_updated

    - `action: "cleared" or "set" or "unspecified"`

      Whether the default was set or cleared.

      - `"cleared"`

      - `"set"`

      - `"unspecified"`

    - `actor: APIActor or UserActor or UnauthenticatedUserActor or 9 more`

      - `APIActor object`

        - `type: optional "api_actor"`

          default: api_actor

        - `api_key_id: string`

        - `ip_address: string`

        - `user_agent: string`

      - `UserActor object`

        - `type: optional "user_actor"`

          default: user_actor

        - `email_address: string`

          format: email

        - `ip_address: string`

        - `user_agent: string`

        - `user_id: string`

      - `UnauthenticatedUserActor object`

        - `type: optional "unauthenticated_user_actor"`

          default: unauthenticated_user_actor

        - `ip_address: string`

        - `user_agent: string`

        - `unauthenticated_email_address: optional string or null`

          format: email

      - `AnthropicActor object`

        - `type: optional "anthropic_actor"`

          default: anthropic_actor

        - `email_address: optional string or null`

          format: email

      - `SystemActor object`

        Automated background processing performed by Anthropic systems, acting
        without a user or customer credential.

        - `type: optional "system_actor"`

          default: system_actor

        - `service: optional string or null`

          Name of the automated process that performed the action, when known.

      - `AgentActor object`

        An agent acting under its own identity rather than a user's.

        - `type: optional "agent_actor"`

          default: agent_actor

        - `agent_id: string`

          The agent's ID, such as "cagt_01HX...".

      - `AdminAPIKeyActor object`

        - `type: optional "admin_api_key_actor"`

          default: admin_api_key_actor

        - `admin_api_key_id: string`

        - `ip_address: string`

        - `user_agent: string`

      - `ServiceAccountActor object`

        - `type: optional "service_account_actor"`

          default: service_account_actor

        - `ip_address: string`

        - `service_account_id: string`

        - `user_agent: string`

      - `ScimDirectorySyncActor object`

        - `type: optional "scim_directory_sync_actor"`

          default: scim_directory_sync_actor

        - `directory_id: string`

        - `workos_event_id: string`

        - `idp_connection_type: optional string or null`

      - `FederatedIdentityActor object`

        A federated external workload authenticated via a verified OIDC token.

        Carries the verified issuer, subject, and audience claims from the
        presented JWT.

        - `type: optional "federated_identity_actor"`

          default: federated_identity_actor

        - `issuer: string`

        - `subject: string`

        - `audience: optional array of string`

        - `ip_address: optional string or null`

        - `user_agent: optional string or null`

      - `FederatedActor object`

        An external identity asserted by a trusted provider — a cloud-provider
        gateway or a customer-registered federation issuer — acting without an
        Anthropic-provisioned account or service account.

        - `type: optional "federated_actor"`

          default: federated_actor

        - `provider: Aws or Azure or Gcp or Oidc`

          - `Aws object`

            Asserting party: the AWS account the organization is bound to.

            - `type: optional "aws"`

              default: aws

            - `account_id: string`

            - `signed_principal: string`

              The AWS-signed ARN of the IAM principal that requested the token.

          - `Azure object`

            Asserting party: the Azure subscription the organization is bound to.

            - `type: optional "azure"`

              default: azure

            - `subscription_id: string`

          - `Gcp object`

            Asserting party: the GCP project the organization is bound to.

            - `type: optional "gcp"`

              default: gcp

            - `project_number: string`

          - `Oidc object`

            Asserting party: a customer-registered OIDC federation issuer.

            - `type: optional "oidc"`

              default: oidc

            - `issuer: optional string or null`

              The federation issuer's URL. Null when the presented credential failed verification.

        - `ip_address: optional string or null`

        - `subject: optional string or null`

          The provider's verified identifier for the caller; its form depends on the provider.

        - `user_agent: optional string or null`

      - `AttestedDeviceActor object`

        An attested mobile device authenticated via Apple App Attest.

        - `type: optional "attested_device_actor"`

          default: attested_device_actor

        - `external_client_id: string`

        - `kid_hash: string`

        - `ip_address: optional string or null`

        - `user_agent: optional string or null`

    - `claude_artifact_id: string`

      Tagged ID of the artifact that was made the default, or of the artifact that was the default until it was cleared.

    - `scope: "org" or "unspecified"`

      Whose default changed.

      - `"org"`

      - `"unspecified"`

    - `type_claude_artifact_id: string`

      Tagged ID of the published artifact that defines the template (for example, the design-system template) whose default changed.

    - `id: optional string`

      Unique identifier for the activity e.g. 'activity_abcd1234'

    - `created_at: optional string`

      When this activity occurred.

      format: date-time

    - `organization_id: optional string or null`

      Organization ID this activity is associated with

    - `organization_uuid: optional string or null`

      Organization UUID where the activity occurred. Null when the activity is not tied to an organization (for example, login and logout events or calls to the Compliance API).

  - `ClaudeArtifactTypePinUpdated object`

    An artifact was pinned or unpinned for an artifact type (for example, a design system was pinned so every member sees it in their picker). Neither artifact named is itself modified, and pinning does not change who can open it.

    - `type: optional "claude_artifact_type_pin_updated"`

      default: claude_artifact_type_pin_updated

    - `action: "pinned" or "unpinned" or "unspecified"`

      Whether the artifact was pinned or unpinned.

      - `"pinned"`

      - `"unpinned"`

      - `"unspecified"`

    - `actor: APIActor or UserActor or UnauthenticatedUserActor or 9 more`

      - `APIActor object`

        - `type: optional "api_actor"`

          default: api_actor

        - `api_key_id: string`

        - `ip_address: string`

        - `user_agent: string`

      - `UserActor object`

        - `type: optional "user_actor"`

          default: user_actor

        - `email_address: string`

          format: email

        - `ip_address: string`

        - `user_agent: string`

        - `user_id: string`

      - `UnauthenticatedUserActor object`

        - `type: optional "unauthenticated_user_actor"`

          default: unauthenticated_user_actor

        - `ip_address: string`

        - `user_agent: string`

        - `unauthenticated_email_address: optional string or null`

          format: email

      - `AnthropicActor object`

        - `type: optional "anthropic_actor"`

          default: anthropic_actor

        - `email_address: optional string or null`

          format: email

      - `SystemActor object`

        Automated background processing performed by Anthropic systems, acting
        without a user or customer credential.

        - `type: optional "system_actor"`

          default: system_actor

        - `service: optional string or null`

          Name of the automated process that performed the action, when known.

      - `AgentActor object`

        An agent acting under its own identity rather than a user's.

        - `type: optional "agent_actor"`

          default: agent_actor

        - `agent_id: string`

          The agent's ID, such as "cagt_01HX...".

      - `AdminAPIKeyActor object`

        - `type: optional "admin_api_key_actor"`

          default: admin_api_key_actor

        - `admin_api_key_id: string`

        - `ip_address: string`

        - `user_agent: string`

      - `ServiceAccountActor object`

        - `type: optional "service_account_actor"`

          default: service_account_actor

        - `ip_address: string`

        - `service_account_id: string`

        - `user_agent: string`

      - `ScimDirectorySyncActor object`

        - `type: optional "scim_directory_sync_actor"`

          default: scim_directory_sync_actor

        - `directory_id: string`

        - `workos_event_id: string`

        - `idp_connection_type: optional string or null`

      - `FederatedIdentityActor object`

        A federated external workload authenticated via a verified OIDC token.

        Carries the verified issuer, subject, and audience claims from the
        presented JWT.

        - `type: optional "federated_identity_actor"`

          default: federated_identity_actor

        - `issuer: string`

        - `subject: string`

        - `audience: optional array of string`

        - `ip_address: optional string or null`

        - `user_agent: optional string or null`

      - `FederatedActor object`

        An external identity asserted by a trusted provider — a cloud-provider
        gateway or a customer-registered federation issuer — acting without an
        Anthropic-provisioned account or service account.

        - `type: optional "federated_actor"`

          default: federated_actor

        - `provider: Aws or Azure or Gcp or Oidc`

          - `Aws object`

            Asserting party: the AWS account the organization is bound to.

            - `type: optional "aws"`

              default: aws

            - `account_id: string`

            - `signed_principal: string`

              The AWS-signed ARN of the IAM principal that requested the token.

          - `Azure object`

            Asserting party: the Azure subscription the organization is bound to.

            - `type: optional "azure"`

              default: azure

            - `subscription_id: string`

          - `Gcp object`

            Asserting party: the GCP project the organization is bound to.

            - `type: optional "gcp"`

              default: gcp

            - `project_number: string`

          - `Oidc object`

            Asserting party: a customer-registered OIDC federation issuer.

            - `type: optional "oidc"`

              default: oidc

            - `issuer: optional string or null`

              The federation issuer's URL. Null when the presented credential failed verification.

        - `ip_address: optional string or null`

        - `subject: optional string or null`

          The provider's verified identifier for the caller; its form depends on the provider.

        - `user_agent: optional string or null`

      - `AttestedDeviceActor object`

        An attested mobile device authenticated via Apple App Attest.

        - `type: optional "attested_device_actor"`

          default: attested_device_actor

        - `external_client_id: string`

        - `kid_hash: string`

        - `ip_address: optional string or null`

        - `user_agent: optional string or null`

    - `claude_artifact_id: string`

      Tagged ID of the artifact that was pinned or unpinned.

    - `type_claude_artifact_id: string`

      Tagged ID of the published artifact that defines the template (for example, the design-system template) the pin belongs to.

    - `id: optional string`

      Unique identifier for the activity e.g. 'activity_abcd1234'

    - `created_at: optional string`

      When this activity occurred.

      format: date-time

    - `organization_id: optional string or null`

      Organization ID this activity is associated with

    - `organization_uuid: optional string or null`

      Organization UUID where the activity occurred. Null when the activity is not tied to an organization (for example, login and logout events or calls to the Compliance API).

  - `ClaudeChatAccessFailed object`

    A user was denied access to a Claude.ai chat conversation.

    - `type: optional "claude_chat_access_failed"`

      default: claude_chat_access_failed

    - `actor: APIActor or UserActor or UnauthenticatedUserActor or 9 more`

      - `APIActor object`

        - `type: optional "api_actor"`

          default: api_actor

        - `api_key_id: string`

        - `ip_address: string`

        - `user_agent: string`

      - `UserActor object`

        - `type: optional "user_actor"`

          default: user_actor

        - `email_address: string`

          format: email

        - `ip_address: string`

        - `user_agent: string`

        - `user_id: string`

      - `UnauthenticatedUserActor object`

        - `type: optional "unauthenticated_user_actor"`

          default: unauthenticated_user_actor

        - `ip_address: string`

        - `user_agent: string`

        - `unauthenticated_email_address: optional string or null`

          format: email

      - `AnthropicActor object`

        - `type: optional "anthropic_actor"`

          default: anthropic_actor

        - `email_address: optional string or null`

          format: email

      - `SystemActor object`

        Automated background processing performed by Anthropic systems, acting
        without a user or customer credential.

        - `type: optional "system_actor"`

          default: system_actor

        - `service: optional string or null`

          Name of the automated process that performed the action, when known.

      - `AgentActor object`

        An agent acting under its own identity rather than a user's.

        - `type: optional "agent_actor"`

          default: agent_actor

        - `agent_id: string`

          The agent's ID, such as "cagt_01HX...".

      - `AdminAPIKeyActor object`

        - `type: optional "admin_api_key_actor"`

          default: admin_api_key_actor

        - `admin_api_key_id: string`

        - `ip_address: string`

        - `user_agent: string`

      - `ServiceAccountActor object`

        - `type: optional "service_account_actor"`

          default: service_account_actor

        - `ip_address: string`

        - `service_account_id: string`

        - `user_agent: string`

      - `ScimDirectorySyncActor object`

        - `type: optional "scim_directory_sync_actor"`

          default: scim_directory_sync_actor

        - `directory_id: string`

        - `workos_event_id: string`

        - `idp_connection_type: optional string or null`

      - `FederatedIdentityActor object`

        A federated external workload authenticated via a verified OIDC token.

        Carries the verified issuer, subject, and audience claims from the
        presented JWT.

        - `type: optional "federated_identity_actor"`

          default: federated_identity_actor

        - `issuer: string`

        - `subject: string`

        - `audience: optional array of string`

        - `ip_address: optional string or null`

        - `user_agent: optional string or null`

      - `FederatedActor object`

        An external identity asserted by a trusted provider — a cloud-provider
        gateway or a customer-registered federation issuer — acting without an
        Anthropic-provisioned account or service account.

        - `type: optional "federated_actor"`

          default: federated_actor

        - `provider: Aws or Azure or Gcp or Oidc`

          - `Aws object`

            Asserting party: the AWS account the organization is bound to.

            - `type: optional "aws"`

              default: aws

            - `account_id: string`

            - `signed_principal: string`

              The AWS-signed ARN of the IAM principal that requested the token.

          - `Azure object`

            Asserting party: the Azure subscription the organization is bound to.

            - `type: optional "azure"`

              default: azure

            - `subscription_id: string`

          - `Gcp object`

            Asserting party: the GCP project the organization is bound to.

            - `type: optional "gcp"`

              default: gcp

            - `project_number: string`

          - `Oidc object`

            Asserting party: a customer-registered OIDC federation issuer.

            - `type: optional "oidc"`

              default: oidc

            - `issuer: optional string or null`

              The federation issuer's URL. Null when the presented credential failed verification.

        - `ip_address: optional string or null`

        - `subject: optional string or null`

          The provider's verified identifier for the caller; its form depends on the provider.

        - `user_agent: optional string or null`

      - `AttestedDeviceActor object`

        An attested mobile device authenticated via Apple App Attest.

        - `type: optional "attested_device_actor"`

          default: attested_device_actor

        - `external_client_id: string`

        - `kid_hash: string`

        - `ip_address: optional string or null`

        - `user_agent: optional string or null`

    - `claude_chat_id: string`

      The chat conversation the user was denied access to, e.g. "claude_chat_01Ab...".

    - `id: optional string`

      Unique identifier for the activity e.g. 'activity_abcd1234'

    - `created_at: optional string`

      When this activity occurred.

      format: date-time

    - `organization_id: optional string or null`

      Organization ID this activity is associated with

    - `organization_uuid: optional string or null`

      Organization UUID where the activity occurred. Null when the activity is not tied to an organization (for example, login and logout events or calls to the Compliance API).

  - `ClaudeChatCreated object`

    User created a chat.

    - `type: optional "claude_chat_created"`

      default: claude_chat_created

    - `actor: APIActor or UserActor or UnauthenticatedUserActor or 9 more`

      - `APIActor object`

        - `type: optional "api_actor"`

          default: api_actor

        - `api_key_id: string`

        - `ip_address: string`

        - `user_agent: string`

      - `UserActor object`

        - `type: optional "user_actor"`

          default: user_actor

        - `email_address: string`

          format: email

        - `ip_address: string`

        - `user_agent: string`

        - `user_id: string`

      - `UnauthenticatedUserActor object`

        - `type: optional "unauthenticated_user_actor"`

          default: unauthenticated_user_actor

        - `ip_address: string`

        - `user_agent: string`

        - `unauthenticated_email_address: optional string or null`

          format: email

      - `AnthropicActor object`

        - `type: optional "anthropic_actor"`

          default: anthropic_actor

        - `email_address: optional string or null`

          format: email

      - `SystemActor object`

        Automated background processing performed by Anthropic systems, acting
        without a user or customer credential.

        - `type: optional "system_actor"`

          default: system_actor

        - `service: optional string or null`

          Name of the automated process that performed the action, when known.

      - `AgentActor object`

        An agent acting under its own identity rather than a user's.

        - `type: optional "agent_actor"`

          default: agent_actor

        - `agent_id: string`

          The agent's ID, such as "cagt_01HX...".

      - `AdminAPIKeyActor object`

        - `type: optional "admin_api_key_actor"`

          default: admin_api_key_actor

        - `admin_api_key_id: string`

        - `ip_address: string`

        - `user_agent: string`

      - `ServiceAccountActor object`

        - `type: optional "service_account_actor"`

          default: service_account_actor

        - `ip_address: string`

        - `service_account_id: string`

        - `user_agent: string`

      - `ScimDirectorySyncActor object`

        - `type: optional "scim_directory_sync_actor"`

          default: scim_directory_sync_actor

        - `directory_id: string`

        - `workos_event_id: string`

        - `idp_connection_type: optional string or null`

      - `FederatedIdentityActor object`

        A federated external workload authenticated via a verified OIDC token.

        Carries the verified issuer, subject, and audience claims from the
        presented JWT.

        - `type: optional "federated_identity_actor"`

          default: federated_identity_actor

        - `issuer: string`

        - `subject: string`

        - `audience: optional array of string`

        - `ip_address: optional string or null`

        - `user_agent: optional string or null`

      - `FederatedActor object`

        An external identity asserted by a trusted provider — a cloud-provider
        gateway or a customer-registered federation issuer — acting without an
        Anthropic-provisioned account or service account.

        - `type: optional "federated_actor"`

          default: federated_actor

        - `provider: Aws or Azure or Gcp or Oidc`

          - `Aws object`

            Asserting party: the AWS account the organization is bound to.

            - `type: optional "aws"`

              default: aws

            - `account_id: string`

            - `signed_principal: string`

              The AWS-signed ARN of the IAM principal that requested the token.

          - `Azure object`

            Asserting party: the Azure subscription the organization is bound to.

            - `type: optional "azure"`

              default: azure

            - `subscription_id: string`

          - `Gcp object`

            Asserting party: the GCP project the organization is bound to.

            - `type: optional "gcp"`

              default: gcp

            - `project_number: string`

          - `Oidc object`

            Asserting party: a customer-registered OIDC federation issuer.

            - `type: optional "oidc"`

              default: oidc

            - `issuer: optional string or null`

              The federation issuer's URL. Null when the presented credential failed verification.

        - `ip_address: optional string or null`

        - `subject: optional string or null`

          The provider's verified identifier for the caller; its form depends on the provider.

        - `user_agent: optional string or null`

      - `AttestedDeviceActor object`

        An attested mobile device authenticated via Apple App Attest.

        - `type: optional "attested_device_actor"`

          default: attested_device_actor

        - `external_client_id: string`

        - `kid_hash: string`

        - `ip_address: optional string or null`

        - `user_agent: optional string or null`

    - `claude_chat_id: string`

      Tagged ID of the created conversation, e.g. "claude_chat_01HX...".

    - `id: optional string`

      Unique identifier for the activity e.g. 'activity_abcd1234'

    - `claude_project_id: optional string or null`

      Tagged ID of the project the chat was created in, if any, e.g. "claude_proj_01HX...".

    - `created_at: optional string`

      When this activity occurred.

      format: date-time

    - `organization_id: optional string or null`

      Organization ID this activity is associated with

    - `organization_uuid: optional string or null`

      Organization UUID where the activity occurred. Null when the activity is not tied to an organization (for example, login and logout events or calls to the Compliance API).

  - `ClaudeChatDeleted object`

    A Claude.ai chat conversation was deleted.

    - `type: optional "claude_chat_deleted"`

      default: claude_chat_deleted

    - `actor: APIActor or UserActor or UnauthenticatedUserActor or 9 more`

      - `APIActor object`

        - `type: optional "api_actor"`

          default: api_actor

        - `api_key_id: string`

        - `ip_address: string`

        - `user_agent: string`

      - `UserActor object`

        - `type: optional "user_actor"`

          default: user_actor

        - `email_address: string`

          format: email

        - `ip_address: string`

        - `user_agent: string`

        - `user_id: string`

      - `UnauthenticatedUserActor object`

        - `type: optional "unauthenticated_user_actor"`

          default: unauthenticated_user_actor

        - `ip_address: string`

        - `user_agent: string`

        - `unauthenticated_email_address: optional string or null`

          format: email

      - `AnthropicActor object`

        - `type: optional "anthropic_actor"`

          default: anthropic_actor

        - `email_address: optional string or null`

          format: email

      - `SystemActor object`

        Automated background processing performed by Anthropic systems, acting
        without a user or customer credential.

        - `type: optional "system_actor"`

          default: system_actor

        - `service: optional string or null`

          Name of the automated process that performed the action, when known.

      - `AgentActor object`

        An agent acting under its own identity rather than a user's.

        - `type: optional "agent_actor"`

          default: agent_actor

        - `agent_id: string`

          The agent's ID, such as "cagt_01HX...".

      - `AdminAPIKeyActor object`

        - `type: optional "admin_api_key_actor"`

          default: admin_api_key_actor

        - `admin_api_key_id: string`

        - `ip_address: string`

        - `user_agent: string`

      - `ServiceAccountActor object`

        - `type: optional "service_account_actor"`

          default: service_account_actor

        - `ip_address: string`

        - `service_account_id: string`

        - `user_agent: string`

      - `ScimDirectorySyncActor object`

        - `type: optional "scim_directory_sync_actor"`

          default: scim_directory_sync_actor

        - `directory_id: string`

        - `workos_event_id: string`

        - `idp_connection_type: optional string or null`

      - `FederatedIdentityActor object`

        A federated external workload authenticated via a verified OIDC token.

        Carries the verified issuer, subject, and audience claims from the
        presented JWT.

        - `type: optional "federated_identity_actor"`

          default: federated_identity_actor

        - `issuer: string`

        - `subject: string`

        - `audience: optional array of string`

        - `ip_address: optional string or null`

        - `user_agent: optional string or null`

      - `FederatedActor object`

        An external identity asserted by a trusted provider — a cloud-provider
        gateway or a customer-registered federation issuer — acting without an
        Anthropic-provisioned account or service account.

        - `type: optional "federated_actor"`

          default: federated_actor

        - `provider: Aws or Azure or Gcp or Oidc`

          - `Aws object`

            Asserting party: the AWS account the organization is bound to.

            - `type: optional "aws"`

              default: aws

            - `account_id: string`

            - `signed_principal: string`

              The AWS-signed ARN of the IAM principal that requested the token.

          - `Azure object`

            Asserting party: the Azure subscription the organization is bound to.

            - `type: optional "azure"`

              default: azure

            - `subscription_id: string`

          - `Gcp object`

            Asserting party: the GCP project the organization is bound to.

            - `type: optional "gcp"`

              default: gcp

            - `project_number: string`

          - `Oidc object`

            Asserting party: a customer-registered OIDC federation issuer.

            - `type: optional "oidc"`

              default: oidc

            - `issuer: optional string or null`

              The federation issuer's URL. Null when the presented credential failed verification.

        - `ip_address: optional string or null`

        - `subject: optional string or null`

          The provider's verified identifier for the caller; its form depends on the provider.

        - `user_agent: optional string or null`

      - `AttestedDeviceActor object`

        An attested mobile device authenticated via Apple App Attest.

        - `type: optional "attested_device_actor"`

          default: attested_device_actor

        - `external_client_id: string`

        - `kid_hash: string`

        - `ip_address: optional string or null`

        - `user_agent: optional string or null`

    - `claude_chat_id: string`

      The chat conversation that was deleted, e.g. "claude_chat_01HX...".

    - `id: optional string`

      Unique identifier for the activity e.g. 'activity_abcd1234'

    - `claude_project_id: optional string or null`

      The project the chat belonged to, if any, e.g. "claude_proj_01HX...".

    - `created_at: optional string`

      When this activity occurred.

      format: date-time

    - `organization_id: optional string or null`

      Organization ID this activity is associated with

    - `organization_uuid: optional string or null`

      Organization UUID where the activity occurred. Null when the activity is not tied to an organization (for example, login and logout events or calls to the Compliance API).

  - `ClaudeChatDeletionFailed object`

    A request to delete a Claude.ai chat conversation failed.

    - `type: optional "claude_chat_deletion_failed"`

      default: claude_chat_deletion_failed

    - `actor: APIActor or UserActor or UnauthenticatedUserActor or 9 more`

      - `APIActor object`

        - `type: optional "api_actor"`

          default: api_actor

        - `api_key_id: string`

        - `ip_address: string`

        - `user_agent: string`

      - `UserActor object`

        - `type: optional "user_actor"`

          default: user_actor

        - `email_address: string`

          format: email

        - `ip_address: string`

        - `user_agent: string`

        - `user_id: string`

      - `UnauthenticatedUserActor object`

        - `type: optional "unauthenticated_user_actor"`

          default: unauthenticated_user_actor

        - `ip_address: string`

        - `user_agent: string`

        - `unauthenticated_email_address: optional string or null`

          format: email

      - `AnthropicActor object`

        - `type: optional "anthropic_actor"`

          default: anthropic_actor

        - `email_address: optional string or null`

          format: email

      - `SystemActor object`

        Automated background processing performed by Anthropic systems, acting
        without a user or customer credential.

        - `type: optional "system_actor"`

          default: system_actor

        - `service: optional string or null`

          Name of the automated process that performed the action, when known.

      - `AgentActor object`

        An agent acting under its own identity rather than a user's.

        - `type: optional "agent_actor"`

          default: agent_actor

        - `agent_id: string`

          The agent's ID, such as "cagt_01HX...".

      - `AdminAPIKeyActor object`

        - `type: optional "admin_api_key_actor"`

          default: admin_api_key_actor

        - `admin_api_key_id: string`

        - `ip_address: string`

        - `user_agent: string`

      - `ServiceAccountActor object`

        - `type: optional "service_account_actor"`

          default: service_account_actor

        - `ip_address: string`

        - `service_account_id: string`

        - `user_agent: string`

      - `ScimDirectorySyncActor object`

        - `type: optional "scim_directory_sync_actor"`

          default: scim_directory_sync_actor

        - `directory_id: string`

        - `workos_event_id: string`

        - `idp_connection_type: optional string or null`

      - `FederatedIdentityActor object`

        A federated external workload authenticated via a verified OIDC token.

        Carries the verified issuer, subject, and audience claims from the
        presented JWT.

        - `type: optional "federated_identity_actor"`

          default: federated_identity_actor

        - `issuer: string`

        - `subject: string`

        - `audience: optional array of string`

        - `ip_address: optional string or null`

        - `user_agent: optional string or null`

      - `FederatedActor object`

        An external identity asserted by a trusted provider — a cloud-provider
        gateway or a customer-registered federation issuer — acting without an
        Anthropic-provisioned account or service account.

        - `type: optional "federated_actor"`

          default: federated_actor

        - `provider: Aws or Azure or Gcp or Oidc`

          - `Aws object`

            Asserting party: the AWS account the organization is bound to.

            - `type: optional "aws"`

              default: aws

            - `account_id: string`

            - `signed_principal: string`

              The AWS-signed ARN of the IAM principal that requested the token.

          - `Azure object`

            Asserting party: the Azure subscription the organization is bound to.

            - `type: optional "azure"`

              default: azure

            - `subscription_id: string`

          - `Gcp object`

            Asserting party: the GCP project the organization is bound to.

            - `type: optional "gcp"`

              default: gcp

            - `project_number: string`

          - `Oidc object`

            Asserting party: a customer-registered OIDC federation issuer.

            - `type: optional "oidc"`

              default: oidc

            - `issuer: optional string or null`

              The federation issuer's URL. Null when the presented credential failed verification.

        - `ip_address: optional string or null`

        - `subject: optional string or null`

          The provider's verified identifier for the caller; its form depends on the provider.

        - `user_agent: optional string or null`

      - `AttestedDeviceActor object`

        An attested mobile device authenticated via Apple App Attest.

        - `type: optional "attested_device_actor"`

          default: attested_device_actor

        - `external_client_id: string`

        - `kid_hash: string`

        - `ip_address: optional string or null`

        - `user_agent: optional string or null`

    - `claude_chat_id: string`

      The chat conversation the deletion targeted, e.g. "claude_chat_01HX...".

    - `id: optional string`

      Unique identifier for the activity e.g. 'activity_abcd1234'

    - `created_at: optional string`

      When this activity occurred.

      format: date-time

    - `organization_id: optional string or null`

      Organization ID this activity is associated with

    - `organization_uuid: optional string or null`

      Organization UUID where the activity occurred. Null when the activity is not tied to an organization (for example, login and logout events or calls to the Compliance API).

  - `ClaudeChatSyncSourceCreated object`

    A sync source was connected for syncing external content into Claude chats.

    - `type: optional "claude_chat_sync_source_created"`

      default: claude_chat_sync_source_created

    - `actor: APIActor or UserActor or UnauthenticatedUserActor or 9 more`

      - `APIActor object`

        - `type: optional "api_actor"`

          default: api_actor

        - `api_key_id: string`

        - `ip_address: string`

        - `user_agent: string`

      - `UserActor object`

        - `type: optional "user_actor"`

          default: user_actor

        - `email_address: string`

          format: email

        - `ip_address: string`

        - `user_agent: string`

        - `user_id: string`

      - `UnauthenticatedUserActor object`

        - `type: optional "unauthenticated_user_actor"`

          default: unauthenticated_user_actor

        - `ip_address: string`

        - `user_agent: string`

        - `unauthenticated_email_address: optional string or null`

          format: email

      - `AnthropicActor object`

        - `type: optional "anthropic_actor"`

          default: anthropic_actor

        - `email_address: optional string or null`

          format: email

      - `SystemActor object`

        Automated background processing performed by Anthropic systems, acting
        without a user or customer credential.

        - `type: optional "system_actor"`

          default: system_actor

        - `service: optional string or null`

          Name of the automated process that performed the action, when known.

      - `AgentActor object`

        An agent acting under its own identity rather than a user's.

        - `type: optional "agent_actor"`

          default: agent_actor

        - `agent_id: string`

          The agent's ID, such as "cagt_01HX...".

      - `AdminAPIKeyActor object`

        - `type: optional "admin_api_key_actor"`

          default: admin_api_key_actor

        - `admin_api_key_id: string`

        - `ip_address: string`

        - `user_agent: string`

      - `ServiceAccountActor object`

        - `type: optional "service_account_actor"`

          default: service_account_actor

        - `ip_address: string`

        - `service_account_id: string`

        - `user_agent: string`

      - `ScimDirectorySyncActor object`

        - `type: optional "scim_directory_sync_actor"`

          default: scim_directory_sync_actor

        - `directory_id: string`

        - `workos_event_id: string`

        - `idp_connection_type: optional string or null`

      - `FederatedIdentityActor object`

        A federated external workload authenticated via a verified OIDC token.

        Carries the verified issuer, subject, and audience claims from the
        presented JWT.

        - `type: optional "federated_identity_actor"`

          default: federated_identity_actor

        - `issuer: string`

        - `subject: string`

        - `audience: optional array of string`

        - `ip_address: optional string or null`

        - `user_agent: optional string or null`

      - `FederatedActor object`

        An external identity asserted by a trusted provider — a cloud-provider
        gateway or a customer-registered federation issuer — acting without an
        Anthropic-provisioned account or service account.

        - `type: optional "federated_actor"`

          default: federated_actor

        - `provider: Aws or Azure or Gcp or Oidc`

          - `Aws object`

            Asserting party: the AWS account the organization is bound to.

            - `type: optional "aws"`

              default: aws

            - `account_id: string`

            - `signed_principal: string`

              The AWS-signed ARN of the IAM principal that requested the token.

          - `Azure object`

            Asserting party: the Azure subscription the organization is bound to.

            - `type: optional "azure"`

              default: azure

            - `subscription_id: string`

          - `Gcp object`

            Asserting party: the GCP project the organization is bound to.

            - `type: optional "gcp"`

              default: gcp

            - `project_number: string`

          - `Oidc object`

            Asserting party: a customer-registered OIDC federation issuer.

            - `type: optional "oidc"`

              default: oidc

            - `issuer: optional string or null`

              The federation issuer's URL. Null when the presented credential failed verification.

        - `ip_address: optional string or null`

        - `subject: optional string or null`

          The provider's verified identifier for the caller; its form depends on the provider.

        - `user_agent: optional string or null`

      - `AttestedDeviceActor object`

        An attested mobile device authenticated via Apple App Attest.

        - `type: optional "attested_device_actor"`

          default: attested_device_actor

        - `external_client_id: string`

        - `kid_hash: string`

        - `ip_address: optional string or null`

        - `user_agent: optional string or null`

    - `claude_chat_sync_source_id: string`

      Tagged ID of the chat-scoped sync source that was created.

    - `provider: string`

      The external provider backing the sync source, e.g. `github`, `google_drive`, `outline`, `slack`, `salesforce`, `google_calendar`, `gmail`, `asana`, or `mcp_resources`.

    - `id: optional string`

      Unique identifier for the activity e.g. 'activity_abcd1234'

    - `created_at: optional string`

      When this activity occurred.

      format: date-time

    - `organization_id: optional string or null`

      Organization ID this activity is associated with

    - `organization_uuid: optional string or null`

      Organization UUID where the activity occurred. Null when the activity is not tied to an organization (for example, login and logout events or calls to the Compliance API).

    - `resource_descriptor: optional string or null`

      A short provider-specific identifier for the external resource that was connected, e.g. `owner/repo` for GitHub or a file ID for Google Drive.

  - `ClaudeChatSyncSourceDeleted object`

    A sync source was disconnected from Claude chats.

    - `type: optional "claude_chat_sync_source_deleted"`

      default: claude_chat_sync_source_deleted

    - `actor: APIActor or UserActor or UnauthenticatedUserActor or 9 more`

      - `APIActor object`

        - `type: optional "api_actor"`

          default: api_actor

        - `api_key_id: string`

        - `ip_address: string`

        - `user_agent: string`

      - `UserActor object`

        - `type: optional "user_actor"`

          default: user_actor

        - `email_address: string`

          format: email

        - `ip_address: string`

        - `user_agent: string`

        - `user_id: string`

      - `UnauthenticatedUserActor object`

        - `type: optional "unauthenticated_user_actor"`

          default: unauthenticated_user_actor

        - `ip_address: string`

        - `user_agent: string`

        - `unauthenticated_email_address: optional string or null`

          format: email

      - `AnthropicActor object`

        - `type: optional "anthropic_actor"`

          default: anthropic_actor

        - `email_address: optional string or null`

          format: email

      - `SystemActor object`

        Automated background processing performed by Anthropic systems, acting
        without a user or customer credential.

        - `type: optional "system_actor"`

          default: system_actor

        - `service: optional string or null`

          Name of the automated process that performed the action, when known.

      - `AgentActor object`

        An agent acting under its own identity rather than a user's.

        - `type: optional "agent_actor"`

          default: agent_actor

        - `agent_id: string`

          The agent's ID, such as "cagt_01HX...".

      - `AdminAPIKeyActor object`

        - `type: optional "admin_api_key_actor"`

          default: admin_api_key_actor

        - `admin_api_key_id: string`

        - `ip_address: string`

        - `user_agent: string`

      - `ServiceAccountActor object`

        - `type: optional "service_account_actor"`

          default: service_account_actor

        - `ip_address: string`

        - `service_account_id: string`

        - `user_agent: string`

      - `ScimDirectorySyncActor object`

        - `type: optional "scim_directory_sync_actor"`

          default: scim_directory_sync_actor

        - `directory_id: string`

        - `workos_event_id: string`

        - `idp_connection_type: optional string or null`

      - `FederatedIdentityActor object`

        A federated external workload authenticated via a verified OIDC token.

        Carries the verified issuer, subject, and audience claims from the
        presented JWT.

        - `type: optional "federated_identity_actor"`

          default: federated_identity_actor

        - `issuer: string`

        - `subject: string`

        - `audience: optional array of string`

        - `ip_address: optional string or null`

        - `user_agent: optional string or null`

      - `FederatedActor object`

        An external identity asserted by a trusted provider — a cloud-provider
        gateway or a customer-registered federation issuer — acting without an
        Anthropic-provisioned account or service account.

        - `type: optional "federated_actor"`

          default: federated_actor

        - `provider: Aws or Azure or Gcp or Oidc`

          - `Aws object`

            Asserting party: the AWS account the organization is bound to.

            - `type: optional "aws"`

              default: aws

            - `account_id: string`

            - `signed_principal: string`

              The AWS-signed ARN of the IAM principal that requested the token.

          - `Azure object`

            Asserting party: the Azure subscription the organization is bound to.

            - `type: optional "azure"`

              default: azure

            - `subscription_id: string`

          - `Gcp object`

            Asserting party: the GCP project the organization is bound to.

            - `type: optional "gcp"`

              default: gcp

            - `project_number: string`

          - `Oidc object`

            Asserting party: a customer-registered OIDC federation issuer.

            - `type: optional "oidc"`

              default: oidc

            - `issuer: optional string or null`

              The federation issuer's URL. Null when the presented credential failed verification.

        - `ip_address: optional string or null`

        - `subject: optional string or null`

          The provider's verified identifier for the caller; its form depends on the provider.

        - `user_agent: optional string or null`

      - `AttestedDeviceActor object`

        An attested mobile device authenticated via Apple App Attest.

        - `type: optional "attested_device_actor"`

          default: attested_device_actor

        - `external_client_id: string`

        - `kid_hash: string`

        - `ip_address: optional string or null`

        - `user_agent: optional string or null`

    - `claude_chat_sync_source_id: string`

      Tagged ID of the chat-scoped sync source that was deleted.

    - `provider: string`

      The external provider backing the sync source. Always `unspecified` for deletion events.

    - `id: optional string`

      Unique identifier for the activity e.g. 'activity_abcd1234'

    - `created_at: optional string`

      When this activity occurred.

      format: date-time

    - `organization_id: optional string or null`

      Organization ID this activity is associated with

    - `organization_uuid: optional string or null`

      Organization UUID where the activity occurred. Null when the activity is not tied to an organization (for example, login and logout events or calls to the Compliance API).

  - `ClaudeChatSyncSourceUpdated object`

    A Claude chat sync source's configuration was updated.

    - `type: optional "claude_chat_sync_source_updated"`

      default: claude_chat_sync_source_updated

    - `actor: APIActor or UserActor or UnauthenticatedUserActor or 9 more`

      - `APIActor object`

        - `type: optional "api_actor"`

          default: api_actor

        - `api_key_id: string`

        - `ip_address: string`

        - `user_agent: string`

      - `UserActor object`

        - `type: optional "user_actor"`

          default: user_actor

        - `email_address: string`

          format: email

        - `ip_address: string`

        - `user_agent: string`

        - `user_id: string`

      - `UnauthenticatedUserActor object`

        - `type: optional "unauthenticated_user_actor"`

          default: unauthenticated_user_actor

        - `ip_address: string`

        - `user_agent: string`

        - `unauthenticated_email_address: optional string or null`

          format: email

      - `AnthropicActor object`

        - `type: optional "anthropic_actor"`

          default: anthropic_actor

        - `email_address: optional string or null`

          format: email

      - `SystemActor object`

        Automated background processing performed by Anthropic systems, acting
        without a user or customer credential.

        - `type: optional "system_actor"`

          default: system_actor

        - `service: optional string or null`

          Name of the automated process that performed the action, when known.

      - `AgentActor object`

        An agent acting under its own identity rather than a user's.

        - `type: optional "agent_actor"`

          default: agent_actor

        - `agent_id: string`

          The agent's ID, such as "cagt_01HX...".

      - `AdminAPIKeyActor object`

        - `type: optional "admin_api_key_actor"`

          default: admin_api_key_actor

        - `admin_api_key_id: string`

        - `ip_address: string`

        - `user_agent: string`

      - `ServiceAccountActor object`

        - `type: optional "service_account_actor"`

          default: service_account_actor

        - `ip_address: string`

        - `service_account_id: string`

        - `user_agent: string`

      - `ScimDirectorySyncActor object`

        - `type: optional "scim_directory_sync_actor"`

          default: scim_directory_sync_actor

        - `directory_id: string`

        - `workos_event_id: string`

        - `idp_connection_type: optional string or null`

      - `FederatedIdentityActor object`

        A federated external workload authenticated via a verified OIDC token.

        Carries the verified issuer, subject, and audience claims from the
        presented JWT.

        - `type: optional "federated_identity_actor"`

          default: federated_identity_actor

        - `issuer: string`

        - `subject: string`

        - `audience: optional array of string`

        - `ip_address: optional string or null`

        - `user_agent: optional string or null`

      - `FederatedActor object`

        An external identity asserted by a trusted provider — a cloud-provider
        gateway or a customer-registered federation issuer — acting without an
        Anthropic-provisioned account or service account.

        - `type: optional "federated_actor"`

          default: federated_actor

        - `provider: Aws or Azure or Gcp or Oidc`

          - `Aws object`

            Asserting party: the AWS account the organization is bound to.

            - `type: optional "aws"`

              default: aws

            - `account_id: string`

            - `signed_principal: string`

              The AWS-signed ARN of the IAM principal that requested the token.

          - `Azure object`

            Asserting party: the Azure subscription the organization is bound to.

            - `type: optional "azure"`

              default: azure

            - `subscription_id: string`

          - `Gcp object`

            Asserting party: the GCP project the organization is bound to.

            - `type: optional "gcp"`

              default: gcp

            - `project_number: string`

          - `Oidc object`

            Asserting party: a customer-registered OIDC federation issuer.

            - `type: optional "oidc"`

              default: oidc

            - `issuer: optional string or null`

              The federation issuer's URL. Null when the presented credential failed verification.

        - `ip_address: optional string or null`

        - `subject: optional string or null`

          The provider's verified identifier for the caller; its form depends on the provider.

        - `user_agent: optional string or null`

      - `AttestedDeviceActor object`

        An attested mobile device authenticated via Apple App Attest.

        - `type: optional "attested_device_actor"`

          default: attested_device_actor

        - `external_client_id: string`

        - `kid_hash: string`

        - `ip_address: optional string or null`

        - `user_agent: optional string or null`

    - `claude_chat_sync_source_id: string`

      Tagged ID of the chat-scoped sync source that was updated.

    - `provider: string`

      The external provider backing the sync source, e.g. `github`, `google_drive`, `outline`, `slack`, `salesforce`, `google_calendar`, `gmail`, `asana`, or `mcp_resources`.

    - `id: optional string`

      Unique identifier for the activity e.g. 'activity_abcd1234'

    - `config_changed: optional boolean or null`

      Whether the update changed the stored sync-source configuration, including sync settings such as path filters. False for a re-sync or a metadata-only refresh of the same resource.

    - `created_at: optional string`

      When this activity occurred.

      format: date-time

    - `organization_id: optional string or null`

      Organization ID this activity is associated with

    - `organization_uuid: optional string or null`

      Organization UUID where the activity occurred. Null when the activity is not tied to an organization (for example, login and logout events or calls to the Compliance API).

    - `resource_descriptor: optional string or null`

      A short provider-specific identifier for the external resource after the update, e.g. `owner/repo` for GitHub or a file ID for Google Drive.

  - `ClaudeChatTagsUpdated object`

    The tags on a chat were changed: a value was set or changed for some tag keys, or removed for others.

    - `type: optional "claude_chat_tags_updated"`

      default: claude_chat_tags_updated

    - `actor: APIActor or UserActor or UnauthenticatedUserActor or 9 more`

      - `APIActor object`

        - `type: optional "api_actor"`

          default: api_actor

        - `api_key_id: string`

        - `ip_address: string`

        - `user_agent: string`

      - `UserActor object`

        - `type: optional "user_actor"`

          default: user_actor

        - `email_address: string`

          format: email

        - `ip_address: string`

        - `user_agent: string`

        - `user_id: string`

      - `UnauthenticatedUserActor object`

        - `type: optional "unauthenticated_user_actor"`

          default: unauthenticated_user_actor

        - `ip_address: string`

        - `user_agent: string`

        - `unauthenticated_email_address: optional string or null`

          format: email

      - `AnthropicActor object`

        - `type: optional "anthropic_actor"`

          default: anthropic_actor

        - `email_address: optional string or null`

          format: email

      - `SystemActor object`

        Automated background processing performed by Anthropic systems, acting
        without a user or customer credential.

        - `type: optional "system_actor"`

          default: system_actor

        - `service: optional string or null`

          Name of the automated process that performed the action, when known.

      - `AgentActor object`

        An agent acting under its own identity rather than a user's.

        - `type: optional "agent_actor"`

          default: agent_actor

        - `agent_id: string`

          The agent's ID, such as "cagt_01HX...".

      - `AdminAPIKeyActor object`

        - `type: optional "admin_api_key_actor"`

          default: admin_api_key_actor

        - `admin_api_key_id: string`

        - `ip_address: string`

        - `user_agent: string`

      - `ServiceAccountActor object`

        - `type: optional "service_account_actor"`

          default: service_account_actor

        - `ip_address: string`

        - `service_account_id: string`

        - `user_agent: string`

      - `ScimDirectorySyncActor object`

        - `type: optional "scim_directory_sync_actor"`

          default: scim_directory_sync_actor

        - `directory_id: string`

        - `workos_event_id: string`

        - `idp_connection_type: optional string or null`

      - `FederatedIdentityActor object`

        A federated external workload authenticated via a verified OIDC token.

        Carries the verified issuer, subject, and audience claims from the
        presented JWT.

        - `type: optional "federated_identity_actor"`

          default: federated_identity_actor

        - `issuer: string`

        - `subject: string`

        - `audience: optional array of string`

        - `ip_address: optional string or null`

        - `user_agent: optional string or null`

      - `FederatedActor object`

        An external identity asserted by a trusted provider — a cloud-provider
        gateway or a customer-registered federation issuer — acting without an
        Anthropic-provisioned account or service account.

        - `type: optional "federated_actor"`

          default: federated_actor

        - `provider: Aws or Azure or Gcp or Oidc`

          - `Aws object`

            Asserting party: the AWS account the organization is bound to.

            - `type: optional "aws"`

              default: aws

            - `account_id: string`

            - `signed_principal: string`

              The AWS-signed ARN of the IAM principal that requested the token.

          - `Azure object`

            Asserting party: the Azure subscription the organization is bound to.

            - `type: optional "azure"`

              default: azure

            - `subscription_id: string`

          - `Gcp object`

            Asserting party: the GCP project the organization is bound to.

            - `type: optional "gcp"`

              default: gcp

            - `project_number: string`

          - `Oidc object`

            Asserting party: a customer-registered OIDC federation issuer.

            - `type: optional "oidc"`

              default: oidc

            - `issuer: optional string or null`

              The federation issuer's URL. Null when the presented credential failed verification.

        - `ip_address: optional string or null`

        - `subject: optional string or null`

          The provider's verified identifier for the caller; its form depends on the provider.

        - `user_agent: optional string or null`

      - `AttestedDeviceActor object`

        An attested mobile device authenticated via Apple App Attest.

        - `type: optional "attested_device_actor"`

          default: attested_device_actor

        - `external_client_id: string`

        - `kid_hash: string`

        - `ip_address: optional string or null`

        - `user_agent: optional string or null`

    - `claude_chat_id: string`

      Tagged ID of the chat, e.g. "claude_chat_01HX...".

    - `id: optional string`

      Unique identifier for the activity e.g. 'activity_abcd1234'

    - `created_at: optional string`

      When this activity occurred.

      format: date-time

    - `organization_id: optional string or null`

      Organization ID this activity is associated with

    - `organization_uuid: optional string or null`

      Organization UUID where the activity occurred. Null when the activity is not tied to an organization (for example, login and logout events or calls to the Compliance API).

    - `removed_claude_project_tag_key_ids: optional array of string`

      Tagged IDs of the tag keys whose value was removed from the chat.

    - `set_claude_project_tag_key_ids: optional array of string`

      Tagged IDs of the tag keys whose value on the chat was set or changed.

  - `ClaudeChatUpdated object`

    A chat's metadata, such as its name or model, was updated.

    - `type: optional "claude_chat_updated"`

      default: claude_chat_updated

    - `actor: APIActor or UserActor or UnauthenticatedUserActor or 9 more`

      - `APIActor object`

        - `type: optional "api_actor"`

          default: api_actor

        - `api_key_id: string`

        - `ip_address: string`

        - `user_agent: string`

      - `UserActor object`

        - `type: optional "user_actor"`

          default: user_actor

        - `email_address: string`

          format: email

        - `ip_address: string`

        - `user_agent: string`

        - `user_id: string`

      - `UnauthenticatedUserActor object`

        - `type: optional "unauthenticated_user_actor"`

          default: unauthenticated_user_actor

        - `ip_address: string`

        - `user_agent: string`

        - `unauthenticated_email_address: optional string or null`

          format: email

      - `AnthropicActor object`

        - `type: optional "anthropic_actor"`

          default: anthropic_actor

        - `email_address: optional string or null`

          format: email

      - `SystemActor object`

        Automated background processing performed by Anthropic systems, acting
        without a user or customer credential.

        - `type: optional "system_actor"`

          default: system_actor

        - `service: optional string or null`

          Name of the automated process that performed the action, when known.

      - `AgentActor object`

        An agent acting under its own identity rather than a user's.

        - `type: optional "agent_actor"`

          default: agent_actor

        - `agent_id: string`

          The agent's ID, such as "cagt_01HX...".

      - `AdminAPIKeyActor object`

        - `type: optional "admin_api_key_actor"`

          default: admin_api_key_actor

        - `admin_api_key_id: string`

        - `ip_address: string`

        - `user_agent: string`

      - `ServiceAccountActor object`

        - `type: optional "service_account_actor"`

          default: service_account_actor

        - `ip_address: string`

        - `service_account_id: string`

        - `user_agent: string`

      - `ScimDirectorySyncActor object`

        - `type: optional "scim_directory_sync_actor"`

          default: scim_directory_sync_actor

        - `directory_id: string`

        - `workos_event_id: string`

        - `idp_connection_type: optional string or null`

      - `FederatedIdentityActor object`

        A federated external workload authenticated via a verified OIDC token.

        Carries the verified issuer, subject, and audience claims from the
        presented JWT.

        - `type: optional "federated_identity_actor"`

          default: federated_identity_actor

        - `issuer: string`

        - `subject: string`

        - `audience: optional array of string`

        - `ip_address: optional string or null`

        - `user_agent: optional string or null`

      - `FederatedActor object`

        An external identity asserted by a trusted provider — a cloud-provider
        gateway or a customer-registered federation issuer — acting without an
        Anthropic-provisioned account or service account.

        - `type: optional "federated_actor"`

          default: federated_actor

        - `provider: Aws or Azure or Gcp or Oidc`

          - `Aws object`

            Asserting party: the AWS account the organization is bound to.

            - `type: optional "aws"`

              default: aws

            - `account_id: string`

            - `signed_principal: string`

              The AWS-signed ARN of the IAM principal that requested the token.

          - `Azure object`

            Asserting party: the Azure subscription the organization is bound to.

            - `type: optional "azure"`

              default: azure

            - `subscription_id: string`

          - `Gcp object`

            Asserting party: the GCP project the organization is bound to.

            - `type: optional "gcp"`

              default: gcp

            - `project_number: string`

          - `Oidc object`

            Asserting party: a customer-registered OIDC federation issuer.

            - `type: optional "oidc"`

              default: oidc

            - `issuer: optional string or null`

              The federation issuer's URL. Null when the presented credential failed verification.

        - `ip_address: optional string or null`

        - `subject: optional string or null`

          The provider's verified identifier for the caller; its form depends on the provider.

        - `user_agent: optional string or null`

      - `AttestedDeviceActor object`

        An attested mobile device authenticated via Apple App Attest.

        - `type: optional "attested_device_actor"`

          default: attested_device_actor

        - `external_client_id: string`

        - `kid_hash: string`

        - `ip_address: optional string or null`

        - `user_agent: optional string or null`

    - `claude_chat_id: string`

      Tagged ID of the updated conversation, e.g. "claude_chat_01HX...".

    - `id: optional string`

      Unique identifier for the activity e.g. 'activity_abcd1234'

    - `acted_through: optional "claude_tool" or "unspecified" or null`

      The software known to have made the update on the actor's behalf. `claude_tool`: the chat was renamed through Claude's built-in tool for renaming chats. The actor is then the chat's owner, and the IP address and user agent are placeholders (`0.0.0.0` and `UNKNOWN`). The value does not show whether the owner asked for the new name or approved it. Omitted otherwise; its absence does not show that a person made the update. Values may be added over time.

      - `"claude_tool"`

      - `"unspecified"`

    - `claude_project_id: optional string or null`

      Tagged ID of the project the chat belongs to, if any, e.g. "claude_proj_01HX...".

    - `created_at: optional string`

      When this activity occurred.

      format: date-time

    - `organization_id: optional string or null`

      Organization ID this activity is associated with

    - `organization_uuid: optional string or null`

      Organization UUID where the activity occurred. Null when the activity is not tied to an organization (for example, login and logout events or calls to the Compliance API).

  - `ClaudeChatViewed object`

    A user viewed a Claude.ai chat conversation.

    - `type: optional "claude_chat_viewed"`

      default: claude_chat_viewed

    - `actor: APIActor or UserActor or UnauthenticatedUserActor or 9 more`

      - `APIActor object`

        - `type: optional "api_actor"`

          default: api_actor

        - `api_key_id: string`

        - `ip_address: string`

        - `user_agent: string`

      - `UserActor object`

        - `type: optional "user_actor"`

          default: user_actor

        - `email_address: string`

          format: email

        - `ip_address: string`

        - `user_agent: string`

        - `user_id: string`

      - `UnauthenticatedUserActor object`

        - `type: optional "unauthenticated_user_actor"`

          default: unauthenticated_user_actor

        - `ip_address: string`

        - `user_agent: string`

        - `unauthenticated_email_address: optional string or null`

          format: email

      - `AnthropicActor object`

        - `type: optional "anthropic_actor"`

          default: anthropic_actor

        - `email_address: optional string or null`

          format: email

      - `SystemActor object`

        Automated background processing performed by Anthropic systems, acting
        without a user or customer credential.

        - `type: optional "system_actor"`

          default: system_actor

        - `service: optional string or null`

          Name of the automated process that performed the action, when known.

      - `AgentActor object`

        An agent acting under its own identity rather than a user's.

        - `type: optional "agent_actor"`

          default: agent_actor

        - `agent_id: string`

          The agent's ID, such as "cagt_01HX...".

      - `AdminAPIKeyActor object`

        - `type: optional "admin_api_key_actor"`

          default: admin_api_key_actor

        - `admin_api_key_id: string`

        - `ip_address: string`

        - `user_agent: string`

      - `ServiceAccountActor object`

        - `type: optional "service_account_actor"`

          default: service_account_actor

        - `ip_address: string`

        - `service_account_id: string`

        - `user_agent: string`

      - `ScimDirectorySyncActor object`

        - `type: optional "scim_directory_sync_actor"`

          default: scim_directory_sync_actor

        - `directory_id: string`

        - `workos_event_id: string`

        - `idp_connection_type: optional string or null`

      - `FederatedIdentityActor object`

        A federated external workload authenticated via a verified OIDC token.

        Carries the verified issuer, subject, and audience claims from the
        presented JWT.

        - `type: optional "federated_identity_actor"`

          default: federated_identity_actor

        - `issuer: string`

        - `subject: string`

        - `audience: optional array of string`

        - `ip_address: optional string or null`

        - `user_agent: optional string or null`

      - `FederatedActor object`

        An external identity asserted by a trusted provider — a cloud-provider
        gateway or a customer-registered federation issuer — acting without an
        Anthropic-provisioned account or service account.

        - `type: optional "federated_actor"`

          default: federated_actor

        - `provider: Aws or Azure or Gcp or Oidc`

          - `Aws object`

            Asserting party: the AWS account the organization is bound to.

            - `type: optional "aws"`

              default: aws

            - `account_id: string`

            - `signed_principal: string`

              The AWS-signed ARN of the IAM principal that requested the token.

          - `Azure object`

            Asserting party: the Azure subscription the organization is bound to.

            - `type: optional "azure"`

              default: azure

            - `subscription_id: string`

          - `Gcp object`

            Asserting party: the GCP project the organization is bound to.

            - `type: optional "gcp"`

              default: gcp

            - `project_number: string`

          - `Oidc object`

            Asserting party: a customer-registered OIDC federation issuer.

            - `type: optional "oidc"`

              default: oidc

            - `issuer: optional string or null`

              The federation issuer's URL. Null when the presented credential failed verification.

        - `ip_address: optional string or null`

        - `subject: optional string or null`

          The provider's verified identifier for the caller; its form depends on the provider.

        - `user_agent: optional string or null`

      - `AttestedDeviceActor object`

        An attested mobile device authenticated via Apple App Attest.

        - `type: optional "attested_device_actor"`

          default: attested_device_actor

        - `external_client_id: string`

        - `kid_hash: string`

        - `ip_address: optional string or null`

        - `user_agent: optional string or null`

    - `claude_chat_id: string`

      The chat conversation that was viewed, e.g. "claude_chat_01Ab...".

    - `id: optional string`

      Unique identifier for the activity e.g. 'activity_abcd1234'

    - `claude_project_id: optional string or null`

      The project the chat belongs to, if any, e.g. "claude_proj_01Ab...".

    - `created_at: optional string`

      When this activity occurred.

      format: date-time

    - `organization_id: optional string or null`

      Organization ID this activity is associated with

    - `organization_uuid: optional string or null`

      Organization UUID where the activity occurred. Null when the activity is not tied to an organization (for example, login and logout events or calls to the Compliance API).

  - `ClaudeCodeApprovalsOrgPolicyUpdated object`

    An admin changed the organization policy setting of Claude Approvals for one GitHub organization: whether its policy applies, or which repository holds it.

    - `type: optional "claude_code_approvals_org_policy_updated"`

      default: claude_code_approvals_org_policy_updated

    - `actor: APIActor or UserActor or UnauthenticatedUserActor or 9 more`

      - `APIActor object`

        - `type: optional "api_actor"`

          default: api_actor

        - `api_key_id: string`

        - `ip_address: string`

        - `user_agent: string`

      - `UserActor object`

        - `type: optional "user_actor"`

          default: user_actor

        - `email_address: string`

          format: email

        - `ip_address: string`

        - `user_agent: string`

        - `user_id: string`

      - `UnauthenticatedUserActor object`

        - `type: optional "unauthenticated_user_actor"`

          default: unauthenticated_user_actor

        - `ip_address: string`

        - `user_agent: string`

        - `unauthenticated_email_address: optional string or null`

          format: email

      - `AnthropicActor object`

        - `type: optional "anthropic_actor"`

          default: anthropic_actor

        - `email_address: optional string or null`

          format: email

      - `SystemActor object`

        Automated background processing performed by Anthropic systems, acting
        without a user or customer credential.

        - `type: optional "system_actor"`

          default: system_actor

        - `service: optional string or null`

          Name of the automated process that performed the action, when known.

      - `AgentActor object`

        An agent acting under its own identity rather than a user's.

        - `type: optional "agent_actor"`

          default: agent_actor

        - `agent_id: string`

          The agent's ID, such as "cagt_01HX...".

      - `AdminAPIKeyActor object`

        - `type: optional "admin_api_key_actor"`

          default: admin_api_key_actor

        - `admin_api_key_id: string`

        - `ip_address: string`

        - `user_agent: string`

      - `ServiceAccountActor object`

        - `type: optional "service_account_actor"`

          default: service_account_actor

        - `ip_address: string`

        - `service_account_id: string`

        - `user_agent: string`

      - `ScimDirectorySyncActor object`

        - `type: optional "scim_directory_sync_actor"`

          default: scim_directory_sync_actor

        - `directory_id: string`

        - `workos_event_id: string`

        - `idp_connection_type: optional string or null`

      - `FederatedIdentityActor object`

        A federated external workload authenticated via a verified OIDC token.

        Carries the verified issuer, subject, and audience claims from the
        presented JWT.

        - `type: optional "federated_identity_actor"`

          default: federated_identity_actor

        - `issuer: string`

        - `subject: string`

        - `audience: optional array of string`

        - `ip_address: optional string or null`

        - `user_agent: optional string or null`

      - `FederatedActor object`

        An external identity asserted by a trusted provider — a cloud-provider
        gateway or a customer-registered federation issuer — acting without an
        Anthropic-provisioned account or service account.

        - `type: optional "federated_actor"`

          default: federated_actor

        - `provider: Aws or Azure or Gcp or Oidc`

          - `Aws object`

            Asserting party: the AWS account the organization is bound to.

            - `type: optional "aws"`

              default: aws

            - `account_id: string`

            - `signed_principal: string`

              The AWS-signed ARN of the IAM principal that requested the token.

          - `Azure object`

            Asserting party: the Azure subscription the organization is bound to.

            - `type: optional "azure"`

              default: azure

            - `subscription_id: string`

          - `Gcp object`

            Asserting party: the GCP project the organization is bound to.

            - `type: optional "gcp"`

              default: gcp

            - `project_number: string`

          - `Oidc object`

            Asserting party: a customer-registered OIDC federation issuer.

            - `type: optional "oidc"`

              default: oidc

            - `issuer: optional string or null`

              The federation issuer's URL. Null when the presented credential failed verification.

        - `ip_address: optional string or null`

        - `subject: optional string or null`

          The provider's verified identifier for the caller; its form depends on the provider.

        - `user_agent: optional string or null`

      - `AttestedDeviceActor object`

        An attested mobile device authenticated via Apple App Attest.

        - `type: optional "attested_device_actor"`

          default: attested_device_actor

        - `external_client_id: string`

        - `kid_hash: string`

        - `ip_address: optional string or null`

        - `user_agent: optional string or null`

    - `enabled: boolean`

      Whether the policy applies after the update.

    - `github_account_id: number`

      Numeric GitHub ID of the GitHub organization that the policy applies to.

    - `id: optional string`

      Unique identifier for the activity e.g. 'activity_abcd1234'

    - `created_at: optional string`

      When this activity occurred.

      format: date-time

    - `ghe_configuration_id: optional number or null`

      ID of the GitHub Enterprise Server configuration that the GitHub organization is on. Null for github.com.

    - `github_repository_id: optional number or null`

      Numeric GitHub ID of the repository that holds the policy after the update. Null for the GitHub organization's own `claude-config`.

    - `organization_id: optional string or null`

      Organization ID this activity is associated with

    - `organization_uuid: optional string or null`

      Organization UUID where the activity occurred. Null when the activity is not tied to an organization (for example, login and logout events or calls to the Compliance API).

    - `repository_ghe_configuration_id: optional number or null`

      ID of the GitHub Enterprise Server configuration that the repository is on. Null for github.com, and where `github_repository_id` is null.

  - `ClaudeCodeApprovalsOrgSettingsUpdated object`

    Claude Approvals was set to on or off for the whole Claude organization. When the actor is a person, that person set it in the organization's settings. With a `system_actor`, a policy file in one of the organization's repositories turned it on. With an `anthropic_actor`, Anthropic staff turned it off. These last two happen only where the organization had no saved value.

    - `type: optional "claude_code_approvals_org_settings_updated"`

      default: claude_code_approvals_org_settings_updated

    - `actor: APIActor or UserActor or UnauthenticatedUserActor or 9 more`

      - `APIActor object`

        - `type: optional "api_actor"`

          default: api_actor

        - `api_key_id: string`

        - `ip_address: string`

        - `user_agent: string`

      - `UserActor object`

        - `type: optional "user_actor"`

          default: user_actor

        - `email_address: string`

          format: email

        - `ip_address: string`

        - `user_agent: string`

        - `user_id: string`

      - `UnauthenticatedUserActor object`

        - `type: optional "unauthenticated_user_actor"`

          default: unauthenticated_user_actor

        - `ip_address: string`

        - `user_agent: string`

        - `unauthenticated_email_address: optional string or null`

          format: email

      - `AnthropicActor object`

        - `type: optional "anthropic_actor"`

          default: anthropic_actor

        - `email_address: optional string or null`

          format: email

      - `SystemActor object`

        Automated background processing performed by Anthropic systems, acting
        without a user or customer credential.

        - `type: optional "system_actor"`

          default: system_actor

        - `service: optional string or null`

          Name of the automated process that performed the action, when known.

      - `AgentActor object`

        An agent acting under its own identity rather than a user's.

        - `type: optional "agent_actor"`

          default: agent_actor

        - `agent_id: string`

          The agent's ID, such as "cagt_01HX...".

      - `AdminAPIKeyActor object`

        - `type: optional "admin_api_key_actor"`

          default: admin_api_key_actor

        - `admin_api_key_id: string`

        - `ip_address: string`

        - `user_agent: string`

      - `ServiceAccountActor object`

        - `type: optional "service_account_actor"`

          default: service_account_actor

        - `ip_address: string`

        - `service_account_id: string`

        - `user_agent: string`

      - `ScimDirectorySyncActor object`

        - `type: optional "scim_directory_sync_actor"`

          default: scim_directory_sync_actor

        - `directory_id: string`

        - `workos_event_id: string`

        - `idp_connection_type: optional string or null`

      - `FederatedIdentityActor object`

        A federated external workload authenticated via a verified OIDC token.

        Carries the verified issuer, subject, and audience claims from the
        presented JWT.

        - `type: optional "federated_identity_actor"`

          default: federated_identity_actor

        - `issuer: string`

        - `subject: string`

        - `audience: optional array of string`

        - `ip_address: optional string or null`

        - `user_agent: optional string or null`

      - `FederatedActor object`

        An external identity asserted by a trusted provider — a cloud-provider
        gateway or a customer-registered federation issuer — acting without an
        Anthropic-provisioned account or service account.

        - `type: optional "federated_actor"`

          default: federated_actor

        - `provider: Aws or Azure or Gcp or Oidc`

          - `Aws object`

            Asserting party: the AWS account the organization is bound to.

            - `type: optional "aws"`

              default: aws

            - `account_id: string`

            - `signed_principal: string`

              The AWS-signed ARN of the IAM principal that requested the token.

          - `Azure object`

            Asserting party: the Azure subscription the organization is bound to.

            - `type: optional "azure"`

              default: azure

            - `subscription_id: string`

          - `Gcp object`

            Asserting party: the GCP project the organization is bound to.

            - `type: optional "gcp"`

              default: gcp

            - `project_number: string`

          - `Oidc object`

            Asserting party: a customer-registered OIDC federation issuer.

            - `type: optional "oidc"`

              default: oidc

            - `issuer: optional string or null`

              The federation issuer's URL. Null when the presented credential failed verification.

        - `ip_address: optional string or null`

        - `subject: optional string or null`

          The provider's verified identifier for the caller; its form depends on the provider.

        - `user_agent: optional string or null`

      - `AttestedDeviceActor object`

        An attested mobile device authenticated via Apple App Attest.

        - `type: optional "attested_device_actor"`

          default: attested_device_actor

        - `external_client_id: string`

        - `kid_hash: string`

        - `ip_address: optional string or null`

        - `user_agent: optional string or null`

    - `enabled: boolean`

      True when the organization allows Claude Approvals: it can run in repositories that have a policy file, unless it is turned off for the repository or its GitHub organization. False when it is blocked for the whole Claude organization; a policy file merged later doesn't turn it on.

    - `id: optional string`

      Unique identifier for the activity e.g. 'activity_abcd1234'

    - `created_at: optional string`

      When this activity occurred.

      format: date-time

    - `organization_id: optional string or null`

      Organization ID this activity is associated with

    - `organization_uuid: optional string or null`

      Organization UUID where the activity occurred. Null when the activity is not tied to an organization (for example, login and logout events or calls to the Compliance API).

  - `ClaudeCodeCredentialRevoked object`

    A Claude Code credential (runner pool key, agent proxy key, runner token, or session token) was revoked. The credential itself is never recorded.

    - `type: optional "claude_code_credential_revoked"`

      default: claude_code_credential_revoked

    - `actor: APIActor or UserActor or UnauthenticatedUserActor or 9 more`

      - `APIActor object`

        - `type: optional "api_actor"`

          default: api_actor

        - `api_key_id: string`

        - `ip_address: string`

        - `user_agent: string`

      - `UserActor object`

        - `type: optional "user_actor"`

          default: user_actor

        - `email_address: string`

          format: email

        - `ip_address: string`

        - `user_agent: string`

        - `user_id: string`

      - `UnauthenticatedUserActor object`

        - `type: optional "unauthenticated_user_actor"`

          default: unauthenticated_user_actor

        - `ip_address: string`

        - `user_agent: string`

        - `unauthenticated_email_address: optional string or null`

          format: email

      - `AnthropicActor object`

        - `type: optional "anthropic_actor"`

          default: anthropic_actor

        - `email_address: optional string or null`

          format: email

      - `SystemActor object`

        Automated background processing performed by Anthropic systems, acting
        without a user or customer credential.

        - `type: optional "system_actor"`

          default: system_actor

        - `service: optional string or null`

          Name of the automated process that performed the action, when known.

      - `AgentActor object`

        An agent acting under its own identity rather than a user's.

        - `type: optional "agent_actor"`

          default: agent_actor

        - `agent_id: string`

          The agent's ID, such as "cagt_01HX...".

      - `AdminAPIKeyActor object`

        - `type: optional "admin_api_key_actor"`

          default: admin_api_key_actor

        - `admin_api_key_id: string`

        - `ip_address: string`

        - `user_agent: string`

      - `ServiceAccountActor object`

        - `type: optional "service_account_actor"`

          default: service_account_actor

        - `ip_address: string`

        - `service_account_id: string`

        - `user_agent: string`

      - `ScimDirectorySyncActor object`

        - `type: optional "scim_directory_sync_actor"`

          default: scim_directory_sync_actor

        - `directory_id: string`

        - `workos_event_id: string`

        - `idp_connection_type: optional string or null`

      - `FederatedIdentityActor object`

        A federated external workload authenticated via a verified OIDC token.

        Carries the verified issuer, subject, and audience claims from the
        presented JWT.

        - `type: optional "federated_identity_actor"`

          default: federated_identity_actor

        - `issuer: string`

        - `subject: string`

        - `audience: optional array of string`

        - `ip_address: optional string or null`

        - `user_agent: optional string or null`

      - `FederatedActor object`

        An external identity asserted by a trusted provider — a cloud-provider
        gateway or a customer-registered federation issuer — acting without an
        Anthropic-provisioned account or service account.

        - `type: optional "federated_actor"`

          default: federated_actor

        - `provider: Aws or Azure or Gcp or Oidc`

          - `Aws object`

            Asserting party: the AWS account the organization is bound to.

            - `type: optional "aws"`

              default: aws

            - `account_id: string`

            - `signed_principal: string`

              The AWS-signed ARN of the IAM principal that requested the token.

          - `Azure object`

            Asserting party: the Azure subscription the organization is bound to.

            - `type: optional "azure"`

              default: azure

            - `subscription_id: string`

          - `Gcp object`

            Asserting party: the GCP project the organization is bound to.

            - `type: optional "gcp"`

              default: gcp

            - `project_number: string`

          - `Oidc object`

            Asserting party: a customer-registered OIDC federation issuer.

            - `type: optional "oidc"`

              default: oidc

            - `issuer: optional string or null`

              The federation issuer's URL. Null when the presented credential failed verification.

        - `ip_address: optional string or null`

        - `subject: optional string or null`

          The provider's verified identifier for the caller; its form depends on the provider.

        - `user_agent: optional string or null`

      - `AttestedDeviceActor object`

        An attested mobile device authenticated via Apple App Attest.

        - `type: optional "attested_device_actor"`

          default: attested_device_actor

        - `external_client_id: string`

        - `kid_hash: string`

        - `ip_address: optional string or null`

        - `user_agent: optional string or null`

    - `credential_type: "agent_proxy_key" or "runner_pool_key" or "runner_token" or 2 more`

      The kind of credential the revoked target identifies, when known. Subject-targeted revocations cascade to every credential delegated from the target regardless of kind; this field describes the target itself, not the full set of credentials the cascade reached. For a revocation submitted as a pasted credential the kind is best-effort and may be inaccurate; the recorded jti and the revocation itself are unaffected.

      - `"agent_proxy_key"`

      - `"runner_pool_key"`

      - `"runner_token"`

      - `"session_token"`

      - `"unspecified"`

    - `id: optional string`

      Unique identifier for the activity e.g. 'activity_abcd1234'

    - `agent_id: optional string or null`

      The agent identity whose Claude Code credentials were revoked, when revocation targeted every session created by an agent identity, e.g. "cagt_01HX...".

    - `created_at: optional string`

      When this activity occurred.

      format: date-time

    - `delegating_jti: optional string or null`

      The credential identifier whose delegated credentials were revoked (a chain revoke): every credential delegated from this one was revoked, but the credential itself was not. Distinct from `jti`, which records a revocation of the credential itself and its delegates.

    - `jti: optional string or null`

      The unique identifier of the revoked credential, recorded in its canonical form. Revoking a runner pool key also revokes every runner and session token delegated from it. A revocation submitted as a pasted credential is recorded by that credential's identifier.

    - `organization_id: optional string or null`

      Organization ID this activity is associated with

    - `organization_uuid: optional string or null`

      Organization UUID where the activity occurred. Null when the activity is not tied to an organization (for example, login and logout events or calls to the Compliance API).

    - `runner_id: optional string or null`

      The runner whose credentials were revoked, when revocation targeted every credential delegated from the runner, e.g. "ccrunner_01HX...".

    - `runner_pool_id: optional string or null`

      The runner pool whose credentials were revoked, when revocation targeted every credential delegated from the pool, e.g. "ccpool_01HX...".

    - `session_id: optional string or null`

      The session whose credentials were revoked, when revocation targeted every credential delegated from the session, e.g. "cse_01HX...".

    - `user_id: optional string or null`

      The user whose Claude Code credentials were revoked, when revocation targeted every credential minted for a user. Carries the user's tagged account ID, e.g. "user_01HX..." — the only form the revocation API accepts, so the field joins against other activities' account identifiers and never carries an email.

  - `ClaudeCodeReviewConfigUpdated object`

    Claude Code Review configuration was enabled/disabled for an org.

    - `type: optional "claude_code_review_config_updated"`

      default: claude_code_review_config_updated

    - `actor: APIActor or UserActor or UnauthenticatedUserActor or 9 more`

      - `APIActor object`

        - `type: optional "api_actor"`

          default: api_actor

        - `api_key_id: string`

        - `ip_address: string`

        - `user_agent: string`

      - `UserActor object`

        - `type: optional "user_actor"`

          default: user_actor

        - `email_address: string`

          format: email

        - `ip_address: string`

        - `user_agent: string`

        - `user_id: string`

      - `UnauthenticatedUserActor object`

        - `type: optional "unauthenticated_user_actor"`

          default: unauthenticated_user_actor

        - `ip_address: string`

        - `user_agent: string`

        - `unauthenticated_email_address: optional string or null`

          format: email

      - `AnthropicActor object`

        - `type: optional "anthropic_actor"`

          default: anthropic_actor

        - `email_address: optional string or null`

          format: email

      - `SystemActor object`

        Automated background processing performed by Anthropic systems, acting
        without a user or customer credential.

        - `type: optional "system_actor"`

          default: system_actor

        - `service: optional string or null`

          Name of the automated process that performed the action, when known.

      - `AgentActor object`

        An agent acting under its own identity rather than a user's.

        - `type: optional "agent_actor"`

          default: agent_actor

        - `agent_id: string`

          The agent's ID, such as "cagt_01HX...".

      - `AdminAPIKeyActor object`

        - `type: optional "admin_api_key_actor"`

          default: admin_api_key_actor

        - `admin_api_key_id: string`

        - `ip_address: string`

        - `user_agent: string`

      - `ServiceAccountActor object`

        - `type: optional "service_account_actor"`

          default: service_account_actor

        - `ip_address: string`

        - `service_account_id: string`

        - `user_agent: string`

      - `ScimDirectorySyncActor object`

        - `type: optional "scim_directory_sync_actor"`

          default: scim_directory_sync_actor

        - `directory_id: string`

        - `workos_event_id: string`

        - `idp_connection_type: optional string or null`

      - `FederatedIdentityActor object`

        A federated external workload authenticated via a verified OIDC token.

        Carries the verified issuer, subject, and audience claims from the
        presented JWT.

        - `type: optional "federated_identity_actor"`

          default: federated_identity_actor

        - `issuer: string`

        - `subject: string`

        - `audience: optional array of string`

        - `ip_address: optional string or null`

        - `user_agent: optional string or null`

      - `FederatedActor object`

        An external identity asserted by a trusted provider — a cloud-provider
        gateway or a customer-registered federation issuer — acting without an
        Anthropic-provisioned account or service account.

        - `type: optional "federated_actor"`

          default: federated_actor

        - `provider: Aws or Azure or Gcp or Oidc`

          - `Aws object`

            Asserting party: the AWS account the organization is bound to.

            - `type: optional "aws"`

              default: aws

            - `account_id: string`

            - `signed_principal: string`

              The AWS-signed ARN of the IAM principal that requested the token.

          - `Azure object`

            Asserting party: the Azure subscription the organization is bound to.

            - `type: optional "azure"`

              default: azure

            - `subscription_id: string`

          - `Gcp object`

            Asserting party: the GCP project the organization is bound to.

            - `type: optional "gcp"`

              default: gcp

            - `project_number: string`

          - `Oidc object`

            Asserting party: a customer-registered OIDC federation issuer.

            - `type: optional "oidc"`

              default: oidc

            - `issuer: optional string or null`

              The federation issuer's URL. Null when the presented credential failed verification.

        - `ip_address: optional string or null`

        - `subject: optional string or null`

          The provider's verified identifier for the caller; its form depends on the provider.

        - `user_agent: optional string or null`

      - `AttestedDeviceActor object`

        An attested mobile device authenticated via Apple App Attest.

        - `type: optional "attested_device_actor"`

          default: attested_device_actor

        - `external_client_id: string`

        - `kid_hash: string`

        - `ip_address: optional string or null`

        - `user_agent: optional string or null`

    - `enabled: boolean`

      Whether code review is now enabled

    - `id: optional string`

      Unique identifier for the activity e.g. 'activity_abcd1234'

    - `created_at: optional string`

      When this activity occurred.

      format: date-time

    - `environment_id: optional string or null`

      Environment used for code review

    - `model: optional string or null`

      Model configured for code review

    - `organization_id: optional string or null`

      Organization ID this activity is associated with

    - `organization_uuid: optional string or null`

      Organization UUID where the activity occurred. Null when the activity is not tied to an organization (for example, login and logout events or calls to the Compliance API).

    - `per_review_limit_usd: optional string or null`

      Per-review spend limit in USD

    - `previous_enabled: optional boolean or null`

      Whether code review was enabled before the change. Absent when no configuration existed before this update.

    - `previous_environment_id: optional string or null`

      Environment used for code review before the change. Absent when no configuration existed before this update or no environment was set.

    - `previous_model: optional string or null`

      Model configured for code review before the change. Absent when no configuration existed before this update or no model was set.

    - `previous_per_review_limit_usd: optional string or null`

      Per-review spend limit in USD before the change. Absent when no configuration existed before this update or no limit was set.

    - `previous_repo_monthly_limit_usd_cents: optional number or null`

      Default monthly Code Review spend limit before the change, in US cents. It applied to each repository that didn't have its own limit. Absent when a default wasn't set.

    - `previous_review_level: optional string or null`

      Review level set for the organization's code reviews before the change: "low" (Quick), "medium" (Standard) or "high" (Deep). Absent when no configuration existed before this update or no level was set.

    - `previous_show_tips: optional boolean or null`

      Whether tip-style pull-request comments were enabled before the change. Absent when no configuration existed before this update.

    - `previous_verification_enabled: optional boolean or null`

      Whether the verification stage of code review was enabled for the organization before the change. Absent when no configuration existed before this update or no preference was set.

    - `repo_monthly_limit_usd_cents: optional number or null`

      Default monthly Code Review spend limit after the change, in US cents. It applies to each repository that doesn't have its own limit. Absent when a default isn't set.

    - `review_level: optional string or null`

      Review level now set for the organization's code reviews: "low" (Quick), "medium" (Standard) or "high" (Deep). Repositories without their own level use this one. Absent when no level is set; the default level, Standard, then applies.

    - `show_tips: optional boolean or null`

      Whether tip-style pull-request comments are now enabled

    - `verification_enabled: optional boolean or null`

      Whether the verification stage of code review is now enabled for the organization. Absent when the organization has not set a preference and the default applies.

  - `ClaudeCodeReviewPromoEnrolled object`

    An organization admin enrolled the organization in a Claude Code Review promotion, for example by claiming promotional credits.

    - `type: optional "claude_code_review_promo_enrolled"`

      default: claude_code_review_promo_enrolled

    - `actor: APIActor or UserActor or UnauthenticatedUserActor or 9 more`

      - `APIActor object`

        - `type: optional "api_actor"`

          default: api_actor

        - `api_key_id: string`

        - `ip_address: string`

        - `user_agent: string`

      - `UserActor object`

        - `type: optional "user_actor"`

          default: user_actor

        - `email_address: string`

          format: email

        - `ip_address: string`

        - `user_agent: string`

        - `user_id: string`

      - `UnauthenticatedUserActor object`

        - `type: optional "unauthenticated_user_actor"`

          default: unauthenticated_user_actor

        - `ip_address: string`

        - `user_agent: string`

        - `unauthenticated_email_address: optional string or null`

          format: email

      - `AnthropicActor object`

        - `type: optional "anthropic_actor"`

          default: anthropic_actor

        - `email_address: optional string or null`

          format: email

      - `SystemActor object`

        Automated background processing performed by Anthropic systems, acting
        without a user or customer credential.

        - `type: optional "system_actor"`

          default: system_actor

        - `service: optional string or null`

          Name of the automated process that performed the action, when known.

      - `AgentActor object`

        An agent acting under its own identity rather than a user's.

        - `type: optional "agent_actor"`

          default: agent_actor

        - `agent_id: string`

          The agent's ID, such as "cagt_01HX...".

      - `AdminAPIKeyActor object`

        - `type: optional "admin_api_key_actor"`

          default: admin_api_key_actor

        - `admin_api_key_id: string`

        - `ip_address: string`

        - `user_agent: string`

      - `ServiceAccountActor object`

        - `type: optional "service_account_actor"`

          default: service_account_actor

        - `ip_address: string`

        - `service_account_id: string`

        - `user_agent: string`

      - `ScimDirectorySyncActor object`

        - `type: optional "scim_directory_sync_actor"`

          default: scim_directory_sync_actor

        - `directory_id: string`

        - `workos_event_id: string`

        - `idp_connection_type: optional string or null`

      - `FederatedIdentityActor object`

        A federated external workload authenticated via a verified OIDC token.

        Carries the verified issuer, subject, and audience claims from the
        presented JWT.

        - `type: optional "federated_identity_actor"`

          default: federated_identity_actor

        - `issuer: string`

        - `subject: string`

        - `audience: optional array of string`

        - `ip_address: optional string or null`

        - `user_agent: optional string or null`

      - `FederatedActor object`

        An external identity asserted by a trusted provider — a cloud-provider
        gateway or a customer-registered federation issuer — acting without an
        Anthropic-provisioned account or service account.

        - `type: optional "federated_actor"`

          default: federated_actor

        - `provider: Aws or Azure or Gcp or Oidc`

          - `Aws object`

            Asserting party: the AWS account the organization is bound to.

            - `type: optional "aws"`

              default: aws

            - `account_id: string`

            - `signed_principal: string`

              The AWS-signed ARN of the IAM principal that requested the token.

          - `Azure object`

            Asserting party: the Azure subscription the organization is bound to.

            - `type: optional "azure"`

              default: azure

            - `subscription_id: string`

          - `Gcp object`

            Asserting party: the GCP project the organization is bound to.

            - `type: optional "gcp"`

              default: gcp

            - `project_number: string`

          - `Oidc object`

            Asserting party: a customer-registered OIDC federation issuer.

            - `type: optional "oidc"`

              default: oidc

            - `issuer: optional string or null`

              The federation issuer's URL. Null when the presented credential failed verification.

        - `ip_address: optional string or null`

        - `subject: optional string or null`

          The provider's verified identifier for the caller; its form depends on the provider.

        - `user_agent: optional string or null`

      - `AttestedDeviceActor object`

        An attested mobile device authenticated via Apple App Attest.

        - `type: optional "attested_device_actor"`

          default: attested_device_actor

        - `external_client_id: string`

        - `kid_hash: string`

        - `ip_address: optional string or null`

        - `user_agent: optional string or null`

    - `promo_id: string`

      Identifier of the promotion the organization enrolled in.

    - `id: optional string`

      Unique identifier for the activity e.g. 'activity_abcd1234'

    - `created_at: optional string`

      When this activity occurred.

      format: date-time

    - `expires_at: optional string or null`

      When the organization's promotional access or credits expire.

      format: date-time

    - `organization_id: optional string or null`

      Organization ID this activity is associated with

    - `organization_uuid: optional string or null`

      Organization UUID where the activity occurred. Null when the activity is not tied to an organization (for example, login and logout events or calls to the Compliance API).

  - `ClaudeCodeReviewRepositoryAdded object`

    A repository was added to org-level Claude Code Review configuration.

    - `type: optional "claude_code_review_repository_added"`

      default: claude_code_review_repository_added

    - `actor: APIActor or UserActor or UnauthenticatedUserActor or 9 more`

      - `APIActor object`

        - `type: optional "api_actor"`

          default: api_actor

        - `api_key_id: string`

        - `ip_address: string`

        - `user_agent: string`

      - `UserActor object`

        - `type: optional "user_actor"`

          default: user_actor

        - `email_address: string`

          format: email

        - `ip_address: string`

        - `user_agent: string`

        - `user_id: string`

      - `UnauthenticatedUserActor object`

        - `type: optional "unauthenticated_user_actor"`

          default: unauthenticated_user_actor

        - `ip_address: string`

        - `user_agent: string`

        - `unauthenticated_email_address: optional string or null`

          format: email

      - `AnthropicActor object`

        - `type: optional "anthropic_actor"`

          default: anthropic_actor

        - `email_address: optional string or null`

          format: email

      - `SystemActor object`

        Automated background processing performed by Anthropic systems, acting
        without a user or customer credential.

        - `type: optional "system_actor"`

          default: system_actor

        - `service: optional string or null`

          Name of the automated process that performed the action, when known.

      - `AgentActor object`

        An agent acting under its own identity rather than a user's.

        - `type: optional "agent_actor"`

          default: agent_actor

        - `agent_id: string`

          The agent's ID, such as "cagt_01HX...".

      - `AdminAPIKeyActor object`

        - `type: optional "admin_api_key_actor"`

          default: admin_api_key_actor

        - `admin_api_key_id: string`

        - `ip_address: string`

        - `user_agent: string`

      - `ServiceAccountActor object`

        - `type: optional "service_account_actor"`

          default: service_account_actor

        - `ip_address: string`

        - `service_account_id: string`

        - `user_agent: string`

      - `ScimDirectorySyncActor object`

        - `type: optional "scim_directory_sync_actor"`

          default: scim_directory_sync_actor

        - `directory_id: string`

        - `workos_event_id: string`

        - `idp_connection_type: optional string or null`

      - `FederatedIdentityActor object`

        A federated external workload authenticated via a verified OIDC token.

        Carries the verified issuer, subject, and audience claims from the
        presented JWT.

        - `type: optional "federated_identity_actor"`

          default: federated_identity_actor

        - `issuer: string`

        - `subject: string`

        - `audience: optional array of string`

        - `ip_address: optional string or null`

        - `user_agent: optional string or null`

      - `FederatedActor object`

        An external identity asserted by a trusted provider — a cloud-provider
        gateway or a customer-registered federation issuer — acting without an
        Anthropic-provisioned account or service account.

        - `type: optional "federated_actor"`

          default: federated_actor

        - `provider: Aws or Azure or Gcp or Oidc`

          - `Aws object`

            Asserting party: the AWS account the organization is bound to.

            - `type: optional "aws"`

              default: aws

            - `account_id: string`

            - `signed_principal: string`

              The AWS-signed ARN of the IAM principal that requested the token.

          - `Azure object`

            Asserting party: the Azure subscription the organization is bound to.

            - `type: optional "azure"`

              default: azure

            - `subscription_id: string`

          - `Gcp object`

            Asserting party: the GCP project the organization is bound to.

            - `type: optional "gcp"`

              default: gcp

            - `project_number: string`

          - `Oidc object`

            Asserting party: a customer-registered OIDC federation issuer.

            - `type: optional "oidc"`

              default: oidc

            - `issuer: optional string or null`

              The federation issuer's URL. Null when the presented credential failed verification.

        - `ip_address: optional string or null`

        - `subject: optional string or null`

          The provider's verified identifier for the caller; its form depends on the provider.

        - `user_agent: optional string or null`

      - `AttestedDeviceActor object`

        An attested mobile device authenticated via Apple App Attest.

        - `type: optional "attested_device_actor"`

          default: attested_device_actor

        - `external_client_id: string`

        - `kid_hash: string`

        - `ip_address: optional string or null`

        - `user_agent: optional string or null`

    - `config_id: string`

      ID of the repository configuration

    - `repo_name: string`

      Repository name

    - `repo_owner: string`

      Repository owner (GitHub org/user)

    - `trigger_mode: string`

      When code review is triggered

    - `id: optional string`

      Unique identifier for the activity e.g. 'activity_abcd1234'

    - `created_at: optional string`

      When this activity occurred.

      format: date-time

    - `organization_id: optional string or null`

      Organization ID this activity is associated with

    - `organization_uuid: optional string or null`

      Organization UUID where the activity occurred. Null when the activity is not tied to an organization (for example, login and logout events or calls to the Compliance API).

  - `ClaudeCodeReviewRepositoryRemoved object`

    A repository was removed from org-level Claude Code Review configuration.

    - `type: optional "claude_code_review_repository_removed"`

      default: claude_code_review_repository_removed

    - `actor: APIActor or UserActor or UnauthenticatedUserActor or 9 more`

      - `APIActor object`

        - `type: optional "api_actor"`

          default: api_actor

        - `api_key_id: string`

        - `ip_address: string`

        - `user_agent: string`

      - `UserActor object`

        - `type: optional "user_actor"`

          default: user_actor

        - `email_address: string`

          format: email

        - `ip_address: string`

        - `user_agent: string`

        - `user_id: string`

      - `UnauthenticatedUserActor object`

        - `type: optional "unauthenticated_user_actor"`

          default: unauthenticated_user_actor

        - `ip_address: string`

        - `user_agent: string`

        - `unauthenticated_email_address: optional string or null`

          format: email

      - `AnthropicActor object`

        - `type: optional "anthropic_actor"`

          default: anthropic_actor

        - `email_address: optional string or null`

          format: email

      - `SystemActor object`

        Automated background processing performed by Anthropic systems, acting
        without a user or customer credential.

        - `type: optional "system_actor"`

          default: system_actor

        - `service: optional string or null`

          Name of the automated process that performed the action, when known.

      - `AgentActor object`

        An agent acting under its own identity rather than a user's.

        - `type: optional "agent_actor"`

          default: agent_actor

        - `agent_id: string`

          The agent's ID, such as "cagt_01HX...".

      - `AdminAPIKeyActor object`

        - `type: optional "admin_api_key_actor"`

          default: admin_api_key_actor

        - `admin_api_key_id: string`

        - `ip_address: string`

        - `user_agent: string`

      - `ServiceAccountActor object`

        - `type: optional "service_account_actor"`

          default: service_account_actor

        - `ip_address: string`

        - `service_account_id: string`

        - `user_agent: string`

      - `ScimDirectorySyncActor object`

        - `type: optional "scim_directory_sync_actor"`

          default: scim_directory_sync_actor

        - `directory_id: string`

        - `workos_event_id: string`

        - `idp_connection_type: optional string or null`

      - `FederatedIdentityActor object`

        A federated external workload authenticated via a verified OIDC token.

        Carries the verified issuer, subject, and audience claims from the
        presented JWT.

        - `type: optional "federated_identity_actor"`

          default: federated_identity_actor

        - `issuer: string`

        - `subject: string`

        - `audience: optional array of string`

        - `ip_address: optional string or null`

        - `user_agent: optional string or null`

      - `FederatedActor object`

        An external identity asserted by a trusted provider — a cloud-provider
        gateway or a customer-registered federation issuer — acting without an
        Anthropic-provisioned account or service account.

        - `type: optional "federated_actor"`

          default: federated_actor

        - `provider: Aws or Azure or Gcp or Oidc`

          - `Aws object`

            Asserting party: the AWS account the organization is bound to.

            - `type: optional "aws"`

              default: aws

            - `account_id: string`

            - `signed_principal: string`

              The AWS-signed ARN of the IAM principal that requested the token.

          - `Azure object`

            Asserting party: the Azure subscription the organization is bound to.

            - `type: optional "azure"`

              default: azure

            - `subscription_id: string`

          - `Gcp object`

            Asserting party: the GCP project the organization is bound to.

            - `type: optional "gcp"`

              default: gcp

            - `project_number: string`

          - `Oidc object`

            Asserting party: a customer-registered OIDC federation issuer.

            - `type: optional "oidc"`

              default: oidc

            - `issuer: optional string or null`

              The federation issuer's URL. Null when the presented credential failed verification.

        - `ip_address: optional string or null`

        - `subject: optional string or null`

          The provider's verified identifier for the caller; its form depends on the provider.

        - `user_agent: optional string or null`

      - `AttestedDeviceActor object`

        An attested mobile device authenticated via Apple App Attest.

        - `type: optional "attested_device_actor"`

          default: attested_device_actor

        - `external_client_id: string`

        - `kid_hash: string`

        - `ip_address: optional string or null`

        - `user_agent: optional string or null`

    - `config_id: string`

      ID of the deleted repository configuration

    - `repo_name: string`

      Repository name at deletion time

    - `repo_owner: string`

      Repository owner at deletion time

    - `id: optional string`

      Unique identifier for the activity e.g. 'activity_abcd1234'

    - `created_at: optional string`

      When this activity occurred.

      format: date-time

    - `organization_id: optional string or null`

      Organization ID this activity is associated with

    - `organization_uuid: optional string or null`

      Organization UUID where the activity occurred. Null when the activity is not tied to an organization (for example, login and logout events or calls to the Compliance API).

  - `ClaudeCodeReviewRepositoryUpdated object`

    A Claude Code Review repository configuration was updated.

    - `type: optional "claude_code_review_repository_updated"`

      default: claude_code_review_repository_updated

    - `actor: APIActor or UserActor or UnauthenticatedUserActor or 9 more`

      - `APIActor object`

        - `type: optional "api_actor"`

          default: api_actor

        - `api_key_id: string`

        - `ip_address: string`

        - `user_agent: string`

      - `UserActor object`

        - `type: optional "user_actor"`

          default: user_actor

        - `email_address: string`

          format: email

        - `ip_address: string`

        - `user_agent: string`

        - `user_id: string`

      - `UnauthenticatedUserActor object`

        - `type: optional "unauthenticated_user_actor"`

          default: unauthenticated_user_actor

        - `ip_address: string`

        - `user_agent: string`

        - `unauthenticated_email_address: optional string or null`

          format: email

      - `AnthropicActor object`

        - `type: optional "anthropic_actor"`

          default: anthropic_actor

        - `email_address: optional string or null`

          format: email

      - `SystemActor object`

        Automated background processing performed by Anthropic systems, acting
        without a user or customer credential.

        - `type: optional "system_actor"`

          default: system_actor

        - `service: optional string or null`

          Name of the automated process that performed the action, when known.

      - `AgentActor object`

        An agent acting under its own identity rather than a user's.

        - `type: optional "agent_actor"`

          default: agent_actor

        - `agent_id: string`

          The agent's ID, such as "cagt_01HX...".

      - `AdminAPIKeyActor object`

        - `type: optional "admin_api_key_actor"`

          default: admin_api_key_actor

        - `admin_api_key_id: string`

        - `ip_address: string`

        - `user_agent: string`

      - `ServiceAccountActor object`

        - `type: optional "service_account_actor"`

          default: service_account_actor

        - `ip_address: string`

        - `service_account_id: string`

        - `user_agent: string`

      - `ScimDirectorySyncActor object`

        - `type: optional "scim_directory_sync_actor"`

          default: scim_directory_sync_actor

        - `directory_id: string`

        - `workos_event_id: string`

        - `idp_connection_type: optional string or null`

      - `FederatedIdentityActor object`

        A federated external workload authenticated via a verified OIDC token.

        Carries the verified issuer, subject, and audience claims from the
        presented JWT.

        - `type: optional "federated_identity_actor"`

          default: federated_identity_actor

        - `issuer: string`

        - `subject: string`

        - `audience: optional array of string`

        - `ip_address: optional string or null`

        - `user_agent: optional string or null`

      - `FederatedActor object`

        An external identity asserted by a trusted provider — a cloud-provider
        gateway or a customer-registered federation issuer — acting without an
        Anthropic-provisioned account or service account.

        - `type: optional "federated_actor"`

          default: federated_actor

        - `provider: Aws or Azure or Gcp or Oidc`

          - `Aws object`

            Asserting party: the AWS account the organization is bound to.

            - `type: optional "aws"`

              default: aws

            - `account_id: string`

            - `signed_principal: string`

              The AWS-signed ARN of the IAM principal that requested the token.

          - `Azure object`

            Asserting party: the Azure subscription the organization is bound to.

            - `type: optional "azure"`

              default: azure

            - `subscription_id: string`

          - `Gcp object`

            Asserting party: the GCP project the organization is bound to.

            - `type: optional "gcp"`

              default: gcp

            - `project_number: string`

          - `Oidc object`

            Asserting party: a customer-registered OIDC federation issuer.

            - `type: optional "oidc"`

              default: oidc

            - `issuer: optional string or null`

              The federation issuer's URL. Null when the presented credential failed verification.

        - `ip_address: optional string or null`

        - `subject: optional string or null`

          The provider's verified identifier for the caller; its form depends on the provider.

        - `user_agent: optional string or null`

      - `AttestedDeviceActor object`

        An attested mobile device authenticated via Apple App Attest.

        - `type: optional "attested_device_actor"`

          default: attested_device_actor

        - `external_client_id: string`

        - `kid_hash: string`

        - `ip_address: optional string or null`

        - `user_agent: optional string or null`

    - `config_id: string`

      ID of the repository configuration

    - `repo_name: string`

      Repository name

    - `repo_owner: string`

      Repository owner

    - `id: optional string`

      Unique identifier for the activity e.g. 'activity_abcd1234'

    - `approvals_enabled: optional boolean or null`

      Whether Claude Approvals is turned on after the change, for this repository or, when repo_name is "*", for all repositories of the GitHub organization. True doesn't override an off saved at another level: the repository, its GitHub organization or the whole Claude organization. Absent when no value is saved, which isn't an off (a repository then follows its GitHub organization's value), or when it was off before and after the change.

    - `created_at: optional string`

      When this activity occurred.

      format: date-time

    - `monthly_limit_usd_cents: optional number or null`

      This repository's monthly Code Review spend limit after the change, in US cents. Absent when the repository doesn't have its own limit. In that case, the organization's default (repo_monthly_limit_usd_cents on claude_code_review_config_updated) applies if one is set.

    - `organization_id: optional string or null`

      Organization ID this activity is associated with

    - `organization_uuid: optional string or null`

      Organization UUID where the activity occurred. Null when the activity is not tied to an organization (for example, login and logout events or calls to the Compliance API).

    - `previous_approvals_enabled: optional boolean or null`

      Whether Claude Approvals was turned on before the change. Absent when no value was saved (a repository then followed its GitHub organization's value), or when it was off before and after the change.

    - `previous_monthly_limit_usd_cents: optional number or null`

      Monthly Code Review spend limit, in US cents, set for this repository before the change. Absent when none was set.

    - `previous_review_level: optional string or null`

      Review level set for this repository's code reviews before the change: "low" (Quick), "medium" (Standard) or "high" (Deep). Absent when no level was set.

    - `review_level: optional string or null`

      Review level now set for this repository's code reviews: "low" (Quick), "medium" (Standard) or "high" (Deep). Absent when no level is set; the repository then uses the organization-wide level (review_level on claude_code_review_config_updated), or Standard if none is set.

    - `status: optional string or null`

      Status of the repository configuration after the change: "active" or "disabled". Absent when the change did not set a status.

    - `trigger_mode: optional string or null`

      Updated trigger mode

  - `ClaudeCodeRunnerDeleted object`

    A self-hosted runner was forcibly removed from its pool. Sessions assigned to the runner were returned to the pool queue, unless a session had already been requeued repeatedly, in which case it was marked stuck instead of being requeued again.

    - `type: optional "claude_code_runner_deleted"`

      default: claude_code_runner_deleted

    - `actor: APIActor or UserActor or UnauthenticatedUserActor or 9 more`

      - `APIActor object`

        - `type: optional "api_actor"`

          default: api_actor

        - `api_key_id: string`

        - `ip_address: string`

        - `user_agent: string`

      - `UserActor object`

        - `type: optional "user_actor"`

          default: user_actor

        - `email_address: string`

          format: email

        - `ip_address: string`

        - `user_agent: string`

        - `user_id: string`

      - `UnauthenticatedUserActor object`

        - `type: optional "unauthenticated_user_actor"`

          default: unauthenticated_user_actor

        - `ip_address: string`

        - `user_agent: string`

        - `unauthenticated_email_address: optional string or null`

          format: email

      - `AnthropicActor object`

        - `type: optional "anthropic_actor"`

          default: anthropic_actor

        - `email_address: optional string or null`

          format: email

      - `SystemActor object`

        Automated background processing performed by Anthropic systems, acting
        without a user or customer credential.

        - `type: optional "system_actor"`

          default: system_actor

        - `service: optional string or null`

          Name of the automated process that performed the action, when known.

      - `AgentActor object`

        An agent acting under its own identity rather than a user's.

        - `type: optional "agent_actor"`

          default: agent_actor

        - `agent_id: string`

          The agent's ID, such as "cagt_01HX...".

      - `AdminAPIKeyActor object`

        - `type: optional "admin_api_key_actor"`

          default: admin_api_key_actor

        - `admin_api_key_id: string`

        - `ip_address: string`

        - `user_agent: string`

      - `ServiceAccountActor object`

        - `type: optional "service_account_actor"`

          default: service_account_actor

        - `ip_address: string`

        - `service_account_id: string`

        - `user_agent: string`

      - `ScimDirectorySyncActor object`

        - `type: optional "scim_directory_sync_actor"`

          default: scim_directory_sync_actor

        - `directory_id: string`

        - `workos_event_id: string`

        - `idp_connection_type: optional string or null`

      - `FederatedIdentityActor object`

        A federated external workload authenticated via a verified OIDC token.

        Carries the verified issuer, subject, and audience claims from the
        presented JWT.

        - `type: optional "federated_identity_actor"`

          default: federated_identity_actor

        - `issuer: string`

        - `subject: string`

        - `audience: optional array of string`

        - `ip_address: optional string or null`

        - `user_agent: optional string or null`

      - `FederatedActor object`

        An external identity asserted by a trusted provider — a cloud-provider
        gateway or a customer-registered federation issuer — acting without an
        Anthropic-provisioned account or service account.

        - `type: optional "federated_actor"`

          default: federated_actor

        - `provider: Aws or Azure or Gcp or Oidc`

          - `Aws object`

            Asserting party: the AWS account the organization is bound to.

            - `type: optional "aws"`

              default: aws

            - `account_id: string`

            - `signed_principal: string`

              The AWS-signed ARN of the IAM principal that requested the token.

          - `Azure object`

            Asserting party: the Azure subscription the organization is bound to.

            - `type: optional "azure"`

              default: azure

            - `subscription_id: string`

          - `Gcp object`

            Asserting party: the GCP project the organization is bound to.

            - `type: optional "gcp"`

              default: gcp

            - `project_number: string`

          - `Oidc object`

            Asserting party: a customer-registered OIDC federation issuer.

            - `type: optional "oidc"`

              default: oidc

            - `issuer: optional string or null`

              The federation issuer's URL. Null when the presented credential failed verification.

        - `ip_address: optional string or null`

        - `subject: optional string or null`

          The provider's verified identifier for the caller; its form depends on the provider.

        - `user_agent: optional string or null`

      - `AttestedDeviceActor object`

        An attested mobile device authenticated via Apple App Attest.

        - `type: optional "attested_device_actor"`

          default: attested_device_actor

        - `external_client_id: string`

        - `kid_hash: string`

        - `ip_address: optional string or null`

        - `user_agent: optional string or null`

    - `runner_id: string`

      The runner that was removed, e.g. "ccrunner_01HX...".

    - `id: optional string`

      Unique identifier for the activity e.g. 'activity_abcd1234'

    - `created_at: optional string`

      When this activity occurred.

      format: date-time

    - `organization_id: optional string or null`

      Organization ID this activity is associated with

    - `organization_uuid: optional string or null`

      Organization UUID where the activity occurred. Null when the activity is not tied to an organization (for example, login and logout events or calls to the Compliance API).

    - `runner_pool_id: optional string or null`

      The pool the runner was removed from, e.g. "ccpool_01HX...".

  - `ClaudeCodeRunnerPoolCreated object`

    A self-hosted runner pool for Claude Code was created.

    - `type: optional "claude_code_runner_pool_created"`

      default: claude_code_runner_pool_created

    - `actor: APIActor or UserActor or UnauthenticatedUserActor or 9 more`

      - `APIActor object`

        - `type: optional "api_actor"`

          default: api_actor

        - `api_key_id: string`

        - `ip_address: string`

        - `user_agent: string`

      - `UserActor object`

        - `type: optional "user_actor"`

          default: user_actor

        - `email_address: string`

          format: email

        - `ip_address: string`

        - `user_agent: string`

        - `user_id: string`

      - `UnauthenticatedUserActor object`

        - `type: optional "unauthenticated_user_actor"`

          default: unauthenticated_user_actor

        - `ip_address: string`

        - `user_agent: string`

        - `unauthenticated_email_address: optional string or null`

          format: email

      - `AnthropicActor object`

        - `type: optional "anthropic_actor"`

          default: anthropic_actor

        - `email_address: optional string or null`

          format: email

      - `SystemActor object`

        Automated background processing performed by Anthropic systems, acting
        without a user or customer credential.

        - `type: optional "system_actor"`

          default: system_actor

        - `service: optional string or null`

          Name of the automated process that performed the action, when known.

      - `AgentActor object`

        An agent acting under its own identity rather than a user's.

        - `type: optional "agent_actor"`

          default: agent_actor

        - `agent_id: string`

          The agent's ID, such as "cagt_01HX...".

      - `AdminAPIKeyActor object`

        - `type: optional "admin_api_key_actor"`

          default: admin_api_key_actor

        - `admin_api_key_id: string`

        - `ip_address: string`

        - `user_agent: string`

      - `ServiceAccountActor object`

        - `type: optional "service_account_actor"`

          default: service_account_actor

        - `ip_address: string`

        - `service_account_id: string`

        - `user_agent: string`

      - `ScimDirectorySyncActor object`

        - `type: optional "scim_directory_sync_actor"`

          default: scim_directory_sync_actor

        - `directory_id: string`

        - `workos_event_id: string`

        - `idp_connection_type: optional string or null`

      - `FederatedIdentityActor object`

        A federated external workload authenticated via a verified OIDC token.

        Carries the verified issuer, subject, and audience claims from the
        presented JWT.

        - `type: optional "federated_identity_actor"`

          default: federated_identity_actor

        - `issuer: string`

        - `subject: string`

        - `audience: optional array of string`

        - `ip_address: optional string or null`

        - `user_agent: optional string or null`

      - `FederatedActor object`

        An external identity asserted by a trusted provider — a cloud-provider
        gateway or a customer-registered federation issuer — acting without an
        Anthropic-provisioned account or service account.

        - `type: optional "federated_actor"`

          default: federated_actor

        - `provider: Aws or Azure or Gcp or Oidc`

          - `Aws object`

            Asserting party: the AWS account the organization is bound to.

            - `type: optional "aws"`

              default: aws

            - `account_id: string`

            - `signed_principal: string`

              The AWS-signed ARN of the IAM principal that requested the token.

          - `Azure object`

            Asserting party: the Azure subscription the organization is bound to.

            - `type: optional "azure"`

              default: azure

            - `subscription_id: string`

          - `Gcp object`

            Asserting party: the GCP project the organization is bound to.

            - `type: optional "gcp"`

              default: gcp

            - `project_number: string`

          - `Oidc object`

            Asserting party: a customer-registered OIDC federation issuer.

            - `type: optional "oidc"`

              default: oidc

            - `issuer: optional string or null`

              The federation issuer's URL. Null when the presented credential failed verification.

        - `ip_address: optional string or null`

        - `subject: optional string or null`

          The provider's verified identifier for the caller; its form depends on the provider.

        - `user_agent: optional string or null`

      - `AttestedDeviceActor object`

        An attested mobile device authenticated via Apple App Attest.

        - `type: optional "attested_device_actor"`

          default: attested_device_actor

        - `external_client_id: string`

        - `kid_hash: string`

        - `ip_address: optional string or null`

        - `user_agent: optional string or null`

    - `display_name: string`

      The display name the pool was created with.

    - `runner_pool_id: string`

      The runner pool that was created, e.g. "ccpool_01HX...".

    - `id: optional string`

      Unique identifier for the activity e.g. 'activity_abcd1234'

    - `created_at: optional string`

      When this activity occurred.

      format: date-time

    - `organization_id: optional string or null`

      Organization ID this activity is associated with

    - `organization_uuid: optional string or null`

      Organization UUID where the activity occurred. Null when the activity is not tied to an organization (for example, login and logout events or calls to the Compliance API).

  - `ClaudeCodeRunnerPoolDeleted object`

    A self-hosted runner pool was deleted.

    - `type: optional "claude_code_runner_pool_deleted"`

      default: claude_code_runner_pool_deleted

    - `actor: APIActor or UserActor or UnauthenticatedUserActor or 9 more`

      - `APIActor object`

        - `type: optional "api_actor"`

          default: api_actor

        - `api_key_id: string`

        - `ip_address: string`

        - `user_agent: string`

      - `UserActor object`

        - `type: optional "user_actor"`

          default: user_actor

        - `email_address: string`

          format: email

        - `ip_address: string`

        - `user_agent: string`

        - `user_id: string`

      - `UnauthenticatedUserActor object`

        - `type: optional "unauthenticated_user_actor"`

          default: unauthenticated_user_actor

        - `ip_address: string`

        - `user_agent: string`

        - `unauthenticated_email_address: optional string or null`

          format: email

      - `AnthropicActor object`

        - `type: optional "anthropic_actor"`

          default: anthropic_actor

        - `email_address: optional string or null`

          format: email

      - `SystemActor object`

        Automated background processing performed by Anthropic systems, acting
        without a user or customer credential.

        - `type: optional "system_actor"`

          default: system_actor

        - `service: optional string or null`

          Name of the automated process that performed the action, when known.

      - `AgentActor object`

        An agent acting under its own identity rather than a user's.

        - `type: optional "agent_actor"`

          default: agent_actor

        - `agent_id: string`

          The agent's ID, such as "cagt_01HX...".

      - `AdminAPIKeyActor object`

        - `type: optional "admin_api_key_actor"`

          default: admin_api_key_actor

        - `admin_api_key_id: string`

        - `ip_address: string`

        - `user_agent: string`

      - `ServiceAccountActor object`

        - `type: optional "service_account_actor"`

          default: service_account_actor

        - `ip_address: string`

        - `service_account_id: string`

        - `user_agent: string`

      - `ScimDirectorySyncActor object`

        - `type: optional "scim_directory_sync_actor"`

          default: scim_directory_sync_actor

        - `directory_id: string`

        - `workos_event_id: string`

        - `idp_connection_type: optional string or null`

      - `FederatedIdentityActor object`

        A federated external workload authenticated via a verified OIDC token.

        Carries the verified issuer, subject, and audience claims from the
        presented JWT.

        - `type: optional "federated_identity_actor"`

          default: federated_identity_actor

        - `issuer: string`

        - `subject: string`

        - `audience: optional array of string`

        - `ip_address: optional string or null`

        - `user_agent: optional string or null`

      - `FederatedActor object`

        An external identity asserted by a trusted provider — a cloud-provider
        gateway or a customer-registered federation issuer — acting without an
        Anthropic-provisioned account or service account.

        - `type: optional "federated_actor"`

          default: federated_actor

        - `provider: Aws or Azure or Gcp or Oidc`

          - `Aws object`

            Asserting party: the AWS account the organization is bound to.

            - `type: optional "aws"`

              default: aws

            - `account_id: string`

            - `signed_principal: string`

              The AWS-signed ARN of the IAM principal that requested the token.

          - `Azure object`

            Asserting party: the Azure subscription the organization is bound to.

            - `type: optional "azure"`

              default: azure

            - `subscription_id: string`

          - `Gcp object`

            Asserting party: the GCP project the organization is bound to.

            - `type: optional "gcp"`

              default: gcp

            - `project_number: string`

          - `Oidc object`

            Asserting party: a customer-registered OIDC federation issuer.

            - `type: optional "oidc"`

              default: oidc

            - `issuer: optional string or null`

              The federation issuer's URL. Null when the presented credential failed verification.

        - `ip_address: optional string or null`

        - `subject: optional string or null`

          The provider's verified identifier for the caller; its form depends on the provider.

        - `user_agent: optional string or null`

      - `AttestedDeviceActor object`

        An attested mobile device authenticated via Apple App Attest.

        - `type: optional "attested_device_actor"`

          default: attested_device_actor

        - `external_client_id: string`

        - `kid_hash: string`

        - `ip_address: optional string or null`

        - `user_agent: optional string or null`

    - `runner_pool_id: string`

      The runner pool that was deleted, e.g. "ccpool_01HX...".

    - `id: optional string`

      Unique identifier for the activity e.g. 'activity_abcd1234'

    - `created_at: optional string`

      When this activity occurred.

      format: date-time

    - `display_name: optional string or null`

      The pool's display name at deletion time.

    - `organization_id: optional string or null`

      Organization ID this activity is associated with

    - `organization_uuid: optional string or null`

      Organization UUID where the activity occurred. Null when the activity is not tied to an organization (for example, login and logout events or calls to the Compliance API).

  - `ClaudeCodeRunnerPoolProxyKeyMinted object`

    An administrator minted an agent proxy key for a self-hosted runner pool: a key a customer-run agent proxy trades for short-lived proxy tokens. It cannot register runners. The key itself is never recorded.

    - `type: optional "claude_code_runner_pool_proxy_key_minted"`

      default: claude_code_runner_pool_proxy_key_minted

    - `actor: APIActor or UserActor or UnauthenticatedUserActor or 9 more`

      - `APIActor object`

        - `type: optional "api_actor"`

          default: api_actor

        - `api_key_id: string`

        - `ip_address: string`

        - `user_agent: string`

      - `UserActor object`

        - `type: optional "user_actor"`

          default: user_actor

        - `email_address: string`

          format: email

        - `ip_address: string`

        - `user_agent: string`

        - `user_id: string`

      - `UnauthenticatedUserActor object`

        - `type: optional "unauthenticated_user_actor"`

          default: unauthenticated_user_actor

        - `ip_address: string`

        - `user_agent: string`

        - `unauthenticated_email_address: optional string or null`

          format: email

      - `AnthropicActor object`

        - `type: optional "anthropic_actor"`

          default: anthropic_actor

        - `email_address: optional string or null`

          format: email

      - `SystemActor object`

        Automated background processing performed by Anthropic systems, acting
        without a user or customer credential.

        - `type: optional "system_actor"`

          default: system_actor

        - `service: optional string or null`

          Name of the automated process that performed the action, when known.

      - `AgentActor object`

        An agent acting under its own identity rather than a user's.

        - `type: optional "agent_actor"`

          default: agent_actor

        - `agent_id: string`

          The agent's ID, such as "cagt_01HX...".

      - `AdminAPIKeyActor object`

        - `type: optional "admin_api_key_actor"`

          default: admin_api_key_actor

        - `admin_api_key_id: string`

        - `ip_address: string`

        - `user_agent: string`

      - `ServiceAccountActor object`

        - `type: optional "service_account_actor"`

          default: service_account_actor

        - `ip_address: string`

        - `service_account_id: string`

        - `user_agent: string`

      - `ScimDirectorySyncActor object`

        - `type: optional "scim_directory_sync_actor"`

          default: scim_directory_sync_actor

        - `directory_id: string`

        - `workos_event_id: string`

        - `idp_connection_type: optional string or null`

      - `FederatedIdentityActor object`

        A federated external workload authenticated via a verified OIDC token.

        Carries the verified issuer, subject, and audience claims from the
        presented JWT.

        - `type: optional "federated_identity_actor"`

          default: federated_identity_actor

        - `issuer: string`

        - `subject: string`

        - `audience: optional array of string`

        - `ip_address: optional string or null`

        - `user_agent: optional string or null`

      - `FederatedActor object`

        An external identity asserted by a trusted provider — a cloud-provider
        gateway or a customer-registered federation issuer — acting without an
        Anthropic-provisioned account or service account.

        - `type: optional "federated_actor"`

          default: federated_actor

        - `provider: Aws or Azure or Gcp or Oidc`

          - `Aws object`

            Asserting party: the AWS account the organization is bound to.

            - `type: optional "aws"`

              default: aws

            - `account_id: string`

            - `signed_principal: string`

              The AWS-signed ARN of the IAM principal that requested the token.

          - `Azure object`

            Asserting party: the Azure subscription the organization is bound to.

            - `type: optional "azure"`

              default: azure

            - `subscription_id: string`

          - `Gcp object`

            Asserting party: the GCP project the organization is bound to.

            - `type: optional "gcp"`

              default: gcp

            - `project_number: string`

          - `Oidc object`

            Asserting party: a customer-registered OIDC federation issuer.

            - `type: optional "oidc"`

              default: oidc

            - `issuer: optional string or null`

              The federation issuer's URL. Null when the presented credential failed verification.

        - `ip_address: optional string or null`

        - `subject: optional string or null`

          The provider's verified identifier for the caller; its form depends on the provider.

        - `user_agent: optional string or null`

      - `AttestedDeviceActor object`

        An attested mobile device authenticated via Apple App Attest.

        - `type: optional "attested_device_actor"`

          default: attested_device_actor

        - `external_client_id: string`

        - `kid_hash: string`

        - `ip_address: optional string or null`

        - `user_agent: optional string or null`

    - `jti: string`

      The minted key's unique identifier (its JWT `jti` claim), usable to revoke that key later.

    - `runner_pool_id: string`

      The runner pool the key was minted for, e.g. "ccpool_01HX...".

    - `id: optional string`

      Unique identifier for the activity e.g. 'activity_abcd1234'

    - `created_at: optional string`

      When this activity occurred.

      format: date-time

    - `expires_at: optional string or null`

      When the minted key expires.

      format: date-time

    - `organization_id: optional string or null`

      Organization ID this activity is associated with

    - `organization_uuid: optional string or null`

      Organization UUID where the activity occurred. Null when the activity is not tied to an organization (for example, login and logout events or calls to the Compliance API).

  - `ClaudeCodeRunnerPoolSecretMinted object`

    A registration key for a self-hosted runner pool was minted. Runners present this key to join the pool. The key itself is never recorded.

    - `type: optional "claude_code_runner_pool_secret_minted"`

      default: claude_code_runner_pool_secret_minted

    - `actor: APIActor or UserActor or UnauthenticatedUserActor or 9 more`

      - `APIActor object`

        - `type: optional "api_actor"`

          default: api_actor

        - `api_key_id: string`

        - `ip_address: string`

        - `user_agent: string`

      - `UserActor object`

        - `type: optional "user_actor"`

          default: user_actor

        - `email_address: string`

          format: email

        - `ip_address: string`

        - `user_agent: string`

        - `user_id: string`

      - `UnauthenticatedUserActor object`

        - `type: optional "unauthenticated_user_actor"`

          default: unauthenticated_user_actor

        - `ip_address: string`

        - `user_agent: string`

        - `unauthenticated_email_address: optional string or null`

          format: email

      - `AnthropicActor object`

        - `type: optional "anthropic_actor"`

          default: anthropic_actor

        - `email_address: optional string or null`

          format: email

      - `SystemActor object`

        Automated background processing performed by Anthropic systems, acting
        without a user or customer credential.

        - `type: optional "system_actor"`

          default: system_actor

        - `service: optional string or null`

          Name of the automated process that performed the action, when known.

      - `AgentActor object`

        An agent acting under its own identity rather than a user's.

        - `type: optional "agent_actor"`

          default: agent_actor

        - `agent_id: string`

          The agent's ID, such as "cagt_01HX...".

      - `AdminAPIKeyActor object`

        - `type: optional "admin_api_key_actor"`

          default: admin_api_key_actor

        - `admin_api_key_id: string`

        - `ip_address: string`

        - `user_agent: string`

      - `ServiceAccountActor object`

        - `type: optional "service_account_actor"`

          default: service_account_actor

        - `ip_address: string`

        - `service_account_id: string`

        - `user_agent: string`

      - `ScimDirectorySyncActor object`

        - `type: optional "scim_directory_sync_actor"`

          default: scim_directory_sync_actor

        - `directory_id: string`

        - `workos_event_id: string`

        - `idp_connection_type: optional string or null`

      - `FederatedIdentityActor object`

        A federated external workload authenticated via a verified OIDC token.

        Carries the verified issuer, subject, and audience claims from the
        presented JWT.

        - `type: optional "federated_identity_actor"`

          default: federated_identity_actor

        - `issuer: string`

        - `subject: string`

        - `audience: optional array of string`

        - `ip_address: optional string or null`

        - `user_agent: optional string or null`

      - `FederatedActor object`

        An external identity asserted by a trusted provider — a cloud-provider
        gateway or a customer-registered federation issuer — acting without an
        Anthropic-provisioned account or service account.

        - `type: optional "federated_actor"`

          default: federated_actor

        - `provider: Aws or Azure or Gcp or Oidc`

          - `Aws object`

            Asserting party: the AWS account the organization is bound to.

            - `type: optional "aws"`

              default: aws

            - `account_id: string`

            - `signed_principal: string`

              The AWS-signed ARN of the IAM principal that requested the token.

          - `Azure object`

            Asserting party: the Azure subscription the organization is bound to.

            - `type: optional "azure"`

              default: azure

            - `subscription_id: string`

          - `Gcp object`

            Asserting party: the GCP project the organization is bound to.

            - `type: optional "gcp"`

              default: gcp

            - `project_number: string`

          - `Oidc object`

            Asserting party: a customer-registered OIDC federation issuer.

            - `type: optional "oidc"`

              default: oidc

            - `issuer: optional string or null`

              The federation issuer's URL. Null when the presented credential failed verification.

        - `ip_address: optional string or null`

        - `subject: optional string or null`

          The provider's verified identifier for the caller; its form depends on the provider.

        - `user_agent: optional string or null`

      - `AttestedDeviceActor object`

        An attested mobile device authenticated via Apple App Attest.

        - `type: optional "attested_device_actor"`

          default: attested_device_actor

        - `external_client_id: string`

        - `kid_hash: string`

        - `ip_address: optional string or null`

        - `user_agent: optional string or null`

    - `jti: string`

      The minted key's unique identifier (its JWT `jti` claim), usable to revoke that key later.

    - `runner_pool_id: string`

      The runner pool the key was minted for, e.g. "ccpool_01HX...".

    - `id: optional string`

      Unique identifier for the activity e.g. 'activity_abcd1234'

    - `created_at: optional string`

      When this activity occurred.

      format: date-time

    - `expires_at: optional string or null`

      When the minted key expires.

      format: date-time

    - `label: optional string or null`

      The label the key was minted with. The key minted automatically when a pool is created carries the label "Initial key".

    - `organization_id: optional string or null`

      Organization ID this activity is associated with

    - `organization_uuid: optional string or null`

      Organization UUID where the activity occurred. Null when the activity is not tied to an organization (for example, login and logout events or calls to the Compliance API).

  - `ClaudeCodeRunnerPoolSessionQueueUpdated object`

    An admin changed a session's position in its self-hosted runner pool's queue: requeued it onto a different runner, dismissed it from the queue, or re-admitted it for another runner provisioning attempt.

    - `type: optional "claude_code_runner_pool_session_queue_updated"`

      default: claude_code_runner_pool_session_queue_updated

    - `action: "dismissed" or "provisioning_retried" or "requeued" or "unspecified"`

      What changed about the session's queue state.

      - `"dismissed"`

      - `"provisioning_retried"`

      - `"requeued"`

      - `"unspecified"`

    - `actor: APIActor or UserActor or UnauthenticatedUserActor or 9 more`

      - `APIActor object`

        - `type: optional "api_actor"`

          default: api_actor

        - `api_key_id: string`

        - `ip_address: string`

        - `user_agent: string`

      - `UserActor object`

        - `type: optional "user_actor"`

          default: user_actor

        - `email_address: string`

          format: email

        - `ip_address: string`

        - `user_agent: string`

        - `user_id: string`

      - `UnauthenticatedUserActor object`

        - `type: optional "unauthenticated_user_actor"`

          default: unauthenticated_user_actor

        - `ip_address: string`

        - `user_agent: string`

        - `unauthenticated_email_address: optional string or null`

          format: email

      - `AnthropicActor object`

        - `type: optional "anthropic_actor"`

          default: anthropic_actor

        - `email_address: optional string or null`

          format: email

      - `SystemActor object`

        Automated background processing performed by Anthropic systems, acting
        without a user or customer credential.

        - `type: optional "system_actor"`

          default: system_actor

        - `service: optional string or null`

          Name of the automated process that performed the action, when known.

      - `AgentActor object`

        An agent acting under its own identity rather than a user's.

        - `type: optional "agent_actor"`

          default: agent_actor

        - `agent_id: string`

          The agent's ID, such as "cagt_01HX...".

      - `AdminAPIKeyActor object`

        - `type: optional "admin_api_key_actor"`

          default: admin_api_key_actor

        - `admin_api_key_id: string`

        - `ip_address: string`

        - `user_agent: string`

      - `ServiceAccountActor object`

        - `type: optional "service_account_actor"`

          default: service_account_actor

        - `ip_address: string`

        - `service_account_id: string`

        - `user_agent: string`

      - `ScimDirectorySyncActor object`

        - `type: optional "scim_directory_sync_actor"`

          default: scim_directory_sync_actor

        - `directory_id: string`

        - `workos_event_id: string`

        - `idp_connection_type: optional string or null`

      - `FederatedIdentityActor object`

        A federated external workload authenticated via a verified OIDC token.

        Carries the verified issuer, subject, and audience claims from the
        presented JWT.

        - `type: optional "federated_identity_actor"`

          default: federated_identity_actor

        - `issuer: string`

        - `subject: string`

        - `audience: optional array of string`

        - `ip_address: optional string or null`

        - `user_agent: optional string or null`

      - `FederatedActor object`

        An external identity asserted by a trusted provider — a cloud-provider
        gateway or a customer-registered federation issuer — acting without an
        Anthropic-provisioned account or service account.

        - `type: optional "federated_actor"`

          default: federated_actor

        - `provider: Aws or Azure or Gcp or Oidc`

          - `Aws object`

            Asserting party: the AWS account the organization is bound to.

            - `type: optional "aws"`

              default: aws

            - `account_id: string`

            - `signed_principal: string`

              The AWS-signed ARN of the IAM principal that requested the token.

          - `Azure object`

            Asserting party: the Azure subscription the organization is bound to.

            - `type: optional "azure"`

              default: azure

            - `subscription_id: string`

          - `Gcp object`

            Asserting party: the GCP project the organization is bound to.

            - `type: optional "gcp"`

              default: gcp

            - `project_number: string`

          - `Oidc object`

            Asserting party: a customer-registered OIDC federation issuer.

            - `type: optional "oidc"`

              default: oidc

            - `issuer: optional string or null`

              The federation issuer's URL. Null when the presented credential failed verification.

        - `ip_address: optional string or null`

        - `subject: optional string or null`

          The provider's verified identifier for the caller; its form depends on the provider.

        - `user_agent: optional string or null`

      - `AttestedDeviceActor object`

        An attested mobile device authenticated via Apple App Attest.

        - `type: optional "attested_device_actor"`

          default: attested_device_actor

        - `external_client_id: string`

        - `kid_hash: string`

        - `ip_address: optional string or null`

        - `user_agent: optional string or null`

    - `session_id: string`

      The session whose queue state changed, e.g. "cse_01HX...".

    - `id: optional string`

      Unique identifier for the activity e.g. 'activity_abcd1234'

    - `created_at: optional string`

      When this activity occurred.

      format: date-time

    - `excluded_runner_id: optional string or null`

      The runner the session was moved off, when action is "requeued", e.g. "ccrunner_01HX...".

    - `organization_id: optional string or null`

      Organization ID this activity is associated with

    - `organization_uuid: optional string or null`

      Organization UUID where the activity occurred. Null when the activity is not tied to an organization (for example, login and logout events or calls to the Compliance API).

    - `runner_pool_id: optional string or null`

      The runner pool whose queue the session is in, when known, e.g. "ccpool_01HX...".

  - `ClaudeCodeRunnerPoolUpdated object`

    A self-hosted runner pool's settings were updated.

    - `type: optional "claude_code_runner_pool_updated"`

      default: claude_code_runner_pool_updated

    - `actor: APIActor or UserActor or UnauthenticatedUserActor or 9 more`

      - `APIActor object`

        - `type: optional "api_actor"`

          default: api_actor

        - `api_key_id: string`

        - `ip_address: string`

        - `user_agent: string`

      - `UserActor object`

        - `type: optional "user_actor"`

          default: user_actor

        - `email_address: string`

          format: email

        - `ip_address: string`

        - `user_agent: string`

        - `user_id: string`

      - `UnauthenticatedUserActor object`

        - `type: optional "unauthenticated_user_actor"`

          default: unauthenticated_user_actor

        - `ip_address: string`

        - `user_agent: string`

        - `unauthenticated_email_address: optional string or null`

          format: email

      - `AnthropicActor object`

        - `type: optional "anthropic_actor"`

          default: anthropic_actor

        - `email_address: optional string or null`

          format: email

      - `SystemActor object`

        Automated background processing performed by Anthropic systems, acting
        without a user or customer credential.

        - `type: optional "system_actor"`

          default: system_actor

        - `service: optional string or null`

          Name of the automated process that performed the action, when known.

      - `AgentActor object`

        An agent acting under its own identity rather than a user's.

        - `type: optional "agent_actor"`

          default: agent_actor

        - `agent_id: string`

          The agent's ID, such as "cagt_01HX...".

      - `AdminAPIKeyActor object`

        - `type: optional "admin_api_key_actor"`

          default: admin_api_key_actor

        - `admin_api_key_id: string`

        - `ip_address: string`

        - `user_agent: string`

      - `ServiceAccountActor object`

        - `type: optional "service_account_actor"`

          default: service_account_actor

        - `ip_address: string`

        - `service_account_id: string`

        - `user_agent: string`

      - `ScimDirectorySyncActor object`

        - `type: optional "scim_directory_sync_actor"`

          default: scim_directory_sync_actor

        - `directory_id: string`

        - `workos_event_id: string`

        - `idp_connection_type: optional string or null`

      - `FederatedIdentityActor object`

        A federated external workload authenticated via a verified OIDC token.

        Carries the verified issuer, subject, and audience claims from the
        presented JWT.

        - `type: optional "federated_identity_actor"`

          default: federated_identity_actor

        - `issuer: string`

        - `subject: string`

        - `audience: optional array of string`

        - `ip_address: optional string or null`

        - `user_agent: optional string or null`

      - `FederatedActor object`

        An external identity asserted by a trusted provider — a cloud-provider
        gateway or a customer-registered federation issuer — acting without an
        Anthropic-provisioned account or service account.

        - `type: optional "federated_actor"`

          default: federated_actor

        - `provider: Aws or Azure or Gcp or Oidc`

          - `Aws object`

            Asserting party: the AWS account the organization is bound to.

            - `type: optional "aws"`

              default: aws

            - `account_id: string`

            - `signed_principal: string`

              The AWS-signed ARN of the IAM principal that requested the token.

          - `Azure object`

            Asserting party: the Azure subscription the organization is bound to.

            - `type: optional "azure"`

              default: azure

            - `subscription_id: string`

          - `Gcp object`

            Asserting party: the GCP project the organization is bound to.

            - `type: optional "gcp"`

              default: gcp

            - `project_number: string`

          - `Oidc object`

            Asserting party: a customer-registered OIDC federation issuer.

            - `type: optional "oidc"`

              default: oidc

            - `issuer: optional string or null`

              The federation issuer's URL. Null when the presented credential failed verification.

        - `ip_address: optional string or null`

        - `subject: optional string or null`

          The provider's verified identifier for the caller; its form depends on the provider.

        - `user_agent: optional string or null`

      - `AttestedDeviceActor object`

        An attested mobile device authenticated via Apple App Attest.

        - `type: optional "attested_device_actor"`

          default: attested_device_actor

        - `external_client_id: string`

        - `kid_hash: string`

        - `ip_address: optional string or null`

        - `user_agent: optional string or null`

    - `display_name: string`

      The pool's display name after the update.

    - `runner_pool_id: string`

      The runner pool that was updated, e.g. "ccpool_01HX...".

    - `id: optional string`

      Unique identifier for the activity e.g. 'activity_abcd1234'

    - `created_at: optional string`

      When this activity occurred.

      format: date-time

    - `organization_id: optional string or null`

      Organization ID this activity is associated with

    - `organization_uuid: optional string or null`

      Organization UUID where the activity occurred. Null when the activity is not tied to an organization (for example, login and logout events or calls to the Compliance API).

    - `previous_display_name: optional string or null`

      The pool's display name before the update. Absent when the name was unchanged or the previous value was unavailable.

  - `ClaudeCodeSecurityCenterConfigUpdated object`

    Claude Code Security Center scanning was enabled/disabled for an org.

    - `type: optional "claude_code_security_center_config_updated"`

      default: claude_code_security_center_config_updated

    - `actor: APIActor or UserActor or UnauthenticatedUserActor or 9 more`

      - `APIActor object`

        - `type: optional "api_actor"`

          default: api_actor

        - `api_key_id: string`

        - `ip_address: string`

        - `user_agent: string`

      - `UserActor object`

        - `type: optional "user_actor"`

          default: user_actor

        - `email_address: string`

          format: email

        - `ip_address: string`

        - `user_agent: string`

        - `user_id: string`

      - `UnauthenticatedUserActor object`

        - `type: optional "unauthenticated_user_actor"`

          default: unauthenticated_user_actor

        - `ip_address: string`

        - `user_agent: string`

        - `unauthenticated_email_address: optional string or null`

          format: email

      - `AnthropicActor object`

        - `type: optional "anthropic_actor"`

          default: anthropic_actor

        - `email_address: optional string or null`

          format: email

      - `SystemActor object`

        Automated background processing performed by Anthropic systems, acting
        without a user or customer credential.

        - `type: optional "system_actor"`

          default: system_actor

        - `service: optional string or null`

          Name of the automated process that performed the action, when known.

      - `AgentActor object`

        An agent acting under its own identity rather than a user's.

        - `type: optional "agent_actor"`

          default: agent_actor

        - `agent_id: string`

          The agent's ID, such as "cagt_01HX...".

      - `AdminAPIKeyActor object`

        - `type: optional "admin_api_key_actor"`

          default: admin_api_key_actor

        - `admin_api_key_id: string`

        - `ip_address: string`

        - `user_agent: string`

      - `ServiceAccountActor object`

        - `type: optional "service_account_actor"`

          default: service_account_actor

        - `ip_address: string`

        - `service_account_id: string`

        - `user_agent: string`

      - `ScimDirectorySyncActor object`

        - `type: optional "scim_directory_sync_actor"`

          default: scim_directory_sync_actor

        - `directory_id: string`

        - `workos_event_id: string`

        - `idp_connection_type: optional string or null`

      - `FederatedIdentityActor object`

        A federated external workload authenticated via a verified OIDC token.

        Carries the verified issuer, subject, and audience claims from the
        presented JWT.

        - `type: optional "federated_identity_actor"`

          default: federated_identity_actor

        - `issuer: string`

        - `subject: string`

        - `audience: optional array of string`

        - `ip_address: optional string or null`

        - `user_agent: optional string or null`

      - `FederatedActor object`

        An external identity asserted by a trusted provider — a cloud-provider
        gateway or a customer-registered federation issuer — acting without an
        Anthropic-provisioned account or service account.

        - `type: optional "federated_actor"`

          default: federated_actor

        - `provider: Aws or Azure or Gcp or Oidc`

          - `Aws object`

            Asserting party: the AWS account the organization is bound to.

            - `type: optional "aws"`

              default: aws

            - `account_id: string`

            - `signed_principal: string`

              The AWS-signed ARN of the IAM principal that requested the token.

          - `Azure object`

            Asserting party: the Azure subscription the organization is bound to.

            - `type: optional "azure"`

              default: azure

            - `subscription_id: string`

          - `Gcp object`

            Asserting party: the GCP project the organization is bound to.

            - `type: optional "gcp"`

              default: gcp

            - `project_number: string`

          - `Oidc object`

            Asserting party: a customer-registered OIDC federation issuer.

            - `type: optional "oidc"`

              default: oidc

            - `issuer: optional string or null`

              The federation issuer's URL. Null when the presented credential failed verification.

        - `ip_address: optional string or null`

        - `subject: optional string or null`

          The provider's verified identifier for the caller; its form depends on the provider.

        - `user_agent: optional string or null`

      - `AttestedDeviceActor object`

        An attested mobile device authenticated via Apple App Attest.

        - `type: optional "attested_device_actor"`

          default: attested_device_actor

        - `external_client_id: string`

        - `kid_hash: string`

        - `ip_address: optional string or null`

        - `user_agent: optional string or null`

    - `enabled: boolean`

      Whether Security Center is now enabled

    - `id: optional string`

      Unique identifier for the activity e.g. 'activity_abcd1234'

    - `created_at: optional string`

      When this activity occurred.

      format: date-time

    - `environment_id: optional string or null`

      Environment used for security scanning

    - `organization_id: optional string or null`

      Organization ID this activity is associated with

    - `organization_uuid: optional string or null`

      Organization UUID where the activity occurred. Null when the activity is not tied to an organization (for example, login and logout events or calls to the Compliance API).

  - `ClaudeCodeSecurityScanCancelled object`

    In-flight Claude Code Security scans were cancelled for a project.

    - `type: optional "claude_code_security_scan_cancelled"`

      default: claude_code_security_scan_cancelled

    - `actor: APIActor or UserActor or UnauthenticatedUserActor or 9 more`

      - `APIActor object`

        - `type: optional "api_actor"`

          default: api_actor

        - `api_key_id: string`

        - `ip_address: string`

        - `user_agent: string`

      - `UserActor object`

        - `type: optional "user_actor"`

          default: user_actor

        - `email_address: string`

          format: email

        - `ip_address: string`

        - `user_agent: string`

        - `user_id: string`

      - `UnauthenticatedUserActor object`

        - `type: optional "unauthenticated_user_actor"`

          default: unauthenticated_user_actor

        - `ip_address: string`

        - `user_agent: string`

        - `unauthenticated_email_address: optional string or null`

          format: email

      - `AnthropicActor object`

        - `type: optional "anthropic_actor"`

          default: anthropic_actor

        - `email_address: optional string or null`

          format: email

      - `SystemActor object`

        Automated background processing performed by Anthropic systems, acting
        without a user or customer credential.

        - `type: optional "system_actor"`

          default: system_actor

        - `service: optional string or null`

          Name of the automated process that performed the action, when known.

      - `AgentActor object`

        An agent acting under its own identity rather than a user's.

        - `type: optional "agent_actor"`

          default: agent_actor

        - `agent_id: string`

          The agent's ID, such as "cagt_01HX...".

      - `AdminAPIKeyActor object`

        - `type: optional "admin_api_key_actor"`

          default: admin_api_key_actor

        - `admin_api_key_id: string`

        - `ip_address: string`

        - `user_agent: string`

      - `ServiceAccountActor object`

        - `type: optional "service_account_actor"`

          default: service_account_actor

        - `ip_address: string`

        - `service_account_id: string`

        - `user_agent: string`

      - `ScimDirectorySyncActor object`

        - `type: optional "scim_directory_sync_actor"`

          default: scim_directory_sync_actor

        - `directory_id: string`

        - `workos_event_id: string`

        - `idp_connection_type: optional string or null`

      - `FederatedIdentityActor object`

        A federated external workload authenticated via a verified OIDC token.

        Carries the verified issuer, subject, and audience claims from the
        presented JWT.

        - `type: optional "federated_identity_actor"`

          default: federated_identity_actor

        - `issuer: string`

        - `subject: string`

        - `audience: optional array of string`

        - `ip_address: optional string or null`

        - `user_agent: optional string or null`

      - `FederatedActor object`

        An external identity asserted by a trusted provider — a cloud-provider
        gateway or a customer-registered federation issuer — acting without an
        Anthropic-provisioned account or service account.

        - `type: optional "federated_actor"`

          default: federated_actor

        - `provider: Aws or Azure or Gcp or Oidc`

          - `Aws object`

            Asserting party: the AWS account the organization is bound to.

            - `type: optional "aws"`

              default: aws

            - `account_id: string`

            - `signed_principal: string`

              The AWS-signed ARN of the IAM principal that requested the token.

          - `Azure object`

            Asserting party: the Azure subscription the organization is bound to.

            - `type: optional "azure"`

              default: azure

            - `subscription_id: string`

          - `Gcp object`

            Asserting party: the GCP project the organization is bound to.

            - `type: optional "gcp"`

              default: gcp

            - `project_number: string`

          - `Oidc object`

            Asserting party: a customer-registered OIDC federation issuer.

            - `type: optional "oidc"`

              default: oidc

            - `issuer: optional string or null`

              The federation issuer's URL. Null when the presented credential failed verification.

        - `ip_address: optional string or null`

        - `subject: optional string or null`

          The provider's verified identifier for the caller; its form depends on the provider.

        - `user_agent: optional string or null`

      - `AttestedDeviceActor object`

        An attested mobile device authenticated via Apple App Attest.

        - `type: optional "attested_device_actor"`

          default: attested_device_actor

        - `external_client_id: string`

        - `kid_hash: string`

        - `ip_address: optional string or null`

        - `user_agent: optional string or null`

    - `scan_project_id: string`

      Tagged ID of the scan project

    - `scans_cancelled: number`

    - `id: optional string`

      Unique identifier for the activity e.g. 'activity_abcd1234'

    - `created_at: optional string`

      When this activity occurred.

      format: date-time

    - `organization_id: optional string or null`

      Organization ID this activity is associated with

    - `organization_uuid: optional string or null`

      Organization UUID where the activity occurred. Null when the activity is not tied to an organization (for example, login and logout events or calls to the Compliance API).

  - `ClaudeCodeSecurityScanCreated object`

    A Claude Code Security scan was started.

    - `type: optional "claude_code_security_scan_created"`

      default: claude_code_security_scan_created

    - `actor: APIActor or UserActor or UnauthenticatedUserActor or 9 more`

      - `APIActor object`

        - `type: optional "api_actor"`

          default: api_actor

        - `api_key_id: string`

        - `ip_address: string`

        - `user_agent: string`

      - `UserActor object`

        - `type: optional "user_actor"`

          default: user_actor

        - `email_address: string`

          format: email

        - `ip_address: string`

        - `user_agent: string`

        - `user_id: string`

      - `UnauthenticatedUserActor object`

        - `type: optional "unauthenticated_user_actor"`

          default: unauthenticated_user_actor

        - `ip_address: string`

        - `user_agent: string`

        - `unauthenticated_email_address: optional string or null`

          format: email

      - `AnthropicActor object`

        - `type: optional "anthropic_actor"`

          default: anthropic_actor

        - `email_address: optional string or null`

          format: email

      - `SystemActor object`

        Automated background processing performed by Anthropic systems, acting
        without a user or customer credential.

        - `type: optional "system_actor"`

          default: system_actor

        - `service: optional string or null`

          Name of the automated process that performed the action, when known.

      - `AgentActor object`

        An agent acting under its own identity rather than a user's.

        - `type: optional "agent_actor"`

          default: agent_actor

        - `agent_id: string`

          The agent's ID, such as "cagt_01HX...".

      - `AdminAPIKeyActor object`

        - `type: optional "admin_api_key_actor"`

          default: admin_api_key_actor

        - `admin_api_key_id: string`

        - `ip_address: string`

        - `user_agent: string`

      - `ServiceAccountActor object`

        - `type: optional "service_account_actor"`

          default: service_account_actor

        - `ip_address: string`

        - `service_account_id: string`

        - `user_agent: string`

      - `ScimDirectorySyncActor object`

        - `type: optional "scim_directory_sync_actor"`

          default: scim_directory_sync_actor

        - `directory_id: string`

        - `workos_event_id: string`

        - `idp_connection_type: optional string or null`

      - `FederatedIdentityActor object`

        A federated external workload authenticated via a verified OIDC token.

        Carries the verified issuer, subject, and audience claims from the
        presented JWT.

        - `type: optional "federated_identity_actor"`

          default: federated_identity_actor

        - `issuer: string`

        - `subject: string`

        - `audience: optional array of string`

        - `ip_address: optional string or null`

        - `user_agent: optional string or null`

      - `FederatedActor object`

        An external identity asserted by a trusted provider — a cloud-provider
        gateway or a customer-registered federation issuer — acting without an
        Anthropic-provisioned account or service account.

        - `type: optional "federated_actor"`

          default: federated_actor

        - `provider: Aws or Azure or Gcp or Oidc`

          - `Aws object`

            Asserting party: the AWS account the organization is bound to.

            - `type: optional "aws"`

              default: aws

            - `account_id: string`

            - `signed_principal: string`

              The AWS-signed ARN of the IAM principal that requested the token.

          - `Azure object`

            Asserting party: the Azure subscription the organization is bound to.

            - `type: optional "azure"`

              default: azure

            - `subscription_id: string`

          - `Gcp object`

            Asserting party: the GCP project the organization is bound to.

            - `type: optional "gcp"`

              default: gcp

            - `project_number: string`

          - `Oidc object`

            Asserting party: a customer-registered OIDC federation issuer.

            - `type: optional "oidc"`

              default: oidc

            - `issuer: optional string or null`

              The federation issuer's URL. Null when the presented credential failed verification.

        - `ip_address: optional string or null`

        - `subject: optional string or null`

          The provider's verified identifier for the caller; its form depends on the provider.

        - `user_agent: optional string or null`

      - `AttestedDeviceActor object`

        An attested mobile device authenticated via Apple App Attest.

        - `type: optional "attested_device_actor"`

          default: attested_device_actor

        - `external_client_id: string`

        - `kid_hash: string`

        - `ip_address: optional string or null`

        - `user_agent: optional string or null`

    - `scan_id: string`

      Tagged ID of the created scan

    - `scan_project_id: string`

      Tagged ID of the scan project the scan belongs to

    - `id: optional string`

      Unique identifier for the activity e.g. 'activity_abcd1234'

    - `created_at: optional string`

      When this activity occurred.

      format: date-time

    - `organization_id: optional string or null`

      Organization ID this activity is associated with

    - `organization_uuid: optional string or null`

      Organization UUID where the activity occurred. Null when the activity is not tied to an organization (for example, login and logout events or calls to the Compliance API).

  - `ClaudeCodeSecurityScanProjectMemberUpdated object`

    A person's access to a Claude Code Security scan project was granted, changed, or revoked.

    - `type: optional "claude_code_security_scan_project_member_updated"`

      default: claude_code_security_scan_project_member_updated

    - `action: "member_added" or "member_removed" or "member_role_changed" or "unspecified"`

      Whether the member was granted access, had their role changed, or was revoked. A member who becomes the scan project's owner, as recorded by a claude_security_scan_project_ownership_transferred entry, is also recorded as "member_removed"; they keep access as the owner.

      - `"member_added"`

      - `"member_removed"`

      - `"member_role_changed"`

      - `"unspecified"`

    - `actor: APIActor or UserActor or UnauthenticatedUserActor or 9 more`

      - `APIActor object`

        - `type: optional "api_actor"`

          default: api_actor

        - `api_key_id: string`

        - `ip_address: string`

        - `user_agent: string`

      - `UserActor object`

        - `type: optional "user_actor"`

          default: user_actor

        - `email_address: string`

          format: email

        - `ip_address: string`

        - `user_agent: string`

        - `user_id: string`

      - `UnauthenticatedUserActor object`

        - `type: optional "unauthenticated_user_actor"`

          default: unauthenticated_user_actor

        - `ip_address: string`

        - `user_agent: string`

        - `unauthenticated_email_address: optional string or null`

          format: email

      - `AnthropicActor object`

        - `type: optional "anthropic_actor"`

          default: anthropic_actor

        - `email_address: optional string or null`

          format: email

      - `SystemActor object`

        Automated background processing performed by Anthropic systems, acting
        without a user or customer credential.

        - `type: optional "system_actor"`

          default: system_actor

        - `service: optional string or null`

          Name of the automated process that performed the action, when known.

      - `AgentActor object`

        An agent acting under its own identity rather than a user's.

        - `type: optional "agent_actor"`

          default: agent_actor

        - `agent_id: string`

          The agent's ID, such as "cagt_01HX...".

      - `AdminAPIKeyActor object`

        - `type: optional "admin_api_key_actor"`

          default: admin_api_key_actor

        - `admin_api_key_id: string`

        - `ip_address: string`

        - `user_agent: string`

      - `ServiceAccountActor object`

        - `type: optional "service_account_actor"`

          default: service_account_actor

        - `ip_address: string`

        - `service_account_id: string`

        - `user_agent: string`

      - `ScimDirectorySyncActor object`

        - `type: optional "scim_directory_sync_actor"`

          default: scim_directory_sync_actor

        - `directory_id: string`

        - `workos_event_id: string`

        - `idp_connection_type: optional string or null`

      - `FederatedIdentityActor object`

        A federated external workload authenticated via a verified OIDC token.

        Carries the verified issuer, subject, and audience claims from the
        presented JWT.

        - `type: optional "federated_identity_actor"`

          default: federated_identity_actor

        - `issuer: string`

        - `subject: string`

        - `audience: optional array of string`

        - `ip_address: optional string or null`

        - `user_agent: optional string or null`

      - `FederatedActor object`

        An external identity asserted by a trusted provider — a cloud-provider
        gateway or a customer-registered federation issuer — acting without an
        Anthropic-provisioned account or service account.

        - `type: optional "federated_actor"`

          default: federated_actor

        - `provider: Aws or Azure or Gcp or Oidc`

          - `Aws object`

            Asserting party: the AWS account the organization is bound to.

            - `type: optional "aws"`

              default: aws

            - `account_id: string`

            - `signed_principal: string`

              The AWS-signed ARN of the IAM principal that requested the token.

          - `Azure object`

            Asserting party: the Azure subscription the organization is bound to.

            - `type: optional "azure"`

              default: azure

            - `subscription_id: string`

          - `Gcp object`

            Asserting party: the GCP project the organization is bound to.

            - `type: optional "gcp"`

              default: gcp

            - `project_number: string`

          - `Oidc object`

            Asserting party: a customer-registered OIDC federation issuer.

            - `type: optional "oidc"`

              default: oidc

            - `issuer: optional string or null`

              The federation issuer's URL. Null when the presented credential failed verification.

        - `ip_address: optional string or null`

        - `subject: optional string or null`

          The provider's verified identifier for the caller; its form depends on the provider.

        - `user_agent: optional string or null`

      - `AttestedDeviceActor object`

        An attested mobile device authenticated via Apple App Attest.

        - `type: optional "attested_device_actor"`

          default: attested_device_actor

        - `external_client_id: string`

        - `kid_hash: string`

        - `ip_address: optional string or null`

        - `user_agent: optional string or null`

    - `member_id: string`

      Tagged ID of the member whose access changed

    - `scan_project_id: string`

      Tagged ID of the scan project

    - `id: optional string`

      Unique identifier for the activity e.g. 'activity_abcd1234'

    - `access_via: optional "member" or "organization_admin" or "organization_capability" or 3 more or null`

      How the actor was authorized to make this change: "owner" (the scan project's owner), "member" (an individually added member), "organization_share" (the project is shared with the actor's organization), "organization_admin" (an administrator of the organization's security scanning), or "organization_capability" (one of the organization's all-projects capabilities, such as "Manage all projects", which apply to every project in their workspace). Absent when no project relationship was involved (for example, an automated change); events recorded before this field was introduced omit it.

      - `"member"`

      - `"organization_admin"`

      - `"organization_capability"`

      - `"organization_share"`

      - `"owner"`

      - `"unspecified"`

    - `created_at: optional string`

      When this activity occurred.

      format: date-time

    - `organization_id: optional string or null`

      Organization ID this activity is associated with

    - `organization_uuid: optional string or null`

      Organization UUID where the activity occurred. Null when the activity is not tied to an organization (for example, login and logout events or calls to the Compliance API).

    - `role: optional string or null`

      Role granted to the member (full, view_triage, or view); omitted for revocations

  - `ClaudeCodeSecurityScanProjectUpdated object`

    A Claude Code Security scan project was archived, unarchived, created, or migrated to a new product experience, or a user paused the project's scheduled scanning, unpaused it, lifted a billing pause on it, or changed the project's settings.

    - `type: optional "claude_code_security_scan_project_updated"`

      default: claude_code_security_scan_project_updated

    - `action: "archived" or "billing_pause_lifted" or "created" or 7 more`

      The state change applied to the scan project.

      - `"archived"`

      - `"billing_pause_lifted"`

      - `"created"`

      - `"migrated"`

      - `"paused"`

      - `"resumed"`

      - `"settings_updated"`

      - `"unarchived"`

      - `"unpaused"`

      - `"unspecified"`

    - `actor: APIActor or UserActor or UnauthenticatedUserActor or 9 more`

      - `APIActor object`

        - `type: optional "api_actor"`

          default: api_actor

        - `api_key_id: string`

        - `ip_address: string`

        - `user_agent: string`

      - `UserActor object`

        - `type: optional "user_actor"`

          default: user_actor

        - `email_address: string`

          format: email

        - `ip_address: string`

        - `user_agent: string`

        - `user_id: string`

      - `UnauthenticatedUserActor object`

        - `type: optional "unauthenticated_user_actor"`

          default: unauthenticated_user_actor

        - `ip_address: string`

        - `user_agent: string`

        - `unauthenticated_email_address: optional string or null`

          format: email

      - `AnthropicActor object`

        - `type: optional "anthropic_actor"`

          default: anthropic_actor

        - `email_address: optional string or null`

          format: email

      - `SystemActor object`

        Automated background processing performed by Anthropic systems, acting
        without a user or customer credential.

        - `type: optional "system_actor"`

          default: system_actor

        - `service: optional string or null`

          Name of the automated process that performed the action, when known.

      - `AgentActor object`

        An agent acting under its own identity rather than a user's.

        - `type: optional "agent_actor"`

          default: agent_actor

        - `agent_id: string`

          The agent's ID, such as "cagt_01HX...".

      - `AdminAPIKeyActor object`

        - `type: optional "admin_api_key_actor"`

          default: admin_api_key_actor

        - `admin_api_key_id: string`

        - `ip_address: string`

        - `user_agent: string`

      - `ServiceAccountActor object`

        - `type: optional "service_account_actor"`

          default: service_account_actor

        - `ip_address: string`

        - `service_account_id: string`

        - `user_agent: string`

      - `ScimDirectorySyncActor object`

        - `type: optional "scim_directory_sync_actor"`

          default: scim_directory_sync_actor

        - `directory_id: string`

        - `workos_event_id: string`

        - `idp_connection_type: optional string or null`

      - `FederatedIdentityActor object`

        A federated external workload authenticated via a verified OIDC token.

        Carries the verified issuer, subject, and audience claims from the
        presented JWT.

        - `type: optional "federated_identity_actor"`

          default: federated_identity_actor

        - `issuer: string`

        - `subject: string`

        - `audience: optional array of string`

        - `ip_address: optional string or null`

        - `user_agent: optional string or null`

      - `FederatedActor object`

        An external identity asserted by a trusted provider — a cloud-provider
        gateway or a customer-registered federation issuer — acting without an
        Anthropic-provisioned account or service account.

        - `type: optional "federated_actor"`

          default: federated_actor

        - `provider: Aws or Azure or Gcp or Oidc`

          - `Aws object`

            Asserting party: the AWS account the organization is bound to.

            - `type: optional "aws"`

              default: aws

            - `account_id: string`

            - `signed_principal: string`

              The AWS-signed ARN of the IAM principal that requested the token.

          - `Azure object`

            Asserting party: the Azure subscription the organization is bound to.

            - `type: optional "azure"`

              default: azure

            - `subscription_id: string`

          - `Gcp object`

            Asserting party: the GCP project the organization is bound to.

            - `type: optional "gcp"`

              default: gcp

            - `project_number: string`

          - `Oidc object`

            Asserting party: a customer-registered OIDC federation issuer.

            - `type: optional "oidc"`

              default: oidc

            - `issuer: optional string or null`

              The federation issuer's URL. Null when the presented credential failed verification.

        - `ip_address: optional string or null`

        - `subject: optional string or null`

          The provider's verified identifier for the caller; its form depends on the provider.

        - `user_agent: optional string or null`

      - `AttestedDeviceActor object`

        An attested mobile device authenticated via Apple App Attest.

        - `type: optional "attested_device_actor"`

          default: attested_device_actor

        - `external_client_id: string`

        - `kid_hash: string`

        - `ip_address: optional string or null`

        - `user_agent: optional string or null`

    - `scan_project_id: string`

      Tagged ID of the scan project

    - `id: optional string`

      Unique identifier for the activity e.g. 'activity_abcd1234'

    - `access_via: optional "member" or "organization_admin" or "organization_capability" or 3 more or null`

      How the actor was authorized to make this change: "owner" (the scan project's owner), "member" (an individually added member), "organization_share" (the project is shared with the actor's organization), "organization_admin" (an administrator of the organization's security scanning), or "organization_capability" (one of the organization's all-projects capabilities, such as "Manage all projects", which apply to every project in their workspace). Absent when no project relationship was involved (the project's creation, or an automated change); events recorded before this field was introduced omit it.

      - `"member"`

      - `"organization_admin"`

      - `"organization_capability"`

      - `"organization_share"`

      - `"owner"`

      - `"unspecified"`

    - `created_at: optional string`

      When this activity occurred.

      format: date-time

    - `organization_id: optional string or null`

      Organization ID this activity is associated with

    - `organization_uuid: optional string or null`

      Organization UUID where the activity occurred. Null when the activity is not tied to an organization (for example, login and logout events or calls to the Compliance API).

    - `updated_fields: optional array of string`

      The settings that changed, e.g. "scan_effort". Empty unless the action is "settings_updated".

  - `ClaudeCodeSecurityScanProjectVisibilityUpdated object`

    A Claude Code Security scan project was shared with the organization or made private.

    - `type: optional "claude_code_security_scan_project_visibility_updated"`

      default: claude_code_security_scan_project_visibility_updated

    - `action: "shared" or "unshared" or "unspecified"`

      Whether the project was shared with the organization or made private

      - `"shared"`

      - `"unshared"`

      - `"unspecified"`

    - `actor: APIActor or UserActor or UnauthenticatedUserActor or 9 more`

      - `APIActor object`

        - `type: optional "api_actor"`

          default: api_actor

        - `api_key_id: string`

        - `ip_address: string`

        - `user_agent: string`

      - `UserActor object`

        - `type: optional "user_actor"`

          default: user_actor

        - `email_address: string`

          format: email

        - `ip_address: string`

        - `user_agent: string`

        - `user_id: string`

      - `UnauthenticatedUserActor object`

        - `type: optional "unauthenticated_user_actor"`

          default: unauthenticated_user_actor

        - `ip_address: string`

        - `user_agent: string`

        - `unauthenticated_email_address: optional string or null`

          format: email

      - `AnthropicActor object`

        - `type: optional "anthropic_actor"`

          default: anthropic_actor

        - `email_address: optional string or null`

          format: email

      - `SystemActor object`

        Automated background processing performed by Anthropic systems, acting
        without a user or customer credential.

        - `type: optional "system_actor"`

          default: system_actor

        - `service: optional string or null`

          Name of the automated process that performed the action, when known.

      - `AgentActor object`

        An agent acting under its own identity rather than a user's.

        - `type: optional "agent_actor"`

          default: agent_actor

        - `agent_id: string`

          The agent's ID, such as "cagt_01HX...".

      - `AdminAPIKeyActor object`

        - `type: optional "admin_api_key_actor"`

          default: admin_api_key_actor

        - `admin_api_key_id: string`

        - `ip_address: string`

        - `user_agent: string`

      - `ServiceAccountActor object`

        - `type: optional "service_account_actor"`

          default: service_account_actor

        - `ip_address: string`

        - `service_account_id: string`

        - `user_agent: string`

      - `ScimDirectorySyncActor object`

        - `type: optional "scim_directory_sync_actor"`

          default: scim_directory_sync_actor

        - `directory_id: string`

        - `workos_event_id: string`

        - `idp_connection_type: optional string or null`

      - `FederatedIdentityActor object`

        A federated external workload authenticated via a verified OIDC token.

        Carries the verified issuer, subject, and audience claims from the
        presented JWT.

        - `type: optional "federated_identity_actor"`

          default: federated_identity_actor

        - `issuer: string`

        - `subject: string`

        - `audience: optional array of string`

        - `ip_address: optional string or null`

        - `user_agent: optional string or null`

      - `FederatedActor object`

        An external identity asserted by a trusted provider — a cloud-provider
        gateway or a customer-registered federation issuer — acting without an
        Anthropic-provisioned account or service account.

        - `type: optional "federated_actor"`

          default: federated_actor

        - `provider: Aws or Azure or Gcp or Oidc`

          - `Aws object`

            Asserting party: the AWS account the organization is bound to.

            - `type: optional "aws"`

              default: aws

            - `account_id: string`

            - `signed_principal: string`

              The AWS-signed ARN of the IAM principal that requested the token.

          - `Azure object`

            Asserting party: the Azure subscription the organization is bound to.

            - `type: optional "azure"`

              default: azure

            - `subscription_id: string`

          - `Gcp object`

            Asserting party: the GCP project the organization is bound to.

            - `type: optional "gcp"`

              default: gcp

            - `project_number: string`

          - `Oidc object`

            Asserting party: a customer-registered OIDC federation issuer.

            - `type: optional "oidc"`

              default: oidc

            - `issuer: optional string or null`

              The federation issuer's URL. Null when the presented credential failed verification.

        - `ip_address: optional string or null`

        - `subject: optional string or null`

          The provider's verified identifier for the caller; its form depends on the provider.

        - `user_agent: optional string or null`

      - `AttestedDeviceActor object`

        An attested mobile device authenticated via Apple App Attest.

        - `type: optional "attested_device_actor"`

          default: attested_device_actor

        - `external_client_id: string`

        - `kid_hash: string`

        - `ip_address: optional string or null`

        - `user_agent: optional string or null`

    - `scan_project_id: string`

      Tagged ID of the scan project

    - `id: optional string`

      Unique identifier for the activity e.g. 'activity_abcd1234'

    - `access_level: optional string or null`

      Access level granted to organization members (read_only or full); only set when shared

    - `access_via: optional "member" or "organization_admin" or "organization_capability" or 3 more or null`

      How the actor was authorized to make this change: "owner" (the scan project's owner), "member" (an individually added member), "organization_share" (the project is shared with the actor's organization), "organization_admin" (an administrator of the organization's security scanning), or "organization_capability" (one of the organization's all-projects capabilities, such as "Manage all projects", which apply to every project in their workspace). Absent when no project relationship was involved (for example, an automated change); events recorded before this field was introduced omit it.

      - `"member"`

      - `"organization_admin"`

      - `"organization_capability"`

      - `"organization_share"`

      - `"owner"`

      - `"unspecified"`

    - `created_at: optional string`

      When this activity occurred.

      format: date-time

    - `organization_id: optional string or null`

      Organization ID this activity is associated with

    - `organization_uuid: optional string or null`

      Organization UUID where the activity occurred. Null when the activity is not tied to an organization (for example, login and logout events or calls to the Compliance API).

  - `ClaudeCodeSecurityScanRunUpdated object`

    A single Claude Code Security scan run was archived, unarchived, or resumed after a billing pause.

    - `type: optional "claude_code_security_scan_run_updated"`

      default: claude_code_security_scan_run_updated

    - `action: "archived" or "created" or "migrated" or 3 more`

      The state change applied to the scan run

      - `"archived"`

      - `"created"`

      - `"migrated"`

      - `"resumed"`

      - `"unarchived"`

      - `"unspecified"`

    - `actor: APIActor or UserActor or UnauthenticatedUserActor or 9 more`

      - `APIActor object`

        - `type: optional "api_actor"`

          default: api_actor

        - `api_key_id: string`

        - `ip_address: string`

        - `user_agent: string`

      - `UserActor object`

        - `type: optional "user_actor"`

          default: user_actor

        - `email_address: string`

          format: email

        - `ip_address: string`

        - `user_agent: string`

        - `user_id: string`

      - `UnauthenticatedUserActor object`

        - `type: optional "unauthenticated_user_actor"`

          default: unauthenticated_user_actor

        - `ip_address: string`

        - `user_agent: string`

        - `unauthenticated_email_address: optional string or null`

          format: email

      - `AnthropicActor object`

        - `type: optional "anthropic_actor"`

          default: anthropic_actor

        - `email_address: optional string or null`

          format: email

      - `SystemActor object`

        Automated background processing performed by Anthropic systems, acting
        without a user or customer credential.

        - `type: optional "system_actor"`

          default: system_actor

        - `service: optional string or null`

          Name of the automated process that performed the action, when known.

      - `AgentActor object`

        An agent acting under its own identity rather than a user's.

        - `type: optional "agent_actor"`

          default: agent_actor

        - `agent_id: string`

          The agent's ID, such as "cagt_01HX...".

      - `AdminAPIKeyActor object`

        - `type: optional "admin_api_key_actor"`

          default: admin_api_key_actor

        - `admin_api_key_id: string`

        - `ip_address: string`

        - `user_agent: string`

      - `ServiceAccountActor object`

        - `type: optional "service_account_actor"`

          default: service_account_actor

        - `ip_address: string`

        - `service_account_id: string`

        - `user_agent: string`

      - `ScimDirectorySyncActor object`

        - `type: optional "scim_directory_sync_actor"`

          default: scim_directory_sync_actor

        - `directory_id: string`

        - `workos_event_id: string`

        - `idp_connection_type: optional string or null`

      - `FederatedIdentityActor object`

        A federated external workload authenticated via a verified OIDC token.

        Carries the verified issuer, subject, and audience claims from the
        presented JWT.

        - `type: optional "federated_identity_actor"`

          default: federated_identity_actor

        - `issuer: string`

        - `subject: string`

        - `audience: optional array of string`

        - `ip_address: optional string or null`

        - `user_agent: optional string or null`

      - `FederatedActor object`

        An external identity asserted by a trusted provider — a cloud-provider
        gateway or a customer-registered federation issuer — acting without an
        Anthropic-provisioned account or service account.

        - `type: optional "federated_actor"`

          default: federated_actor

        - `provider: Aws or Azure or Gcp or Oidc`

          - `Aws object`

            Asserting party: the AWS account the organization is bound to.

            - `type: optional "aws"`

              default: aws

            - `account_id: string`

            - `signed_principal: string`

              The AWS-signed ARN of the IAM principal that requested the token.

          - `Azure object`

            Asserting party: the Azure subscription the organization is bound to.

            - `type: optional "azure"`

              default: azure

            - `subscription_id: string`

          - `Gcp object`

            Asserting party: the GCP project the organization is bound to.

            - `type: optional "gcp"`

              default: gcp

            - `project_number: string`

          - `Oidc object`

            Asserting party: a customer-registered OIDC federation issuer.

            - `type: optional "oidc"`

              default: oidc

            - `issuer: optional string or null`

              The federation issuer's URL. Null when the presented credential failed verification.

        - `ip_address: optional string or null`

        - `subject: optional string or null`

          The provider's verified identifier for the caller; its form depends on the provider.

        - `user_agent: optional string or null`

      - `AttestedDeviceActor object`

        An attested mobile device authenticated via Apple App Attest.

        - `type: optional "attested_device_actor"`

          default: attested_device_actor

        - `external_client_id: string`

        - `kid_hash: string`

        - `ip_address: optional string or null`

        - `user_agent: optional string or null`

    - `scan_id: string`

      Tagged ID of the scan the request named — for archive/unarchive any scan in the run, not necessarily its canonical (run_index=0) scan; for resume, the paused scan

    - `id: optional string`

      Unique identifier for the activity e.g. 'activity_abcd1234'

    - `created_at: optional string`

      When this activity occurred.

      format: date-time

    - `organization_id: optional string or null`

      Organization ID this activity is associated with

    - `organization_uuid: optional string or null`

      Organization UUID where the activity occurred. Null when the activity is not tied to an organization (for example, login and logout events or calls to the Compliance API).

  - `ClaudeCodeSecurityScanScheduleDeleted object`

    A recurring scan schedule was deleted for a Claude Code Security project.

    - `type: optional "claude_code_security_scan_schedule_deleted"`

      default: claude_code_security_scan_schedule_deleted

    - `actor: APIActor or UserActor or UnauthenticatedUserActor or 9 more`

      - `APIActor object`

        - `type: optional "api_actor"`

          default: api_actor

        - `api_key_id: string`

        - `ip_address: string`

        - `user_agent: string`

      - `UserActor object`

        - `type: optional "user_actor"`

          default: user_actor

        - `email_address: string`

          format: email

        - `ip_address: string`

        - `user_agent: string`

        - `user_id: string`

      - `UnauthenticatedUserActor object`

        - `type: optional "unauthenticated_user_actor"`

          default: unauthenticated_user_actor

        - `ip_address: string`

        - `user_agent: string`

        - `unauthenticated_email_address: optional string or null`

          format: email

      - `AnthropicActor object`

        - `type: optional "anthropic_actor"`

          default: anthropic_actor

        - `email_address: optional string or null`

          format: email

      - `SystemActor object`

        Automated background processing performed by Anthropic systems, acting
        without a user or customer credential.

        - `type: optional "system_actor"`

          default: system_actor

        - `service: optional string or null`

          Name of the automated process that performed the action, when known.

      - `AgentActor object`

        An agent acting under its own identity rather than a user's.

        - `type: optional "agent_actor"`

          default: agent_actor

        - `agent_id: string`

          The agent's ID, such as "cagt_01HX...".

      - `AdminAPIKeyActor object`

        - `type: optional "admin_api_key_actor"`

          default: admin_api_key_actor

        - `admin_api_key_id: string`

        - `ip_address: string`

        - `user_agent: string`

      - `ServiceAccountActor object`

        - `type: optional "service_account_actor"`

          default: service_account_actor

        - `ip_address: string`

        - `service_account_id: string`

        - `user_agent: string`

      - `ScimDirectorySyncActor object`

        - `type: optional "scim_directory_sync_actor"`

          default: scim_directory_sync_actor

        - `directory_id: string`

        - `workos_event_id: string`

        - `idp_connection_type: optional string or null`

      - `FederatedIdentityActor object`

        A federated external workload authenticated via a verified OIDC token.

        Carries the verified issuer, subject, and audience claims from the
        presented JWT.

        - `type: optional "federated_identity_actor"`

          default: federated_identity_actor

        - `issuer: string`

        - `subject: string`

        - `audience: optional array of string`

        - `ip_address: optional string or null`

        - `user_agent: optional string or null`

      - `FederatedActor object`

        An external identity asserted by a trusted provider — a cloud-provider
        gateway or a customer-registered federation issuer — acting without an
        Anthropic-provisioned account or service account.

        - `type: optional "federated_actor"`

          default: federated_actor

        - `provider: Aws or Azure or Gcp or Oidc`

          - `Aws object`

            Asserting party: the AWS account the organization is bound to.

            - `type: optional "aws"`

              default: aws

            - `account_id: string`

            - `signed_principal: string`

              The AWS-signed ARN of the IAM principal that requested the token.

          - `Azure object`

            Asserting party: the Azure subscription the organization is bound to.

            - `type: optional "azure"`

              default: azure

            - `subscription_id: string`

          - `Gcp object`

            Asserting party: the GCP project the organization is bound to.

            - `type: optional "gcp"`

              default: gcp

            - `project_number: string`

          - `Oidc object`

            Asserting party: a customer-registered OIDC federation issuer.

            - `type: optional "oidc"`

              default: oidc

            - `issuer: optional string or null`

              The federation issuer's URL. Null when the presented credential failed verification.

        - `ip_address: optional string or null`

        - `subject: optional string or null`

          The provider's verified identifier for the caller; its form depends on the provider.

        - `user_agent: optional string or null`

      - `AttestedDeviceActor object`

        An attested mobile device authenticated via Apple App Attest.

        - `type: optional "attested_device_actor"`

          default: attested_device_actor

        - `external_client_id: string`

        - `kid_hash: string`

        - `ip_address: optional string or null`

        - `user_agent: optional string or null`

    - `scan_project_id: string`

      Tagged ID of the scan project

    - `id: optional string`

      Unique identifier for the activity e.g. 'activity_abcd1234'

    - `created_at: optional string`

      When this activity occurred.

      format: date-time

    - `organization_id: optional string or null`

      Organization ID this activity is associated with

    - `organization_uuid: optional string or null`

      Organization UUID where the activity occurred. Null when the activity is not tied to an organization (for example, login and logout events or calls to the Compliance API).

  - `ClaudeCodeSecurityScanScheduleUpdated object`

    A recurring scan schedule was set or replaced for a Claude Code Security project.

    - `type: optional "claude_code_security_scan_schedule_updated"`

      default: claude_code_security_scan_schedule_updated

    - `actor: APIActor or UserActor or UnauthenticatedUserActor or 9 more`

      - `APIActor object`

        - `type: optional "api_actor"`

          default: api_actor

        - `api_key_id: string`

        - `ip_address: string`

        - `user_agent: string`

      - `UserActor object`

        - `type: optional "user_actor"`

          default: user_actor

        - `email_address: string`

          format: email

        - `ip_address: string`

        - `user_agent: string`

        - `user_id: string`

      - `UnauthenticatedUserActor object`

        - `type: optional "unauthenticated_user_actor"`

          default: unauthenticated_user_actor

        - `ip_address: string`

        - `user_agent: string`

        - `unauthenticated_email_address: optional string or null`

          format: email

      - `AnthropicActor object`

        - `type: optional "anthropic_actor"`

          default: anthropic_actor

        - `email_address: optional string or null`

          format: email

      - `SystemActor object`

        Automated background processing performed by Anthropic systems, acting
        without a user or customer credential.

        - `type: optional "system_actor"`

          default: system_actor

        - `service: optional string or null`

          Name of the automated process that performed the action, when known.

      - `AgentActor object`

        An agent acting under its own identity rather than a user's.

        - `type: optional "agent_actor"`

          default: agent_actor

        - `agent_id: string`

          The agent's ID, such as "cagt_01HX...".

      - `AdminAPIKeyActor object`

        - `type: optional "admin_api_key_actor"`

          default: admin_api_key_actor

        - `admin_api_key_id: string`

        - `ip_address: string`

        - `user_agent: string`

      - `ServiceAccountActor object`

        - `type: optional "service_account_actor"`

          default: service_account_actor

        - `ip_address: string`

        - `service_account_id: string`

        - `user_agent: string`

      - `ScimDirectorySyncActor object`

        - `type: optional "scim_directory_sync_actor"`

          default: scim_directory_sync_actor

        - `directory_id: string`

        - `workos_event_id: string`

        - `idp_connection_type: optional string or null`

      - `FederatedIdentityActor object`

        A federated external workload authenticated via a verified OIDC token.

        Carries the verified issuer, subject, and audience claims from the
        presented JWT.

        - `type: optional "federated_identity_actor"`

          default: federated_identity_actor

        - `issuer: string`

        - `subject: string`

        - `audience: optional array of string`

        - `ip_address: optional string or null`

        - `user_agent: optional string or null`

      - `FederatedActor object`

        An external identity asserted by a trusted provider — a cloud-provider
        gateway or a customer-registered federation issuer — acting without an
        Anthropic-provisioned account or service account.

        - `type: optional "federated_actor"`

          default: federated_actor

        - `provider: Aws or Azure or Gcp or Oidc`

          - `Aws object`

            Asserting party: the AWS account the organization is bound to.

            - `type: optional "aws"`

              default: aws

            - `account_id: string`

            - `signed_principal: string`

              The AWS-signed ARN of the IAM principal that requested the token.

          - `Azure object`

            Asserting party: the Azure subscription the organization is bound to.

            - `type: optional "azure"`

              default: azure

            - `subscription_id: string`

          - `Gcp object`

            Asserting party: the GCP project the organization is bound to.

            - `type: optional "gcp"`

              default: gcp

            - `project_number: string`

          - `Oidc object`

            Asserting party: a customer-registered OIDC federation issuer.

            - `type: optional "oidc"`

              default: oidc

            - `issuer: optional string or null`

              The federation issuer's URL. Null when the presented credential failed verification.

        - `ip_address: optional string or null`

        - `subject: optional string or null`

          The provider's verified identifier for the caller; its form depends on the provider.

        - `user_agent: optional string or null`

      - `AttestedDeviceActor object`

        An attested mobile device authenticated via Apple App Attest.

        - `type: optional "attested_device_actor"`

          default: attested_device_actor

        - `external_client_id: string`

        - `kid_hash: string`

        - `ip_address: optional string or null`

        - `user_agent: optional string or null`

    - `cadence: string`

    - `scan_project_id: string`

      Tagged ID of the scan project

    - `id: optional string`

      Unique identifier for the activity e.g. 'activity_abcd1234'

    - `created_at: optional string`

      When this activity occurred.

      format: date-time

    - `organization_id: optional string or null`

      Organization ID this activity is associated with

    - `organization_uuid: optional string or null`

      Organization UUID where the activity occurred. Null when the activity is not tied to an organization (for example, login and logout events or calls to the Compliance API).

  - `ClaudeCodeSecurityVulnerabilityDeleted object`

    A Claude Code Security vulnerability finding was permanently deleted.

    - `type: optional "claude_code_security_vulnerability_deleted"`

      default: claude_code_security_vulnerability_deleted

    - `actor: APIActor or UserActor or UnauthenticatedUserActor or 9 more`

      - `APIActor object`

        - `type: optional "api_actor"`

          default: api_actor

        - `api_key_id: string`

        - `ip_address: string`

        - `user_agent: string`

      - `UserActor object`

        - `type: optional "user_actor"`

          default: user_actor

        - `email_address: string`

          format: email

        - `ip_address: string`

        - `user_agent: string`

        - `user_id: string`

      - `UnauthenticatedUserActor object`

        - `type: optional "unauthenticated_user_actor"`

          default: unauthenticated_user_actor

        - `ip_address: string`

        - `user_agent: string`

        - `unauthenticated_email_address: optional string or null`

          format: email

      - `AnthropicActor object`

        - `type: optional "anthropic_actor"`

          default: anthropic_actor

        - `email_address: optional string or null`

          format: email

      - `SystemActor object`

        Automated background processing performed by Anthropic systems, acting
        without a user or customer credential.

        - `type: optional "system_actor"`

          default: system_actor

        - `service: optional string or null`

          Name of the automated process that performed the action, when known.

      - `AgentActor object`

        An agent acting under its own identity rather than a user's.

        - `type: optional "agent_actor"`

          default: agent_actor

        - `agent_id: string`

          The agent's ID, such as "cagt_01HX...".

      - `AdminAPIKeyActor object`

        - `type: optional "admin_api_key_actor"`

          default: admin_api_key_actor

        - `admin_api_key_id: string`

        - `ip_address: string`

        - `user_agent: string`

      - `ServiceAccountActor object`

        - `type: optional "service_account_actor"`

          default: service_account_actor

        - `ip_address: string`

        - `service_account_id: string`

        - `user_agent: string`

      - `ScimDirectorySyncActor object`

        - `type: optional "scim_directory_sync_actor"`

          default: scim_directory_sync_actor

        - `directory_id: string`

        - `workos_event_id: string`

        - `idp_connection_type: optional string or null`

      - `FederatedIdentityActor object`

        A federated external workload authenticated via a verified OIDC token.

        Carries the verified issuer, subject, and audience claims from the
        presented JWT.

        - `type: optional "federated_identity_actor"`

          default: federated_identity_actor

        - `issuer: string`

        - `subject: string`

        - `audience: optional array of string`

        - `ip_address: optional string or null`

        - `user_agent: optional string or null`

      - `FederatedActor object`

        An external identity asserted by a trusted provider — a cloud-provider
        gateway or a customer-registered federation issuer — acting without an
        Anthropic-provisioned account or service account.

        - `type: optional "federated_actor"`

          default: federated_actor

        - `provider: Aws or Azure or Gcp or Oidc`

          - `Aws object`

            Asserting party: the AWS account the organization is bound to.

            - `type: optional "aws"`

              default: aws

            - `account_id: string`

            - `signed_principal: string`

              The AWS-signed ARN of the IAM principal that requested the token.

          - `Azure object`

            Asserting party: the Azure subscription the organization is bound to.

            - `type: optional "azure"`

              default: azure

            - `subscription_id: string`

          - `Gcp object`

            Asserting party: the GCP project the organization is bound to.

            - `type: optional "gcp"`

              default: gcp

            - `project_number: string`

          - `Oidc object`

            Asserting party: a customer-registered OIDC federation issuer.

            - `type: optional "oidc"`

              default: oidc

            - `issuer: optional string or null`

              The federation issuer's URL. Null when the presented credential failed verification.

        - `ip_address: optional string or null`

        - `subject: optional string or null`

          The provider's verified identifier for the caller; its form depends on the provider.

        - `user_agent: optional string or null`

      - `AttestedDeviceActor object`

        An attested mobile device authenticated via Apple App Attest.

        - `type: optional "attested_device_actor"`

          default: attested_device_actor

        - `external_client_id: string`

        - `kid_hash: string`

        - `ip_address: optional string or null`

        - `user_agent: optional string or null`

    - `scan_id: string`

      Tagged ID of the scan the finding belonged to

    - `vulnerability_id: number`

      Numeric ID of the deleted finding, as shown in the product

    - `id: optional string`

      Unique identifier for the activity e.g. 'activity_abcd1234'

    - `created_at: optional string`

      When this activity occurred.

      format: date-time

    - `organization_id: optional string or null`

      Organization ID this activity is associated with

    - `organization_uuid: optional string or null`

      Organization UUID where the activity occurred. Null when the activity is not tied to an organization (for example, login and logout events or calls to the Compliance API).

  - `ClaudeCodeSecurityVulnerabilityFixSessionCreated object`

    A Claude Code remediation session was created for a Claude Code Security vulnerability finding.

    - `type: optional "claude_code_security_vulnerability_fix_session_created"`

      default: claude_code_security_vulnerability_fix_session_created

    - `actor: APIActor or UserActor or UnauthenticatedUserActor or 9 more`

      - `APIActor object`

        - `type: optional "api_actor"`

          default: api_actor

        - `api_key_id: string`

        - `ip_address: string`

        - `user_agent: string`

      - `UserActor object`

        - `type: optional "user_actor"`

          default: user_actor

        - `email_address: string`

          format: email

        - `ip_address: string`

        - `user_agent: string`

        - `user_id: string`

      - `UnauthenticatedUserActor object`

        - `type: optional "unauthenticated_user_actor"`

          default: unauthenticated_user_actor

        - `ip_address: string`

        - `user_agent: string`

        - `unauthenticated_email_address: optional string or null`

          format: email

      - `AnthropicActor object`

        - `type: optional "anthropic_actor"`

          default: anthropic_actor

        - `email_address: optional string or null`

          format: email

      - `SystemActor object`

        Automated background processing performed by Anthropic systems, acting
        without a user or customer credential.

        - `type: optional "system_actor"`

          default: system_actor

        - `service: optional string or null`

          Name of the automated process that performed the action, when known.

      - `AgentActor object`

        An agent acting under its own identity rather than a user's.

        - `type: optional "agent_actor"`

          default: agent_actor

        - `agent_id: string`

          The agent's ID, such as "cagt_01HX...".

      - `AdminAPIKeyActor object`

        - `type: optional "admin_api_key_actor"`

          default: admin_api_key_actor

        - `admin_api_key_id: string`

        - `ip_address: string`

        - `user_agent: string`

      - `ServiceAccountActor object`

        - `type: optional "service_account_actor"`

          default: service_account_actor

        - `ip_address: string`

        - `service_account_id: string`

        - `user_agent: string`

      - `ScimDirectorySyncActor object`

        - `type: optional "scim_directory_sync_actor"`

          default: scim_directory_sync_actor

        - `directory_id: string`

        - `workos_event_id: string`

        - `idp_connection_type: optional string or null`

      - `FederatedIdentityActor object`

        A federated external workload authenticated via a verified OIDC token.

        Carries the verified issuer, subject, and audience claims from the
        presented JWT.

        - `type: optional "federated_identity_actor"`

          default: federated_identity_actor

        - `issuer: string`

        - `subject: string`

        - `audience: optional array of string`

        - `ip_address: optional string or null`

        - `user_agent: optional string or null`

      - `FederatedActor object`

        An external identity asserted by a trusted provider — a cloud-provider
        gateway or a customer-registered federation issuer — acting without an
        Anthropic-provisioned account or service account.

        - `type: optional "federated_actor"`

          default: federated_actor

        - `provider: Aws or Azure or Gcp or Oidc`

          - `Aws object`

            Asserting party: the AWS account the organization is bound to.

            - `type: optional "aws"`

              default: aws

            - `account_id: string`

            - `signed_principal: string`

              The AWS-signed ARN of the IAM principal that requested the token.

          - `Azure object`

            Asserting party: the Azure subscription the organization is bound to.

            - `type: optional "azure"`

              default: azure

            - `subscription_id: string`

          - `Gcp object`

            Asserting party: the GCP project the organization is bound to.

            - `type: optional "gcp"`

              default: gcp

            - `project_number: string`

          - `Oidc object`

            Asserting party: a customer-registered OIDC federation issuer.

            - `type: optional "oidc"`

              default: oidc

            - `issuer: optional string or null`

              The federation issuer's URL. Null when the presented credential failed verification.

        - `ip_address: optional string or null`

        - `subject: optional string or null`

          The provider's verified identifier for the caller; its form depends on the provider.

        - `user_agent: optional string or null`

      - `AttestedDeviceActor object`

        An attested mobile device authenticated via Apple App Attest.

        - `type: optional "attested_device_actor"`

          default: attested_device_actor

        - `external_client_id: string`

        - `kid_hash: string`

        - `ip_address: optional string or null`

        - `user_agent: optional string or null`

    - `scan_id: string`

      Tagged ID of the scan the finding belongs to

    - `session_id: string`

      ID of the created remediation session

    - `id: optional string`

      Unique identifier for the activity e.g. 'activity_abcd1234'

    - `access_via: optional "member" or "organization_admin" or "organization_capability" or 3 more or null`

      How the actor was authorized to make this change: "owner" (the scan project's owner), "member" (an individually added member), "organization_share" (the project is shared with the actor's organization), "organization_admin" (an administrator of the organization's security scanning), or "organization_capability" (one of the organization's all-projects capabilities, such as "Manage all projects", which apply to every project in their workspace). Absent when no project relationship was involved; events recorded before this field was introduced omit it.

      - `"member"`

      - `"organization_admin"`

      - `"organization_capability"`

      - `"organization_share"`

      - `"owner"`

      - `"unspecified"`

    - `created_at: optional string`

      When this activity occurred.

      format: date-time

    - `finding_id: optional string or null`

      Tagged ID of the finding the session was created for, omitted from some events, such as those recorded before this field was introduced.

    - `organization_id: optional string or null`

      Organization ID this activity is associated with

    - `organization_uuid: optional string or null`

      Organization UUID where the activity occurred. Null when the activity is not tied to an organization (for example, login and logout events or calls to the Compliance API).

    - `scan_project_id: optional string or null`

      Tagged ID of the scan project the finding belongs to, omitted from some events, such as those recorded before this field was introduced.

  - `ClaudeCodeSecurityVulnerabilityUpdated object`

    A Claude Code Security vulnerability finding was dismissed, restored, marked fixed, or reopened.

    - `type: optional "claude_code_security_vulnerability_updated"`

      default: claude_code_security_vulnerability_updated

    - `action: "dismissed" or "fixed" or "restored" or 2 more`

      The state change applied to the finding

      - `"dismissed"`

      - `"fixed"`

      - `"restored"`

      - `"unfixed"`

      - `"unspecified"`

    - `actor: APIActor or UserActor or UnauthenticatedUserActor or 9 more`

      - `APIActor object`

        - `type: optional "api_actor"`

          default: api_actor

        - `api_key_id: string`

        - `ip_address: string`

        - `user_agent: string`

      - `UserActor object`

        - `type: optional "user_actor"`

          default: user_actor

        - `email_address: string`

          format: email

        - `ip_address: string`

        - `user_agent: string`

        - `user_id: string`

      - `UnauthenticatedUserActor object`

        - `type: optional "unauthenticated_user_actor"`

          default: unauthenticated_user_actor

        - `ip_address: string`

        - `user_agent: string`

        - `unauthenticated_email_address: optional string or null`

          format: email

      - `AnthropicActor object`

        - `type: optional "anthropic_actor"`

          default: anthropic_actor

        - `email_address: optional string or null`

          format: email

      - `SystemActor object`

        Automated background processing performed by Anthropic systems, acting
        without a user or customer credential.

        - `type: optional "system_actor"`

          default: system_actor

        - `service: optional string or null`

          Name of the automated process that performed the action, when known.

      - `AgentActor object`

        An agent acting under its own identity rather than a user's.

        - `type: optional "agent_actor"`

          default: agent_actor

        - `agent_id: string`

          The agent's ID, such as "cagt_01HX...".

      - `AdminAPIKeyActor object`

        - `type: optional "admin_api_key_actor"`

          default: admin_api_key_actor

        - `admin_api_key_id: string`

        - `ip_address: string`

        - `user_agent: string`

      - `ServiceAccountActor object`

        - `type: optional "service_account_actor"`

          default: service_account_actor

        - `ip_address: string`

        - `service_account_id: string`

        - `user_agent: string`

      - `ScimDirectorySyncActor object`

        - `type: optional "scim_directory_sync_actor"`

          default: scim_directory_sync_actor

        - `directory_id: string`

        - `workos_event_id: string`

        - `idp_connection_type: optional string or null`

      - `FederatedIdentityActor object`

        A federated external workload authenticated via a verified OIDC token.

        Carries the verified issuer, subject, and audience claims from the
        presented JWT.

        - `type: optional "federated_identity_actor"`

          default: federated_identity_actor

        - `issuer: string`

        - `subject: string`

        - `audience: optional array of string`

        - `ip_address: optional string or null`

        - `user_agent: optional string or null`

      - `FederatedActor object`

        An external identity asserted by a trusted provider — a cloud-provider
        gateway or a customer-registered federation issuer — acting without an
        Anthropic-provisioned account or service account.

        - `type: optional "federated_actor"`

          default: federated_actor

        - `provider: Aws or Azure or Gcp or Oidc`

          - `Aws object`

            Asserting party: the AWS account the organization is bound to.

            - `type: optional "aws"`

              default: aws

            - `account_id: string`

            - `signed_principal: string`

              The AWS-signed ARN of the IAM principal that requested the token.

          - `Azure object`

            Asserting party: the Azure subscription the organization is bound to.

            - `type: optional "azure"`

              default: azure

            - `subscription_id: string`

          - `Gcp object`

            Asserting party: the GCP project the organization is bound to.

            - `type: optional "gcp"`

              default: gcp

            - `project_number: string`

          - `Oidc object`

            Asserting party: a customer-registered OIDC federation issuer.

            - `type: optional "oidc"`

              default: oidc

            - `issuer: optional string or null`

              The federation issuer's URL. Null when the presented credential failed verification.

        - `ip_address: optional string or null`

        - `subject: optional string or null`

          The provider's verified identifier for the caller; its form depends on the provider.

        - `user_agent: optional string or null`

      - `AttestedDeviceActor object`

        An attested mobile device authenticated via Apple App Attest.

        - `type: optional "attested_device_actor"`

          default: attested_device_actor

        - `external_client_id: string`

        - `kid_hash: string`

        - `ip_address: optional string or null`

        - `user_agent: optional string or null`

    - `scan_id: string`

      Tagged ID of the scan the finding belongs to

    - `id: optional string`

      Unique identifier for the activity e.g. 'activity_abcd1234'

    - `created_at: optional string`

      When this activity occurred.

      format: date-time

    - `dismissal_reason: optional string or null`

      The categorized dismissal reason (only set when the finding was dismissed)

    - `organization_id: optional string or null`

      Organization ID this activity is associated with

    - `organization_uuid: optional string or null`

      Organization UUID where the activity occurred. Null when the activity is not tied to an organization (for example, login and logout events or calls to the Compliance API).

  - `ClaudeCodeSecurityWebhookCreated object`

    A Claude Code Security outbound webhook was created.

    - `type: optional "claude_code_security_webhook_created"`

      default: claude_code_security_webhook_created

    - `actor: APIActor or UserActor or UnauthenticatedUserActor or 9 more`

      - `APIActor object`

        - `type: optional "api_actor"`

          default: api_actor

        - `api_key_id: string`

        - `ip_address: string`

        - `user_agent: string`

      - `UserActor object`

        - `type: optional "user_actor"`

          default: user_actor

        - `email_address: string`

          format: email

        - `ip_address: string`

        - `user_agent: string`

        - `user_id: string`

      - `UnauthenticatedUserActor object`

        - `type: optional "unauthenticated_user_actor"`

          default: unauthenticated_user_actor

        - `ip_address: string`

        - `user_agent: string`

        - `unauthenticated_email_address: optional string or null`

          format: email

      - `AnthropicActor object`

        - `type: optional "anthropic_actor"`

          default: anthropic_actor

        - `email_address: optional string or null`

          format: email

      - `SystemActor object`

        Automated background processing performed by Anthropic systems, acting
        without a user or customer credential.

        - `type: optional "system_actor"`

          default: system_actor

        - `service: optional string or null`

          Name of the automated process that performed the action, when known.

      - `AgentActor object`

        An agent acting under its own identity rather than a user's.

        - `type: optional "agent_actor"`

          default: agent_actor

        - `agent_id: string`

          The agent's ID, such as "cagt_01HX...".

      - `AdminAPIKeyActor object`

        - `type: optional "admin_api_key_actor"`

          default: admin_api_key_actor

        - `admin_api_key_id: string`

        - `ip_address: string`

        - `user_agent: string`

      - `ServiceAccountActor object`

        - `type: optional "service_account_actor"`

          default: service_account_actor

        - `ip_address: string`

        - `service_account_id: string`

        - `user_agent: string`

      - `ScimDirectorySyncActor object`

        - `type: optional "scim_directory_sync_actor"`

          default: scim_directory_sync_actor

        - `directory_id: string`

        - `workos_event_id: string`

        - `idp_connection_type: optional string or null`

      - `FederatedIdentityActor object`

        A federated external workload authenticated via a verified OIDC token.

        Carries the verified issuer, subject, and audience claims from the
        presented JWT.

        - `type: optional "federated_identity_actor"`

          default: federated_identity_actor

        - `issuer: string`

        - `subject: string`

        - `audience: optional array of string`

        - `ip_address: optional string or null`

        - `user_agent: optional string or null`

      - `FederatedActor object`

        An external identity asserted by a trusted provider — a cloud-provider
        gateway or a customer-registered federation issuer — acting without an
        Anthropic-provisioned account or service account.

        - `type: optional "federated_actor"`

          default: federated_actor

        - `provider: Aws or Azure or Gcp or Oidc`

          - `Aws object`

            Asserting party: the AWS account the organization is bound to.

            - `type: optional "aws"`

              default: aws

            - `account_id: string`

            - `signed_principal: string`

              The AWS-signed ARN of the IAM principal that requested the token.

          - `Azure object`

            Asserting party: the Azure subscription the organization is bound to.

            - `type: optional "azure"`

              default: azure

            - `subscription_id: string`

          - `Gcp object`

            Asserting party: the GCP project the organization is bound to.

            - `type: optional "gcp"`

              default: gcp

            - `project_number: string`

          - `Oidc object`

            Asserting party: a customer-registered OIDC federation issuer.

            - `type: optional "oidc"`

              default: oidc

            - `issuer: optional string or null`

              The federation issuer's URL. Null when the presented credential failed verification.

        - `ip_address: optional string or null`

        - `subject: optional string or null`

          The provider's verified identifier for the caller; its form depends on the provider.

        - `user_agent: optional string or null`

      - `AttestedDeviceActor object`

        An attested mobile device authenticated via Apple App Attest.

        - `type: optional "attested_device_actor"`

          default: attested_device_actor

        - `external_client_id: string`

        - `kid_hash: string`

        - `ip_address: optional string or null`

        - `user_agent: optional string or null`

    - `url: string`

    - `webhook_id: string`

      Tagged ID of the webhook

    - `id: optional string`

      Unique identifier for the activity e.g. 'activity_abcd1234'

    - `created_at: optional string`

      When this activity occurred.

      format: date-time

    - `organization_id: optional string or null`

      Organization ID this activity is associated with

    - `organization_uuid: optional string or null`

      Organization UUID where the activity occurred. Null when the activity is not tied to an organization (for example, login and logout events or calls to the Compliance API).

    - `scan_project_id: optional string or null`

      Tagged ID of the scan project (null for organization-wide webhooks)

    - `scope: optional "all" or "organization_shared_projects" or "single_project" or "unspecified" or null`

      Which scan projects in its workspace the webhook covers: "single_project" (the one in scan_project_id, shared or private), "organization_shared_projects" (any project while it is shared with the organization), or "all" (any project, shared or private). This setting can't be changed later. Absent on records written before this field was introduced.

      - `"all"`

      - `"organization_shared_projects"`

      - `"single_project"`

      - `"unspecified"`

  - `ClaudeCodeSecurityWebhookDeleted object`

    A Claude Code Security outbound webhook was deleted.

    - `type: optional "claude_code_security_webhook_deleted"`

      default: claude_code_security_webhook_deleted

    - `actor: APIActor or UserActor or UnauthenticatedUserActor or 9 more`

      - `APIActor object`

        - `type: optional "api_actor"`

          default: api_actor

        - `api_key_id: string`

        - `ip_address: string`

        - `user_agent: string`

      - `UserActor object`

        - `type: optional "user_actor"`

          default: user_actor

        - `email_address: string`

          format: email

        - `ip_address: string`

        - `user_agent: string`

        - `user_id: string`

      - `UnauthenticatedUserActor object`

        - `type: optional "unauthenticated_user_actor"`

          default: unauthenticated_user_actor

        - `ip_address: string`

        - `user_agent: string`

        - `unauthenticated_email_address: optional string or null`

          format: email

      - `AnthropicActor object`

        - `type: optional "anthropic_actor"`

          default: anthropic_actor

        - `email_address: optional string or null`

          format: email

      - `SystemActor object`

        Automated background processing performed by Anthropic systems, acting
        without a user or customer credential.

        - `type: optional "system_actor"`

          default: system_actor

        - `service: optional string or null`

          Name of the automated process that performed the action, when known.

      - `AgentActor object`

        An agent acting under its own identity rather than a user's.

        - `type: optional "agent_actor"`

          default: agent_actor

        - `agent_id: string`

          The agent's ID, such as "cagt_01HX...".

      - `AdminAPIKeyActor object`

        - `type: optional "admin_api_key_actor"`

          default: admin_api_key_actor

        - `admin_api_key_id: string`

        - `ip_address: string`

        - `user_agent: string`

      - `ServiceAccountActor object`

        - `type: optional "service_account_actor"`

          default: service_account_actor

        - `ip_address: string`

        - `service_account_id: string`

        - `user_agent: string`

      - `ScimDirectorySyncActor object`

        - `type: optional "scim_directory_sync_actor"`

          default: scim_directory_sync_actor

        - `directory_id: string`

        - `workos_event_id: string`

        - `idp_connection_type: optional string or null`

      - `FederatedIdentityActor object`

        A federated external workload authenticated via a verified OIDC token.

        Carries the verified issuer, subject, and audience claims from the
        presented JWT.

        - `type: optional "federated_identity_actor"`

          default: federated_identity_actor

        - `issuer: string`

        - `subject: string`

        - `audience: optional array of string`

        - `ip_address: optional string or null`

        - `user_agent: optional string or null`

      - `FederatedActor object`

        An external identity asserted by a trusted provider — a cloud-provider
        gateway or a customer-registered federation issuer — acting without an
        Anthropic-provisioned account or service account.

        - `type: optional "federated_actor"`

          default: federated_actor

        - `provider: Aws or Azure or Gcp or Oidc`

          - `Aws object`

            Asserting party: the AWS account the organization is bound to.

            - `type: optional "aws"`

              default: aws

            - `account_id: string`

            - `signed_principal: string`

              The AWS-signed ARN of the IAM principal that requested the token.

          - `Azure object`

            Asserting party: the Azure subscription the organization is bound to.

            - `type: optional "azure"`

              default: azure

            - `subscription_id: string`

          - `Gcp object`

            Asserting party: the GCP project the organization is bound to.

            - `type: optional "gcp"`

              default: gcp

            - `project_number: string`

          - `Oidc object`

            Asserting party: a customer-registered OIDC federation issuer.

            - `type: optional "oidc"`

              default: oidc

            - `issuer: optional string or null`

              The federation issuer's URL. Null when the presented credential failed verification.

        - `ip_address: optional string or null`

        - `subject: optional string or null`

          The provider's verified identifier for the caller; its form depends on the provider.

        - `user_agent: optional string or null`

      - `AttestedDeviceActor object`

        An attested mobile device authenticated via Apple App Attest.

        - `type: optional "attested_device_actor"`

          default: attested_device_actor

        - `external_client_id: string`

        - `kid_hash: string`

        - `ip_address: optional string or null`

        - `user_agent: optional string or null`

    - `webhook_id: string`

      Tagged ID of the webhook

    - `id: optional string`

      Unique identifier for the activity e.g. 'activity_abcd1234'

    - `created_at: optional string`

      When this activity occurred.

      format: date-time

    - `organization_id: optional string or null`

      Organization ID this activity is associated with

    - `organization_uuid: optional string or null`

      Organization UUID where the activity occurred. Null when the activity is not tied to an organization (for example, login and logout events or calls to the Compliance API).

    - `scan_project_id: optional string or null`

      Tagged ID of the scan project (null for organization-wide webhooks)

  - `ClaudeCodeSecurityWebhookSecretUpdated object`

    The HMAC signing secret for a Claude Code Security webhook was rotated.

    - `type: optional "claude_code_security_webhook_secret_updated"`

      default: claude_code_security_webhook_secret_updated

    - `actor: APIActor or UserActor or UnauthenticatedUserActor or 9 more`

      - `APIActor object`

        - `type: optional "api_actor"`

          default: api_actor

        - `api_key_id: string`

        - `ip_address: string`

        - `user_agent: string`

      - `UserActor object`

        - `type: optional "user_actor"`

          default: user_actor

        - `email_address: string`

          format: email

        - `ip_address: string`

        - `user_agent: string`

        - `user_id: string`

      - `UnauthenticatedUserActor object`

        - `type: optional "unauthenticated_user_actor"`

          default: unauthenticated_user_actor

        - `ip_address: string`

        - `user_agent: string`

        - `unauthenticated_email_address: optional string or null`

          format: email

      - `AnthropicActor object`

        - `type: optional "anthropic_actor"`

          default: anthropic_actor

        - `email_address: optional string or null`

          format: email

      - `SystemActor object`

        Automated background processing performed by Anthropic systems, acting
        without a user or customer credential.

        - `type: optional "system_actor"`

          default: system_actor

        - `service: optional string or null`

          Name of the automated process that performed the action, when known.

      - `AgentActor object`

        An agent acting under its own identity rather than a user's.

        - `type: optional "agent_actor"`

          default: agent_actor

        - `agent_id: string`

          The agent's ID, such as "cagt_01HX...".

      - `AdminAPIKeyActor object`

        - `type: optional "admin_api_key_actor"`

          default: admin_api_key_actor

        - `admin_api_key_id: string`

        - `ip_address: string`

        - `user_agent: string`

      - `ServiceAccountActor object`

        - `type: optional "service_account_actor"`

          default: service_account_actor

        - `ip_address: string`

        - `service_account_id: string`

        - `user_agent: string`

      - `ScimDirectorySyncActor object`

        - `type: optional "scim_directory_sync_actor"`

          default: scim_directory_sync_actor

        - `directory_id: string`

        - `workos_event_id: string`

        - `idp_connection_type: optional string or null`

      - `FederatedIdentityActor object`

        A federated external workload authenticated via a verified OIDC token.

        Carries the verified issuer, subject, and audience claims from the
        presented JWT.

        - `type: optional "federated_identity_actor"`

          default: federated_identity_actor

        - `issuer: string`

        - `subject: string`

        - `audience: optional array of string`

        - `ip_address: optional string or null`

        - `user_agent: optional string or null`

      - `FederatedActor object`

        An external identity asserted by a trusted provider — a cloud-provider
        gateway or a customer-registered federation issuer — acting without an
        Anthropic-provisioned account or service account.

        - `type: optional "federated_actor"`

          default: federated_actor

        - `provider: Aws or Azure or Gcp or Oidc`

          - `Aws object`

            Asserting party: the AWS account the organization is bound to.

            - `type: optional "aws"`

              default: aws

            - `account_id: string`

            - `signed_principal: string`

              The AWS-signed ARN of the IAM principal that requested the token.

          - `Azure object`

            Asserting party: the Azure subscription the organization is bound to.

            - `type: optional "azure"`

              default: azure

            - `subscription_id: string`

          - `Gcp object`

            Asserting party: the GCP project the organization is bound to.

            - `type: optional "gcp"`

              default: gcp

            - `project_number: string`

          - `Oidc object`

            Asserting party: a customer-registered OIDC federation issuer.

            - `type: optional "oidc"`

              default: oidc

            - `issuer: optional string or null`

              The federation issuer's URL. Null when the presented credential failed verification.

        - `ip_address: optional string or null`

        - `subject: optional string or null`

          The provider's verified identifier for the caller; its form depends on the provider.

        - `user_agent: optional string or null`

      - `AttestedDeviceActor object`

        An attested mobile device authenticated via Apple App Attest.

        - `type: optional "attested_device_actor"`

          default: attested_device_actor

        - `external_client_id: string`

        - `kid_hash: string`

        - `ip_address: optional string or null`

        - `user_agent: optional string or null`

    - `webhook_id: string`

      Tagged ID of the webhook

    - `id: optional string`

      Unique identifier for the activity e.g. 'activity_abcd1234'

    - `created_at: optional string`

      When this activity occurred.

      format: date-time

    - `organization_id: optional string or null`

      Organization ID this activity is associated with

    - `organization_uuid: optional string or null`

      Organization UUID where the activity occurred. Null when the activity is not tied to an organization (for example, login and logout events or calls to the Compliance API).

    - `scan_project_id: optional string or null`

      Tagged ID of the scan project (null for organization-wide webhooks)

  - `ClaudeCodeSecurityWebhookUpdated object`

    A Claude Code Security outbound webhook was updated.

    - `type: optional "claude_code_security_webhook_updated"`

      default: claude_code_security_webhook_updated

    - `actor: APIActor or UserActor or UnauthenticatedUserActor or 9 more`

      - `APIActor object`

        - `type: optional "api_actor"`

          default: api_actor

        - `api_key_id: string`

        - `ip_address: string`

        - `user_agent: string`

      - `UserActor object`

        - `type: optional "user_actor"`

          default: user_actor

        - `email_address: string`

          format: email

        - `ip_address: string`

        - `user_agent: string`

        - `user_id: string`

      - `UnauthenticatedUserActor object`

        - `type: optional "unauthenticated_user_actor"`

          default: unauthenticated_user_actor

        - `ip_address: string`

        - `user_agent: string`

        - `unauthenticated_email_address: optional string or null`

          format: email

      - `AnthropicActor object`

        - `type: optional "anthropic_actor"`

          default: anthropic_actor

        - `email_address: optional string or null`

          format: email

      - `SystemActor object`

        Automated background processing performed by Anthropic systems, acting
        without a user or customer credential.

        - `type: optional "system_actor"`

          default: system_actor

        - `service: optional string or null`

          Name of the automated process that performed the action, when known.

      - `AgentActor object`

        An agent acting under its own identity rather than a user's.

        - `type: optional "agent_actor"`

          default: agent_actor

        - `agent_id: string`

          The agent's ID, such as "cagt_01HX...".

      - `AdminAPIKeyActor object`

        - `type: optional "admin_api_key_actor"`

          default: admin_api_key_actor

        - `admin_api_key_id: string`

        - `ip_address: string`

        - `user_agent: string`

      - `ServiceAccountActor object`

        - `type: optional "service_account_actor"`

          default: service_account_actor

        - `ip_address: string`

        - `service_account_id: string`

        - `user_agent: string`

      - `ScimDirectorySyncActor object`

        - `type: optional "scim_directory_sync_actor"`

          default: scim_directory_sync_actor

        - `directory_id: string`

        - `workos_event_id: string`

        - `idp_connection_type: optional string or null`

      - `FederatedIdentityActor object`

        A federated external workload authenticated via a verified OIDC token.

        Carries the verified issuer, subject, and audience claims from the
        presented JWT.

        - `type: optional "federated_identity_actor"`

          default: federated_identity_actor

        - `issuer: string`

        - `subject: string`

        - `audience: optional array of string`

        - `ip_address: optional string or null`

        - `user_agent: optional string or null`

      - `FederatedActor object`

        An external identity asserted by a trusted provider — a cloud-provider
        gateway or a customer-registered federation issuer — acting without an
        Anthropic-provisioned account or service account.

        - `type: optional "federated_actor"`

          default: federated_actor

        - `provider: Aws or Azure or Gcp or Oidc`

          - `Aws object`

            Asserting party: the AWS account the organization is bound to.

            - `type: optional "aws"`

              default: aws

            - `account_id: string`

            - `signed_principal: string`

              The AWS-signed ARN of the IAM principal that requested the token.

          - `Azure object`

            Asserting party: the Azure subscription the organization is bound to.

            - `type: optional "azure"`

              default: azure

            - `subscription_id: string`

          - `Gcp object`

            Asserting party: the GCP project the organization is bound to.

            - `type: optional "gcp"`

              default: gcp

            - `project_number: string`

          - `Oidc object`

            Asserting party: a customer-registered OIDC federation issuer.

            - `type: optional "oidc"`

              default: oidc

            - `issuer: optional string or null`

              The federation issuer's URL. Null when the presented credential failed verification.

        - `ip_address: optional string or null`

        - `subject: optional string or null`

          The provider's verified identifier for the caller; its form depends on the provider.

        - `user_agent: optional string or null`

      - `AttestedDeviceActor object`

        An attested mobile device authenticated via Apple App Attest.

        - `type: optional "attested_device_actor"`

          default: attested_device_actor

        - `external_client_id: string`

        - `kid_hash: string`

        - `ip_address: optional string or null`

        - `user_agent: optional string or null`

    - `webhook_id: string`

      Tagged ID of the webhook

    - `id: optional string`

      Unique identifier for the activity e.g. 'activity_abcd1234'

    - `created_at: optional string`

      When this activity occurred.

      format: date-time

    - `organization_id: optional string or null`

      Organization ID this activity is associated with

    - `organization_uuid: optional string or null`

      Organization UUID where the activity occurred. Null when the activity is not tied to an organization (for example, login and logout events or calls to the Compliance API).

    - `scan_project_id: optional string or null`

      Tagged ID of the scan project (null for organization-wide webhooks)

  - `ClaudeCodeTeamMemoryACLUpdated object`

    An RBAC group was added to or removed from the Claude Code team-memory ACL.

    - `type: optional "claude_code_team_memory_acl_updated"`

      default: claude_code_team_memory_acl_updated

    - `action: "removed" or "set" or "unspecified"`

      Whether the group was set (added/updated) or removed

      - `"removed"`

      - `"set"`

      - `"unspecified"`

    - `actor: APIActor or UserActor or UnauthenticatedUserActor or 9 more`

      - `APIActor object`

        - `type: optional "api_actor"`

          default: api_actor

        - `api_key_id: string`

        - `ip_address: string`

        - `user_agent: string`

      - `UserActor object`

        - `type: optional "user_actor"`

          default: user_actor

        - `email_address: string`

          format: email

        - `ip_address: string`

        - `user_agent: string`

        - `user_id: string`

      - `UnauthenticatedUserActor object`

        - `type: optional "unauthenticated_user_actor"`

          default: unauthenticated_user_actor

        - `ip_address: string`

        - `user_agent: string`

        - `unauthenticated_email_address: optional string or null`

          format: email

      - `AnthropicActor object`

        - `type: optional "anthropic_actor"`

          default: anthropic_actor

        - `email_address: optional string or null`

          format: email

      - `SystemActor object`

        Automated background processing performed by Anthropic systems, acting
        without a user or customer credential.

        - `type: optional "system_actor"`

          default: system_actor

        - `service: optional string or null`

          Name of the automated process that performed the action, when known.

      - `AgentActor object`

        An agent acting under its own identity rather than a user's.

        - `type: optional "agent_actor"`

          default: agent_actor

        - `agent_id: string`

          The agent's ID, such as "cagt_01HX...".

      - `AdminAPIKeyActor object`

        - `type: optional "admin_api_key_actor"`

          default: admin_api_key_actor

        - `admin_api_key_id: string`

        - `ip_address: string`

        - `user_agent: string`

      - `ServiceAccountActor object`

        - `type: optional "service_account_actor"`

          default: service_account_actor

        - `ip_address: string`

        - `service_account_id: string`

        - `user_agent: string`

      - `ScimDirectorySyncActor object`

        - `type: optional "scim_directory_sync_actor"`

          default: scim_directory_sync_actor

        - `directory_id: string`

        - `workos_event_id: string`

        - `idp_connection_type: optional string or null`

      - `FederatedIdentityActor object`

        A federated external workload authenticated via a verified OIDC token.

        Carries the verified issuer, subject, and audience claims from the
        presented JWT.

        - `type: optional "federated_identity_actor"`

          default: federated_identity_actor

        - `issuer: string`

        - `subject: string`

        - `audience: optional array of string`

        - `ip_address: optional string or null`

        - `user_agent: optional string or null`

      - `FederatedActor object`

        An external identity asserted by a trusted provider — a cloud-provider
        gateway or a customer-registered federation issuer — acting without an
        Anthropic-provisioned account or service account.

        - `type: optional "federated_actor"`

          default: federated_actor

        - `provider: Aws or Azure or Gcp or Oidc`

          - `Aws object`

            Asserting party: the AWS account the organization is bound to.

            - `type: optional "aws"`

              default: aws

            - `account_id: string`

            - `signed_principal: string`

              The AWS-signed ARN of the IAM principal that requested the token.

          - `Azure object`

            Asserting party: the Azure subscription the organization is bound to.

            - `type: optional "azure"`

              default: azure

            - `subscription_id: string`

          - `Gcp object`

            Asserting party: the GCP project the organization is bound to.

            - `type: optional "gcp"`

              default: gcp

            - `project_number: string`

          - `Oidc object`

            Asserting party: a customer-registered OIDC federation issuer.

            - `type: optional "oidc"`

              default: oidc

            - `issuer: optional string or null`

              The federation issuer's URL. Null when the presented credential failed verification.

        - `ip_address: optional string or null`

        - `subject: optional string or null`

          The provider's verified identifier for the caller; its form depends on the provider.

        - `user_agent: optional string or null`

      - `AttestedDeviceActor object`

        An attested mobile device authenticated via Apple App Attest.

        - `type: optional "attested_device_actor"`

          default: attested_device_actor

        - `external_client_id: string`

        - `kid_hash: string`

        - `ip_address: optional string or null`

        - `user_agent: optional string or null`

    - `group_id: string`

      Tagged ID of the RBAC group

    - `id: optional string`

      Unique identifier for the activity e.g. 'activity_abcd1234'

    - `access_level: optional string or null`

      Access level granted (when action=set)

    - `created_at: optional string`

      When this activity occurred.

      format: date-time

    - `organization_id: optional string or null`

      Organization ID this activity is associated with

    - `organization_uuid: optional string or null`

      Organization UUID where the activity occurred. Null when the activity is not tied to an organization (for example, login and logout events or calls to the Compliance API).

    - `previous_access_level: optional string or null`

      Access level the group had before this change; absent when the group was not previously in the access list. For removals this is the access level that was removed.

  - `ClaudeCodeTeamMemoryUpdated object`

    Claude Code team memory shared with the organization was updated.

    - `type: optional "claude_code_team_memory_updated"`

      default: claude_code_team_memory_updated

    - `actor: APIActor or UserActor or UnauthenticatedUserActor or 9 more`

      - `APIActor object`

        - `type: optional "api_actor"`

          default: api_actor

        - `api_key_id: string`

        - `ip_address: string`

        - `user_agent: string`

      - `UserActor object`

        - `type: optional "user_actor"`

          default: user_actor

        - `email_address: string`

          format: email

        - `ip_address: string`

        - `user_agent: string`

        - `user_id: string`

      - `UnauthenticatedUserActor object`

        - `type: optional "unauthenticated_user_actor"`

          default: unauthenticated_user_actor

        - `ip_address: string`

        - `user_agent: string`

        - `unauthenticated_email_address: optional string or null`

          format: email

      - `AnthropicActor object`

        - `type: optional "anthropic_actor"`

          default: anthropic_actor

        - `email_address: optional string or null`

          format: email

      - `SystemActor object`

        Automated background processing performed by Anthropic systems, acting
        without a user or customer credential.

        - `type: optional "system_actor"`

          default: system_actor

        - `service: optional string or null`

          Name of the automated process that performed the action, when known.

      - `AgentActor object`

        An agent acting under its own identity rather than a user's.

        - `type: optional "agent_actor"`

          default: agent_actor

        - `agent_id: string`

          The agent's ID, such as "cagt_01HX...".

      - `AdminAPIKeyActor object`

        - `type: optional "admin_api_key_actor"`

          default: admin_api_key_actor

        - `admin_api_key_id: string`

        - `ip_address: string`

        - `user_agent: string`

      - `ServiceAccountActor object`

        - `type: optional "service_account_actor"`

          default: service_account_actor

        - `ip_address: string`

        - `service_account_id: string`

        - `user_agent: string`

      - `ScimDirectorySyncActor object`

        - `type: optional "scim_directory_sync_actor"`

          default: scim_directory_sync_actor

        - `directory_id: string`

        - `workos_event_id: string`

        - `idp_connection_type: optional string or null`

      - `FederatedIdentityActor object`

        A federated external workload authenticated via a verified OIDC token.

        Carries the verified issuer, subject, and audience claims from the
        presented JWT.

        - `type: optional "federated_identity_actor"`

          default: federated_identity_actor

        - `issuer: string`

        - `subject: string`

        - `audience: optional array of string`

        - `ip_address: optional string or null`

        - `user_agent: optional string or null`

      - `FederatedActor object`

        An external identity asserted by a trusted provider — a cloud-provider
        gateway or a customer-registered federation issuer — acting without an
        Anthropic-provisioned account or service account.

        - `type: optional "federated_actor"`

          default: federated_actor

        - `provider: Aws or Azure or Gcp or Oidc`

          - `Aws object`

            Asserting party: the AWS account the organization is bound to.

            - `type: optional "aws"`

              default: aws

            - `account_id: string`

            - `signed_principal: string`

              The AWS-signed ARN of the IAM principal that requested the token.

          - `Azure object`

            Asserting party: the Azure subscription the organization is bound to.

            - `type: optional "azure"`

              default: azure

            - `subscription_id: string`

          - `Gcp object`

            Asserting party: the GCP project the organization is bound to.

            - `type: optional "gcp"`

              default: gcp

            - `project_number: string`

          - `Oidc object`

            Asserting party: a customer-registered OIDC federation issuer.

            - `type: optional "oidc"`

              default: oidc

            - `issuer: optional string or null`

              The federation issuer's URL. Null when the presented credential failed verification.

        - `ip_address: optional string or null`

        - `subject: optional string or null`

          The provider's verified identifier for the caller; its form depends on the provider.

        - `user_agent: optional string or null`

      - `AttestedDeviceActor object`

        An attested mobile device authenticated via Apple App Attest.

        - `type: optional "attested_device_actor"`

          default: attested_device_actor

        - `external_client_id: string`

        - `kid_hash: string`

        - `ip_address: optional string or null`

        - `user_agent: optional string or null`

    - `deleted_all: boolean`

      True when the entire team memory store for this scope was deleted in one request.

    - `id: optional string`

      Unique identifier for the activity e.g. 'activity_abcd1234'

    - `created_at: optional string`

      When this activity occurred.

      format: date-time

    - `keys_deleted: optional array of string`

      Withdrawn — never populated. See `keys_deleted_count`.

    - `keys_deleted_count: optional number or null`

      Number of team memory entries removed.

    - `keys_written: optional array of string`

      Withdrawn — never populated. See `keys_written_count`.

    - `keys_written_count: optional number or null`

      Number of team memory entries created or updated.

    - `new_checksum: optional string or null`

      Checksum of the team memory after this change.

    - `organization_id: optional string or null`

      Organization ID this activity is associated with

    - `organization_uuid: optional string or null`

      Organization UUID where the activity occurred. Null when the activity is not tied to an organization (for example, login and logout events or calls to the Compliance API).

    - `previous_checksum: optional string or null`

      Checksum of the team memory before this change; null when it did not exist.

    - `repo: optional string or null`

      Withdrawn — never populated.

    - `version: optional number or null`

      Version number of the team memory store after this change.

  - `ClaudeCodeTeamOnboardingGuideUpdated object`

    A Claude Code team onboarding guide was created, updated, or deleted.

    - `type: optional "claude_code_team_onboarding_guide_updated"`

      default: claude_code_team_onboarding_guide_updated

    - `action: "created" or "deleted" or "unspecified" or "updated"`

      The state change applied to the onboarding guide.

      - `"created"`

      - `"deleted"`

      - `"unspecified"`

      - `"updated"`

    - `actor: APIActor or UserActor or UnauthenticatedUserActor or 9 more`

      - `APIActor object`

        - `type: optional "api_actor"`

          default: api_actor

        - `api_key_id: string`

        - `ip_address: string`

        - `user_agent: string`

      - `UserActor object`

        - `type: optional "user_actor"`

          default: user_actor

        - `email_address: string`

          format: email

        - `ip_address: string`

        - `user_agent: string`

        - `user_id: string`

      - `UnauthenticatedUserActor object`

        - `type: optional "unauthenticated_user_actor"`

          default: unauthenticated_user_actor

        - `ip_address: string`

        - `user_agent: string`

        - `unauthenticated_email_address: optional string or null`

          format: email

      - `AnthropicActor object`

        - `type: optional "anthropic_actor"`

          default: anthropic_actor

        - `email_address: optional string or null`

          format: email

      - `SystemActor object`

        Automated background processing performed by Anthropic systems, acting
        without a user or customer credential.

        - `type: optional "system_actor"`

          default: system_actor

        - `service: optional string or null`

          Name of the automated process that performed the action, when known.

      - `AgentActor object`

        An agent acting under its own identity rather than a user's.

        - `type: optional "agent_actor"`

          default: agent_actor

        - `agent_id: string`

          The agent's ID, such as "cagt_01HX...".

      - `AdminAPIKeyActor object`

        - `type: optional "admin_api_key_actor"`

          default: admin_api_key_actor

        - `admin_api_key_id: string`

        - `ip_address: string`

        - `user_agent: string`

      - `ServiceAccountActor object`

        - `type: optional "service_account_actor"`

          default: service_account_actor

        - `ip_address: string`

        - `service_account_id: string`

        - `user_agent: string`

      - `ScimDirectorySyncActor object`

        - `type: optional "scim_directory_sync_actor"`

          default: scim_directory_sync_actor

        - `directory_id: string`

        - `workos_event_id: string`

        - `idp_connection_type: optional string or null`

      - `FederatedIdentityActor object`

        A federated external workload authenticated via a verified OIDC token.

        Carries the verified issuer, subject, and audience claims from the
        presented JWT.

        - `type: optional "federated_identity_actor"`

          default: federated_identity_actor

        - `issuer: string`

        - `subject: string`

        - `audience: optional array of string`

        - `ip_address: optional string or null`

        - `user_agent: optional string or null`

      - `FederatedActor object`

        An external identity asserted by a trusted provider — a cloud-provider
        gateway or a customer-registered federation issuer — acting without an
        Anthropic-provisioned account or service account.

        - `type: optional "federated_actor"`

          default: federated_actor

        - `provider: Aws or Azure or Gcp or Oidc`

          - `Aws object`

            Asserting party: the AWS account the organization is bound to.

            - `type: optional "aws"`

              default: aws

            - `account_id: string`

            - `signed_principal: string`

              The AWS-signed ARN of the IAM principal that requested the token.

          - `Azure object`

            Asserting party: the Azure subscription the organization is bound to.

            - `type: optional "azure"`

              default: azure

            - `subscription_id: string`

          - `Gcp object`

            Asserting party: the GCP project the organization is bound to.

            - `type: optional "gcp"`

              default: gcp

            - `project_number: string`

          - `Oidc object`

            Asserting party: a customer-registered OIDC federation issuer.

            - `type: optional "oidc"`

              default: oidc

            - `issuer: optional string or null`

              The federation issuer's URL. Null when the presented credential failed verification.

        - `ip_address: optional string or null`

        - `subject: optional string or null`

          The provider's verified identifier for the caller; its form depends on the provider.

        - `user_agent: optional string or null`

      - `AttestedDeviceActor object`

        An attested mobile device authenticated via Apple App Attest.

        - `type: optional "attested_device_actor"`

          default: attested_device_actor

        - `external_client_id: string`

        - `kid_hash: string`

        - `ip_address: optional string or null`

        - `user_agent: optional string or null`

    - `guide_short_code: string`

      Short code identifying the onboarding guide — the public URL handle shown in the share link.

    - `id: optional string`

      Unique identifier for the activity e.g. 'activity_abcd1234'

    - `created_at: optional string`

      When this activity occurred.

      format: date-time

    - `guide_id: optional string or null`

      Tagged ID of the onboarding guide.

    - `guide_name: optional string or null`

      Withdrawn — never populated.

    - `new_checksum: optional string or null`

      Checksum of the guide content after this change; null when the guide was deleted.

    - `organization_id: optional string or null`

      Organization ID this activity is associated with

    - `organization_uuid: optional string or null`

      Organization UUID where the activity occurred. Null when the activity is not tied to an organization (for example, login and logout events or calls to the Compliance API).

    - `previous_checksum: optional string or null`

      Checksum of the guide content before this change; null when the guide did not exist.

  - `ClaudeCodeUsageDataDeleted object`

    All of the organization's Claude Code usage data was deleted from its usage analytics.

    - `type: optional "claude_code_usage_data_deleted"`

      default: claude_code_usage_data_deleted

    - `actor: APIActor or UserActor or UnauthenticatedUserActor or 9 more`

      - `APIActor object`

        - `type: optional "api_actor"`

          default: api_actor

        - `api_key_id: string`

        - `ip_address: string`

        - `user_agent: string`

      - `UserActor object`

        - `type: optional "user_actor"`

          default: user_actor

        - `email_address: string`

          format: email

        - `ip_address: string`

        - `user_agent: string`

        - `user_id: string`

      - `UnauthenticatedUserActor object`

        - `type: optional "unauthenticated_user_actor"`

          default: unauthenticated_user_actor

        - `ip_address: string`

        - `user_agent: string`

        - `unauthenticated_email_address: optional string or null`

          format: email

      - `AnthropicActor object`

        - `type: optional "anthropic_actor"`

          default: anthropic_actor

        - `email_address: optional string or null`

          format: email

      - `SystemActor object`

        Automated background processing performed by Anthropic systems, acting
        without a user or customer credential.

        - `type: optional "system_actor"`

          default: system_actor

        - `service: optional string or null`

          Name of the automated process that performed the action, when known.

      - `AgentActor object`

        An agent acting under its own identity rather than a user's.

        - `type: optional "agent_actor"`

          default: agent_actor

        - `agent_id: string`

          The agent's ID, such as "cagt_01HX...".

      - `AdminAPIKeyActor object`

        - `type: optional "admin_api_key_actor"`

          default: admin_api_key_actor

        - `admin_api_key_id: string`

        - `ip_address: string`

        - `user_agent: string`

      - `ServiceAccountActor object`

        - `type: optional "service_account_actor"`

          default: service_account_actor

        - `ip_address: string`

        - `service_account_id: string`

        - `user_agent: string`

      - `ScimDirectorySyncActor object`

        - `type: optional "scim_directory_sync_actor"`

          default: scim_directory_sync_actor

        - `directory_id: string`

        - `workos_event_id: string`

        - `idp_connection_type: optional string or null`

      - `FederatedIdentityActor object`

        A federated external workload authenticated via a verified OIDC token.

        Carries the verified issuer, subject, and audience claims from the
        presented JWT.

        - `type: optional "federated_identity_actor"`

          default: federated_identity_actor

        - `issuer: string`

        - `subject: string`

        - `audience: optional array of string`

        - `ip_address: optional string or null`

        - `user_agent: optional string or null`

      - `FederatedActor object`

        An external identity asserted by a trusted provider — a cloud-provider
        gateway or a customer-registered federation issuer — acting without an
        Anthropic-provisioned account or service account.

        - `type: optional "federated_actor"`

          default: federated_actor

        - `provider: Aws or Azure or Gcp or Oidc`

          - `Aws object`

            Asserting party: the AWS account the organization is bound to.

            - `type: optional "aws"`

              default: aws

            - `account_id: string`

            - `signed_principal: string`

              The AWS-signed ARN of the IAM principal that requested the token.

          - `Azure object`

            Asserting party: the Azure subscription the organization is bound to.

            - `type: optional "azure"`

              default: azure

            - `subscription_id: string`

          - `Gcp object`

            Asserting party: the GCP project the organization is bound to.

            - `type: optional "gcp"`

              default: gcp

            - `project_number: string`

          - `Oidc object`

            Asserting party: a customer-registered OIDC federation issuer.

            - `type: optional "oidc"`

              default: oidc

            - `issuer: optional string or null`

              The federation issuer's URL. Null when the presented credential failed verification.

        - `ip_address: optional string or null`

        - `subject: optional string or null`

          The provider's verified identifier for the caller; its form depends on the provider.

        - `user_agent: optional string or null`

      - `AttestedDeviceActor object`

        An attested mobile device authenticated via Apple App Attest.

        - `type: optional "attested_device_actor"`

          default: attested_device_actor

        - `external_client_id: string`

        - `kid_hash: string`

        - `ip_address: optional string or null`

        - `user_agent: optional string or null`

    - `id: optional string`

      Unique identifier for the activity e.g. 'activity_abcd1234'

    - `created_at: optional string`

      When this activity occurred.

      format: date-time

    - `organization_id: optional string or null`

      Organization ID this activity is associated with

    - `organization_uuid: optional string or null`

      Organization UUID where the activity occurred. Null when the activity is not tied to an organization (for example, login and logout events or calls to the Compliance API).

  - `ClaudeCodeUserMarketplacesUpdated object`

    A user's Claude Code plugin marketplace selections were updated on Anthropic servers.

    - `type: optional "claude_code_user_marketplaces_updated"`

      default: claude_code_user_marketplaces_updated

    - `actor: APIActor or UserActor or UnauthenticatedUserActor or 9 more`

      - `APIActor object`

        - `type: optional "api_actor"`

          default: api_actor

        - `api_key_id: string`

        - `ip_address: string`

        - `user_agent: string`

      - `UserActor object`

        - `type: optional "user_actor"`

          default: user_actor

        - `email_address: string`

          format: email

        - `ip_address: string`

        - `user_agent: string`

        - `user_id: string`

      - `UnauthenticatedUserActor object`

        - `type: optional "unauthenticated_user_actor"`

          default: unauthenticated_user_actor

        - `ip_address: string`

        - `user_agent: string`

        - `unauthenticated_email_address: optional string or null`

          format: email

      - `AnthropicActor object`

        - `type: optional "anthropic_actor"`

          default: anthropic_actor

        - `email_address: optional string or null`

          format: email

      - `SystemActor object`

        Automated background processing performed by Anthropic systems, acting
        without a user or customer credential.

        - `type: optional "system_actor"`

          default: system_actor

        - `service: optional string or null`

          Name of the automated process that performed the action, when known.

      - `AgentActor object`

        An agent acting under its own identity rather than a user's.

        - `type: optional "agent_actor"`

          default: agent_actor

        - `agent_id: string`

          The agent's ID, such as "cagt_01HX...".

      - `AdminAPIKeyActor object`

        - `type: optional "admin_api_key_actor"`

          default: admin_api_key_actor

        - `admin_api_key_id: string`

        - `ip_address: string`

        - `user_agent: string`

      - `ServiceAccountActor object`

        - `type: optional "service_account_actor"`

          default: service_account_actor

        - `ip_address: string`

        - `service_account_id: string`

        - `user_agent: string`

      - `ScimDirectorySyncActor object`

        - `type: optional "scim_directory_sync_actor"`

          default: scim_directory_sync_actor

        - `directory_id: string`

        - `workos_event_id: string`

        - `idp_connection_type: optional string or null`

      - `FederatedIdentityActor object`

        A federated external workload authenticated via a verified OIDC token.

        Carries the verified issuer, subject, and audience claims from the
        presented JWT.

        - `type: optional "federated_identity_actor"`

          default: federated_identity_actor

        - `issuer: string`

        - `subject: string`

        - `audience: optional array of string`

        - `ip_address: optional string or null`

        - `user_agent: optional string or null`

      - `FederatedActor object`

        An external identity asserted by a trusted provider — a cloud-provider
        gateway or a customer-registered federation issuer — acting without an
        Anthropic-provisioned account or service account.

        - `type: optional "federated_actor"`

          default: federated_actor

        - `provider: Aws or Azure or Gcp or Oidc`

          - `Aws object`

            Asserting party: the AWS account the organization is bound to.

            - `type: optional "aws"`

              default: aws

            - `account_id: string`

            - `signed_principal: string`

              The AWS-signed ARN of the IAM principal that requested the token.

          - `Azure object`

            Asserting party: the Azure subscription the organization is bound to.

            - `type: optional "azure"`

              default: azure

            - `subscription_id: string`

          - `Gcp object`

            Asserting party: the GCP project the organization is bound to.

            - `type: optional "gcp"`

              default: gcp

            - `project_number: string`

          - `Oidc object`

            Asserting party: a customer-registered OIDC federation issuer.

            - `type: optional "oidc"`

              default: oidc

            - `issuer: optional string or null`

              The federation issuer's URL. Null when the presented credential failed verification.

        - `ip_address: optional string or null`

        - `subject: optional string or null`

          The provider's verified identifier for the caller; its form depends on the provider.

        - `user_agent: optional string or null`

      - `AttestedDeviceActor object`

        An attested mobile device authenticated via Apple App Attest.

        - `type: optional "attested_device_actor"`

          default: attested_device_actor

        - `external_client_id: string`

        - `kid_hash: string`

        - `ip_address: optional string or null`

        - `user_agent: optional string or null`

    - `deleted_all: boolean`

      True when all of the user's marketplace selections were removed in one request.

    - `id: optional string`

      Unique identifier for the activity e.g. 'activity_abcd1234'

    - `created_at: optional string`

      When this activity occurred.

      format: date-time

    - `keys_deleted: optional array of string`

      Withdrawn — never populated. See `keys_deleted_count`.

    - `keys_deleted_count: optional number or null`

      Number of marketplace selections removed.

    - `keys_written: optional array of string`

      Withdrawn — never populated. See `keys_written_count`.

    - `keys_written_count: optional number or null`

      Number of marketplace selections added or whose source changed.

    - `new_value: optional string or null`

      Withdrawn — never populated.

    - `organization_id: optional string or null`

      Organization ID this activity is associated with

    - `organization_uuid: optional string or null`

      Organization UUID where the activity occurred. Null when the activity is not tied to an organization (for example, login and logout events or calls to the Compliance API).

    - `previous_value: optional string or null`

      Withdrawn — never populated.

  - `ClaudeCodeUserMemoryUpdated object`

    A user's synced private Claude Code memory was updated or deleted on Anthropic servers.

    - `type: optional "claude_code_user_memory_updated"`

      default: claude_code_user_memory_updated

    - `actor: APIActor or UserActor or UnauthenticatedUserActor or 9 more`

      - `APIActor object`

        - `type: optional "api_actor"`

          default: api_actor

        - `api_key_id: string`

        - `ip_address: string`

        - `user_agent: string`

      - `UserActor object`

        - `type: optional "user_actor"`

          default: user_actor

        - `email_address: string`

          format: email

        - `ip_address: string`

        - `user_agent: string`

        - `user_id: string`

      - `UnauthenticatedUserActor object`

        - `type: optional "unauthenticated_user_actor"`

          default: unauthenticated_user_actor

        - `ip_address: string`

        - `user_agent: string`

        - `unauthenticated_email_address: optional string or null`

          format: email

      - `AnthropicActor object`

        - `type: optional "anthropic_actor"`

          default: anthropic_actor

        - `email_address: optional string or null`

          format: email

      - `SystemActor object`

        Automated background processing performed by Anthropic systems, acting
        without a user or customer credential.

        - `type: optional "system_actor"`

          default: system_actor

        - `service: optional string or null`

          Name of the automated process that performed the action, when known.

      - `AgentActor object`

        An agent acting under its own identity rather than a user's.

        - `type: optional "agent_actor"`

          default: agent_actor

        - `agent_id: string`

          The agent's ID, such as "cagt_01HX...".

      - `AdminAPIKeyActor object`

        - `type: optional "admin_api_key_actor"`

          default: admin_api_key_actor

        - `admin_api_key_id: string`

        - `ip_address: string`

        - `user_agent: string`

      - `ServiceAccountActor object`

        - `type: optional "service_account_actor"`

          default: service_account_actor

        - `ip_address: string`

        - `service_account_id: string`

        - `user_agent: string`

      - `ScimDirectorySyncActor object`

        - `type: optional "scim_directory_sync_actor"`

          default: scim_directory_sync_actor

        - `directory_id: string`

        - `workos_event_id: string`

        - `idp_connection_type: optional string or null`

      - `FederatedIdentityActor object`

        A federated external workload authenticated via a verified OIDC token.

        Carries the verified issuer, subject, and audience claims from the
        presented JWT.

        - `type: optional "federated_identity_actor"`

          default: federated_identity_actor

        - `issuer: string`

        - `subject: string`

        - `audience: optional array of string`

        - `ip_address: optional string or null`

        - `user_agent: optional string or null`

      - `FederatedActor object`

        An external identity asserted by a trusted provider — a cloud-provider
        gateway or a customer-registered federation issuer — acting without an
        Anthropic-provisioned account or service account.

        - `type: optional "federated_actor"`

          default: federated_actor

        - `provider: Aws or Azure or Gcp or Oidc`

          - `Aws object`

            Asserting party: the AWS account the organization is bound to.

            - `type: optional "aws"`

              default: aws

            - `account_id: string`

            - `signed_principal: string`

              The AWS-signed ARN of the IAM principal that requested the token.

          - `Azure object`

            Asserting party: the Azure subscription the organization is bound to.

            - `type: optional "azure"`

              default: azure

            - `subscription_id: string`

          - `Gcp object`

            Asserting party: the GCP project the organization is bound to.

            - `type: optional "gcp"`

              default: gcp

            - `project_number: string`

          - `Oidc object`

            Asserting party: a customer-registered OIDC federation issuer.

            - `type: optional "oidc"`

              default: oidc

            - `issuer: optional string or null`

              The federation issuer's URL. Null when the presented credential failed verification.

        - `ip_address: optional string or null`

        - `subject: optional string or null`

          The provider's verified identifier for the caller; its form depends on the provider.

        - `user_agent: optional string or null`

      - `AttestedDeviceActor object`

        An attested mobile device authenticated via Apple App Attest.

        - `type: optional "attested_device_actor"`

          default: attested_device_actor

        - `external_client_id: string`

        - `kid_hash: string`

        - `ip_address: optional string or null`

        - `user_agent: optional string or null`

    - `deleted_all: boolean`

      True when the user's entire synced memory for this scope was deleted in one request.

    - `id: optional string`

      Unique identifier for the activity e.g. 'activity_abcd1234'

    - `created_at: optional string`

      When this activity occurred.

      format: date-time

    - `keys_deleted: optional array of string`

      Withdrawn — never populated. See `keys_deleted_count`.

    - `keys_deleted_count: optional number or null`

      Number of memory file paths removed.

    - `keys_written: optional array of string`

      Withdrawn — never populated. See `keys_written_count`.

    - `keys_written_count: optional number or null`

      Number of memory file paths created or updated.

    - `new_checksum: optional string or null`

      Checksum of the user's synced memory after this change.

    - `organization_id: optional string or null`

      Organization ID this activity is associated with

    - `organization_uuid: optional string or null`

      Organization UUID where the activity occurred. Null when the activity is not tied to an organization (for example, login and logout events or calls to the Compliance API).

    - `previous_checksum: optional string or null`

      Checksum of the user's synced memory before this change; null when the store did not exist.

    - `repo: optional string or null`

      Withdrawn — never populated.

  - `ClaudeCodeUserPluginsUpdated object`

    A user's Claude Code plugin selections — which plugins are installed and enabled — were updated on Anthropic servers.

    - `type: optional "claude_code_user_plugins_updated"`

      default: claude_code_user_plugins_updated

    - `actor: APIActor or UserActor or UnauthenticatedUserActor or 9 more`

      - `APIActor object`

        - `type: optional "api_actor"`

          default: api_actor

        - `api_key_id: string`

        - `ip_address: string`

        - `user_agent: string`

      - `UserActor object`

        - `type: optional "user_actor"`

          default: user_actor

        - `email_address: string`

          format: email

        - `ip_address: string`

        - `user_agent: string`

        - `user_id: string`

      - `UnauthenticatedUserActor object`

        - `type: optional "unauthenticated_user_actor"`

          default: unauthenticated_user_actor

        - `ip_address: string`

        - `user_agent: string`

        - `unauthenticated_email_address: optional string or null`

          format: email

      - `AnthropicActor object`

        - `type: optional "anthropic_actor"`

          default: anthropic_actor

        - `email_address: optional string or null`

          format: email

      - `SystemActor object`

        Automated background processing performed by Anthropic systems, acting
        without a user or customer credential.

        - `type: optional "system_actor"`

          default: system_actor

        - `service: optional string or null`

          Name of the automated process that performed the action, when known.

      - `AgentActor object`

        An agent acting under its own identity rather than a user's.

        - `type: optional "agent_actor"`

          default: agent_actor

        - `agent_id: string`

          The agent's ID, such as "cagt_01HX...".

      - `AdminAPIKeyActor object`

        - `type: optional "admin_api_key_actor"`

          default: admin_api_key_actor

        - `admin_api_key_id: string`

        - `ip_address: string`

        - `user_agent: string`

      - `ServiceAccountActor object`

        - `type: optional "service_account_actor"`

          default: service_account_actor

        - `ip_address: string`

        - `service_account_id: string`

        - `user_agent: string`

      - `ScimDirectorySyncActor object`

        - `type: optional "scim_directory_sync_actor"`

          default: scim_directory_sync_actor

        - `directory_id: string`

        - `workos_event_id: string`

        - `idp_connection_type: optional string or null`

      - `FederatedIdentityActor object`

        A federated external workload authenticated via a verified OIDC token.

        Carries the verified issuer, subject, and audience claims from the
        presented JWT.

        - `type: optional "federated_identity_actor"`

          default: federated_identity_actor

        - `issuer: string`

        - `subject: string`

        - `audience: optional array of string`

        - `ip_address: optional string or null`

        - `user_agent: optional string or null`

      - `FederatedActor object`

        An external identity asserted by a trusted provider — a cloud-provider
        gateway or a customer-registered federation issuer — acting without an
        Anthropic-provisioned account or service account.

        - `type: optional "federated_actor"`

          default: federated_actor

        - `provider: Aws or Azure or Gcp or Oidc`

          - `Aws object`

            Asserting party: the AWS account the organization is bound to.

            - `type: optional "aws"`

              default: aws

            - `account_id: string`

            - `signed_principal: string`

              The AWS-signed ARN of the IAM principal that requested the token.

          - `Azure object`

            Asserting party: the Azure subscription the organization is bound to.

            - `type: optional "azure"`

              default: azure

            - `subscription_id: string`

          - `Gcp object`

            Asserting party: the GCP project the organization is bound to.

            - `type: optional "gcp"`

              default: gcp

            - `project_number: string`

          - `Oidc object`

            Asserting party: a customer-registered OIDC federation issuer.

            - `type: optional "oidc"`

              default: oidc

            - `issuer: optional string or null`

              The federation issuer's URL. Null when the presented credential failed verification.

        - `ip_address: optional string or null`

        - `subject: optional string or null`

          The provider's verified identifier for the caller; its form depends on the provider.

        - `user_agent: optional string or null`

      - `AttestedDeviceActor object`

        An attested mobile device authenticated via Apple App Attest.

        - `type: optional "attested_device_actor"`

          default: attested_device_actor

        - `external_client_id: string`

        - `kid_hash: string`

        - `ip_address: optional string or null`

        - `user_agent: optional string or null`

    - `deleted_all: boolean`

      True when all of the user's plugin selections were removed in one request.

    - `id: optional string`

      Unique identifier for the activity e.g. 'activity_abcd1234'

    - `created_at: optional string`

      When this activity occurred.

      format: date-time

    - `keys_deleted: optional array of string`

      Withdrawn — never populated. See `keys_deleted_count`.

    - `keys_deleted_count: optional number or null`

      Number of plugin selections removed.

    - `keys_written: optional array of string`

      Withdrawn — never populated. See `keys_written_count`.

    - `keys_written_count: optional number or null`

      Number of plugin selections added or whose enabled state changed.

    - `new_value: optional string or null`

      The targeted plugin's new enabled state, when a single plugin's state changed.

    - `organization_id: optional string or null`

      Organization ID this activity is associated with

    - `organization_uuid: optional string or null`

      Organization UUID where the activity occurred. Null when the activity is not tied to an organization (for example, login and logout events or calls to the Compliance API).

    - `previous_value: optional string or null`

      The targeted plugin's previous enabled state, when a single plugin's state changed; null when the plugin did not previously exist or multiple plugins changed.

  - `ClaudeCodeUserSettingsUpdated object`

    A user's synced Claude Code settings were updated or deleted on Anthropic servers.

    - `type: optional "claude_code_user_settings_updated"`

      default: claude_code_user_settings_updated

    - `actor: APIActor or UserActor or UnauthenticatedUserActor or 9 more`

      - `APIActor object`

        - `type: optional "api_actor"`

          default: api_actor

        - `api_key_id: string`

        - `ip_address: string`

        - `user_agent: string`

      - `UserActor object`

        - `type: optional "user_actor"`

          default: user_actor

        - `email_address: string`

          format: email

        - `ip_address: string`

        - `user_agent: string`

        - `user_id: string`

      - `UnauthenticatedUserActor object`

        - `type: optional "unauthenticated_user_actor"`

          default: unauthenticated_user_actor

        - `ip_address: string`

        - `user_agent: string`

        - `unauthenticated_email_address: optional string or null`

          format: email

      - `AnthropicActor object`

        - `type: optional "anthropic_actor"`

          default: anthropic_actor

        - `email_address: optional string or null`

          format: email

      - `SystemActor object`

        Automated background processing performed by Anthropic systems, acting
        without a user or customer credential.

        - `type: optional "system_actor"`

          default: system_actor

        - `service: optional string or null`

          Name of the automated process that performed the action, when known.

      - `AgentActor object`

        An agent acting under its own identity rather than a user's.

        - `type: optional "agent_actor"`

          default: agent_actor

        - `agent_id: string`

          The agent's ID, such as "cagt_01HX...".

      - `AdminAPIKeyActor object`

        - `type: optional "admin_api_key_actor"`

          default: admin_api_key_actor

        - `admin_api_key_id: string`

        - `ip_address: string`

        - `user_agent: string`

      - `ServiceAccountActor object`

        - `type: optional "service_account_actor"`

          default: service_account_actor

        - `ip_address: string`

        - `service_account_id: string`

        - `user_agent: string`

      - `ScimDirectorySyncActor object`

        - `type: optional "scim_directory_sync_actor"`

          default: scim_directory_sync_actor

        - `directory_id: string`

        - `workos_event_id: string`

        - `idp_connection_type: optional string or null`

      - `FederatedIdentityActor object`

        A federated external workload authenticated via a verified OIDC token.

        Carries the verified issuer, subject, and audience claims from the
        presented JWT.

        - `type: optional "federated_identity_actor"`

          default: federated_identity_actor

        - `issuer: string`

        - `subject: string`

        - `audience: optional array of string`

        - `ip_address: optional string or null`

        - `user_agent: optional string or null`

      - `FederatedActor object`

        An external identity asserted by a trusted provider — a cloud-provider
        gateway or a customer-registered federation issuer — acting without an
        Anthropic-provisioned account or service account.

        - `type: optional "federated_actor"`

          default: federated_actor

        - `provider: Aws or Azure or Gcp or Oidc`

          - `Aws object`

            Asserting party: the AWS account the organization is bound to.

            - `type: optional "aws"`

              default: aws

            - `account_id: string`

            - `signed_principal: string`

              The AWS-signed ARN of the IAM principal that requested the token.

          - `Azure object`

            Asserting party: the Azure subscription the organization is bound to.

            - `type: optional "azure"`

              default: azure

            - `subscription_id: string`

          - `Gcp object`

            Asserting party: the GCP project the organization is bound to.

            - `type: optional "gcp"`

              default: gcp

            - `project_number: string`

          - `Oidc object`

            Asserting party: a customer-registered OIDC federation issuer.

            - `type: optional "oidc"`

              default: oidc

            - `issuer: optional string or null`

              The federation issuer's URL. Null when the presented credential failed verification.

        - `ip_address: optional string or null`

        - `subject: optional string or null`

          The provider's verified identifier for the caller; its form depends on the provider.

        - `user_agent: optional string or null`

      - `AttestedDeviceActor object`

        An attested mobile device authenticated via Apple App Attest.

        - `type: optional "attested_device_actor"`

          default: attested_device_actor

        - `external_client_id: string`

        - `kid_hash: string`

        - `ip_address: optional string or null`

        - `user_agent: optional string or null`

    - `deleted_all: boolean`

      True when the user's entire synced settings store was deleted in one request.

    - `id: optional string`

      Unique identifier for the activity e.g. 'activity_abcd1234'

    - `created_at: optional string`

      When this activity occurred.

      format: date-time

    - `keys_deleted: optional array of string`

      Withdrawn — never populated. See `keys_deleted_count`.

    - `keys_deleted_count: optional number or null`

      Number of settings entries removed.

    - `keys_written: optional array of string`

      Withdrawn — never populated. See `keys_written_count`.

    - `keys_written_count: optional number or null`

      Number of settings entries created or updated.

    - `new_checksum: optional string or null`

      Checksum of the user's synced settings after this change.

    - `organization_id: optional string or null`

      Organization ID this activity is associated with

    - `organization_uuid: optional string or null`

      Organization UUID where the activity occurred. Null when the activity is not tied to an organization (for example, login and logout events or calls to the Compliance API).

    - `previous_checksum: optional string or null`

      Checksum of the user's synced settings before this change; null when the store did not exist.

  - `ClaudeDesktopDeploymentConfigurationUpdated object`

    An administrator created or replaced the organization's Claude Desktop deployment configuration, which tells members' desktop apps which inference provider to use and which desktop policies apply; the event records the resulting provider, status and version, which endpoint settings changed and the host names they pointed at before and after, which settings that run or read something on members' machines changed, and which non-URL provider / project / account / client settings changed -- not the configuration content.

    - `type: optional "claude_desktop_deployment_configuration_updated"`

      default: claude_desktop_deployment_configuration_updated

    - `actor: APIActor or UserActor or UnauthenticatedUserActor or 9 more`

      - `APIActor object`

        - `type: optional "api_actor"`

          default: api_actor

        - `api_key_id: string`

        - `ip_address: string`

        - `user_agent: string`

      - `UserActor object`

        - `type: optional "user_actor"`

          default: user_actor

        - `email_address: string`

          format: email

        - `ip_address: string`

        - `user_agent: string`

        - `user_id: string`

      - `UnauthenticatedUserActor object`

        - `type: optional "unauthenticated_user_actor"`

          default: unauthenticated_user_actor

        - `ip_address: string`

        - `user_agent: string`

        - `unauthenticated_email_address: optional string or null`

          format: email

      - `AnthropicActor object`

        - `type: optional "anthropic_actor"`

          default: anthropic_actor

        - `email_address: optional string or null`

          format: email

      - `SystemActor object`

        Automated background processing performed by Anthropic systems, acting
        without a user or customer credential.

        - `type: optional "system_actor"`

          default: system_actor

        - `service: optional string or null`

          Name of the automated process that performed the action, when known.

      - `AgentActor object`

        An agent acting under its own identity rather than a user's.

        - `type: optional "agent_actor"`

          default: agent_actor

        - `agent_id: string`

          The agent's ID, such as "cagt_01HX...".

      - `AdminAPIKeyActor object`

        - `type: optional "admin_api_key_actor"`

          default: admin_api_key_actor

        - `admin_api_key_id: string`

        - `ip_address: string`

        - `user_agent: string`

      - `ServiceAccountActor object`

        - `type: optional "service_account_actor"`

          default: service_account_actor

        - `ip_address: string`

        - `service_account_id: string`

        - `user_agent: string`

      - `ScimDirectorySyncActor object`

        - `type: optional "scim_directory_sync_actor"`

          default: scim_directory_sync_actor

        - `directory_id: string`

        - `workos_event_id: string`

        - `idp_connection_type: optional string or null`

      - `FederatedIdentityActor object`

        A federated external workload authenticated via a verified OIDC token.

        Carries the verified issuer, subject, and audience claims from the
        presented JWT.

        - `type: optional "federated_identity_actor"`

          default: federated_identity_actor

        - `issuer: string`

        - `subject: string`

        - `audience: optional array of string`

        - `ip_address: optional string or null`

        - `user_agent: optional string or null`

      - `FederatedActor object`

        An external identity asserted by a trusted provider — a cloud-provider
        gateway or a customer-registered federation issuer — acting without an
        Anthropic-provisioned account or service account.

        - `type: optional "federated_actor"`

          default: federated_actor

        - `provider: Aws or Azure or Gcp or Oidc`

          - `Aws object`

            Asserting party: the AWS account the organization is bound to.

            - `type: optional "aws"`

              default: aws

            - `account_id: string`

            - `signed_principal: string`

              The AWS-signed ARN of the IAM principal that requested the token.

          - `Azure object`

            Asserting party: the Azure subscription the organization is bound to.

            - `type: optional "azure"`

              default: azure

            - `subscription_id: string`

          - `Gcp object`

            Asserting party: the GCP project the organization is bound to.

            - `type: optional "gcp"`

              default: gcp

            - `project_number: string`

          - `Oidc object`

            Asserting party: a customer-registered OIDC federation issuer.

            - `type: optional "oidc"`

              default: oidc

            - `issuer: optional string or null`

              The federation issuer's URL. Null when the presented credential failed verification.

        - `ip_address: optional string or null`

        - `subject: optional string or null`

          The provider's verified identifier for the caller; its form depends on the provider.

        - `user_agent: optional string or null`

      - `AttestedDeviceActor object`

        An attested mobile device authenticated via Apple App Attest.

        - `type: optional "attested_device_actor"`

          default: attested_device_actor

        - `external_client_id: string`

        - `kid_hash: string`

        - `ip_address: optional string or null`

        - `user_agent: optional string or null`

    - `provider: "bedrock" or "foundry" or "gateway" or 3 more`

      The inference provider the configuration selects after the update.

      - `"bedrock"`

      - `"foundry"`

      - `"gateway"`

      - `"mantle"`

      - `"unspecified"`

      - `"vertex"`

    - `status: "active" or "disabled" or "unspecified"`

      Whether the configuration is active (delivered to members' desktop apps) or disabled after the update.

      - `"active"`

      - `"disabled"`

      - `"unspecified"`

    - `version: number`

      The configuration's version number after the update. It starts at 1 and increases by one each time the content or status changes.

    - `id: optional string`

      Unique identifier for the activity e.g. 'activity_abcd1234'

    - `created_at: optional string`

      When this activity occurred.

      format: date-time

    - `endpoint_changes: optional array of object`

      The endpoint settings -- inference endpoint, identity provider endpoints, telemetry collector, managed MCP servers, banner links (organization-wide and per group) -- whose value the update added, changed or removed, by setting path, each with the host it pointed at before and after. On the configuration's first version this lists every endpoint setting it states. Host lists that are not URLs are not endpoint entries: the workspace egress allowlist is reported under local_execution_settings_changed, extra sign-in redirect referrer hosts are not reported.

      - `host: string`

        The host the setting points at after the update, in the same form. Empty when the update removed the setting, or when its value has no recognisable host name. Equal to previous_host when another part of the URL (such as a tenant path) changed.

      - `previous_host: string`

        The host the setting pointed at before the update: a lower-case host name or IP literal, with the port when it is not 443 -- never a path or query string. Empty when the setting was not set before the update, or when its stored value has no recognisable host name.

      - `setting: string`

        The setting, by path: "inference.baseUrl", "inference.credential.ssoStartUrl", "inference.credential.oidc.issuer", ".authorizationUrl", ".tokenUrl" or ".resource", "otlp.endpoint", "banner.linkUrl", "mcp.managedServers["<server name>"].url" or "group_settings["<group id>"].banner.linkUrl" (a list element is named in brackets by its JSON-quoted name).

    - `identity_settings_changed: optional array of string`

      The settings that are not URLs but decide whose provider, project, account, tenant or client members' desktop apps use -- the provider itself ("inference.provider"), its region, the Vertex AI project, the Azure AI Foundry resource and tenant, the Bedrock sign-in account, role and region, the credential kind, the AWS region handed to a credential helper program, and the OAuth / OIDC / workforce client ids, audience and billing project; and, outside the inference settings, which preset a managed MCP server is, its search provider, tenant, client, cloud and scope ("mcp.managedServers["<server name>"].tenantId") and the claude.ai import client id ("claudeAiImport.oauthClientId") -- whose value the update added, changed or removed, given by setting path; the values themselves are never included. On the configuration's first version this lists every such setting it states.

    - `local_execution_settings_changed: optional array of string`

      The settings naming something on members' machines -- a credential helper program, a local MCP server's command, arguments or environment helper, a headers helper, a cloud SDK directory, file, CLI or named profile --, deciding what may run there without asking or where it may connect -- a managed server's tool permissions and sign-in mode, the local-server and always-allow switches, extension loading and signing, auto mode, the disabled built-in tools, the workspace egress allowlist -- or deciding which managed servers a group's members are given ("group_settings["<group id>"].mcp.managedServers", and "group_settings.entries" for the groups' priority order), whose value the update added, changed or removed, given by setting path, e.g. "inference.credential.command", "mcp.localStdioEnabled" or "mcp.managedServers["<server name>"].toolPolicy", organization-wide and per group; the values themselves are never included. On the configuration's first version this lists every such setting it states.

    - `organization_id: optional string or null`

      Organization ID this activity is associated with

    - `organization_uuid: optional string or null`

      Organization UUID where the activity occurred. Null when the activity is not tied to an organization (for example, login and logout events or calls to the Compliance API).

  - `ClaudeDirectoryCaseCreated object`

    A member of the organization opened a case in the Claude directory, such as a request for Verified status or an appeal of a directory decision.

    - `type: optional "claude_directory_case_created"`

      default: claude_directory_case_created

    - `actor: APIActor or UserActor or UnauthenticatedUserActor or 9 more`

      - `APIActor object`

        - `type: optional "api_actor"`

          default: api_actor

        - `api_key_id: string`

        - `ip_address: string`

        - `user_agent: string`

      - `UserActor object`

        - `type: optional "user_actor"`

          default: user_actor

        - `email_address: string`

          format: email

        - `ip_address: string`

        - `user_agent: string`

        - `user_id: string`

      - `UnauthenticatedUserActor object`

        - `type: optional "unauthenticated_user_actor"`

          default: unauthenticated_user_actor

        - `ip_address: string`

        - `user_agent: string`

        - `unauthenticated_email_address: optional string or null`

          format: email

      - `AnthropicActor object`

        - `type: optional "anthropic_actor"`

          default: anthropic_actor

        - `email_address: optional string or null`

          format: email

      - `SystemActor object`

        Automated background processing performed by Anthropic systems, acting
        without a user or customer credential.

        - `type: optional "system_actor"`

          default: system_actor

        - `service: optional string or null`

          Name of the automated process that performed the action, when known.

      - `AgentActor object`

        An agent acting under its own identity rather than a user's.

        - `type: optional "agent_actor"`

          default: agent_actor

        - `agent_id: string`

          The agent's ID, such as "cagt_01HX...".

      - `AdminAPIKeyActor object`

        - `type: optional "admin_api_key_actor"`

          default: admin_api_key_actor

        - `admin_api_key_id: string`

        - `ip_address: string`

        - `user_agent: string`

      - `ServiceAccountActor object`

        - `type: optional "service_account_actor"`

          default: service_account_actor

        - `ip_address: string`

        - `service_account_id: string`

        - `user_agent: string`

      - `ScimDirectorySyncActor object`

        - `type: optional "scim_directory_sync_actor"`

          default: scim_directory_sync_actor

        - `directory_id: string`

        - `workos_event_id: string`

        - `idp_connection_type: optional string or null`

      - `FederatedIdentityActor object`

        A federated external workload authenticated via a verified OIDC token.

        Carries the verified issuer, subject, and audience claims from the
        presented JWT.

        - `type: optional "federated_identity_actor"`

          default: federated_identity_actor

        - `issuer: string`

        - `subject: string`

        - `audience: optional array of string`

        - `ip_address: optional string or null`

        - `user_agent: optional string or null`

      - `FederatedActor object`

        An external identity asserted by a trusted provider — a cloud-provider
        gateway or a customer-registered federation issuer — acting without an
        Anthropic-provisioned account or service account.

        - `type: optional "federated_actor"`

          default: federated_actor

        - `provider: Aws or Azure or Gcp or Oidc`

          - `Aws object`

            Asserting party: the AWS account the organization is bound to.

            - `type: optional "aws"`

              default: aws

            - `account_id: string`

            - `signed_principal: string`

              The AWS-signed ARN of the IAM principal that requested the token.

          - `Azure object`

            Asserting party: the Azure subscription the organization is bound to.

            - `type: optional "azure"`

              default: azure

            - `subscription_id: string`

          - `Gcp object`

            Asserting party: the GCP project the organization is bound to.

            - `type: optional "gcp"`

              default: gcp

            - `project_number: string`

          - `Oidc object`

            Asserting party: a customer-registered OIDC federation issuer.

            - `type: optional "oidc"`

              default: oidc

            - `issuer: optional string or null`

              The federation issuer's URL. Null when the presented credential failed verification.

        - `ip_address: optional string or null`

        - `subject: optional string or null`

          The provider's verified identifier for the caller; its form depends on the provider.

        - `user_agent: optional string or null`

      - `AttestedDeviceActor object`

        An attested mobile device authenticated via Apple App Attest.

        - `type: optional "attested_device_actor"`

          default: attested_device_actor

        - `external_client_id: string`

        - `kid_hash: string`

        - `ip_address: optional string or null`

        - `user_agent: optional string or null`

    - `case_id: string`

      The case that was opened, e.g. "dcas_01HX...".

    - `case_type: "appeal" or "oauth_app_review" or "unspecified" or 2 more`

      What the case asks for.

      - `"appeal"`

      - `"oauth_app_review"`

      - `"unspecified"`

      - `"upload_hosts_request"`

      - `"verified_request"`

    - `id: optional string`

      Unique identifier for the activity e.g. 'activity_abcd1234'

    - `created_at: optional string`

      When this activity occurred.

      format: date-time

    - `organization_id: optional string or null`

      Organization ID this activity is associated with

    - `organization_uuid: optional string or null`

      Organization UUID where the activity occurred. Null when the activity is not tied to an organization (for example, login and logout events or calls to the Compliance API).

  - `ClaudeDirectoryCaseReplied object`

    A member of the organization replied to one of the organization's open cases in the Claude directory.

    - `type: optional "claude_directory_case_replied"`

      default: claude_directory_case_replied

    - `actor: APIActor or UserActor or UnauthenticatedUserActor or 9 more`

      - `APIActor object`

        - `type: optional "api_actor"`

          default: api_actor

        - `api_key_id: string`

        - `ip_address: string`

        - `user_agent: string`

      - `UserActor object`

        - `type: optional "user_actor"`

          default: user_actor

        - `email_address: string`

          format: email

        - `ip_address: string`

        - `user_agent: string`

        - `user_id: string`

      - `UnauthenticatedUserActor object`

        - `type: optional "unauthenticated_user_actor"`

          default: unauthenticated_user_actor

        - `ip_address: string`

        - `user_agent: string`

        - `unauthenticated_email_address: optional string or null`

          format: email

      - `AnthropicActor object`

        - `type: optional "anthropic_actor"`

          default: anthropic_actor

        - `email_address: optional string or null`

          format: email

      - `SystemActor object`

        Automated background processing performed by Anthropic systems, acting
        without a user or customer credential.

        - `type: optional "system_actor"`

          default: system_actor

        - `service: optional string or null`

          Name of the automated process that performed the action, when known.

      - `AgentActor object`

        An agent acting under its own identity rather than a user's.

        - `type: optional "agent_actor"`

          default: agent_actor

        - `agent_id: string`

          The agent's ID, such as "cagt_01HX...".

      - `AdminAPIKeyActor object`

        - `type: optional "admin_api_key_actor"`

          default: admin_api_key_actor

        - `admin_api_key_id: string`

        - `ip_address: string`

        - `user_agent: string`

      - `ServiceAccountActor object`

        - `type: optional "service_account_actor"`

          default: service_account_actor

        - `ip_address: string`

        - `service_account_id: string`

        - `user_agent: string`

      - `ScimDirectorySyncActor object`

        - `type: optional "scim_directory_sync_actor"`

          default: scim_directory_sync_actor

        - `directory_id: string`

        - `workos_event_id: string`

        - `idp_connection_type: optional string or null`

      - `FederatedIdentityActor object`

        A federated external workload authenticated via a verified OIDC token.

        Carries the verified issuer, subject, and audience claims from the
        presented JWT.

        - `type: optional "federated_identity_actor"`

          default: federated_identity_actor

        - `issuer: string`

        - `subject: string`

        - `audience: optional array of string`

        - `ip_address: optional string or null`

        - `user_agent: optional string or null`

      - `FederatedActor object`

        An external identity asserted by a trusted provider — a cloud-provider
        gateway or a customer-registered federation issuer — acting without an
        Anthropic-provisioned account or service account.

        - `type: optional "federated_actor"`

          default: federated_actor

        - `provider: Aws or Azure or Gcp or Oidc`

          - `Aws object`

            Asserting party: the AWS account the organization is bound to.

            - `type: optional "aws"`

              default: aws

            - `account_id: string`

            - `signed_principal: string`

              The AWS-signed ARN of the IAM principal that requested the token.

          - `Azure object`

            Asserting party: the Azure subscription the organization is bound to.

            - `type: optional "azure"`

              default: azure

            - `subscription_id: string`

          - `Gcp object`

            Asserting party: the GCP project the organization is bound to.

            - `type: optional "gcp"`

              default: gcp

            - `project_number: string`

          - `Oidc object`

            Asserting party: a customer-registered OIDC federation issuer.

            - `type: optional "oidc"`

              default: oidc

            - `issuer: optional string or null`

              The federation issuer's URL. Null when the presented credential failed verification.

        - `ip_address: optional string or null`

        - `subject: optional string or null`

          The provider's verified identifier for the caller; its form depends on the provider.

        - `user_agent: optional string or null`

      - `AttestedDeviceActor object`

        An attested mobile device authenticated via Apple App Attest.

        - `type: optional "attested_device_actor"`

          default: attested_device_actor

        - `external_client_id: string`

        - `kid_hash: string`

        - `ip_address: optional string or null`

        - `user_agent: optional string or null`

    - `case_id: string`

      The case that was replied to, e.g. "dcas_01HX...".

    - `case_type: "appeal" or "unspecified" or "upload_hosts_request" or "verified_request"`

      What the case asks for.

      - `"appeal"`

      - `"unspecified"`

      - `"upload_hosts_request"`

      - `"verified_request"`

    - `id: optional string`

      Unique identifier for the activity e.g. 'activity_abcd1234'

    - `created_at: optional string`

      When this activity occurred.

      format: date-time

    - `organization_id: optional string or null`

      Organization ID this activity is associated with

    - `organization_uuid: optional string or null`

      Organization UUID where the activity occurred. Null when the activity is not tied to an organization (for example, login and logout events or calls to the Compliance API).

  - `ClaudeDirectoryDomainAdded object`

    An organization added a domain name it intends to prove it controls; this is separate from the organization's email domains.

    - `type: optional "claude_directory_domain_added"`

      default: claude_directory_domain_added

    - `actor: APIActor or UserActor or UnauthenticatedUserActor or 9 more`

      - `APIActor object`

        - `type: optional "api_actor"`

          default: api_actor

        - `api_key_id: string`

        - `ip_address: string`

        - `user_agent: string`

      - `UserActor object`

        - `type: optional "user_actor"`

          default: user_actor

        - `email_address: string`

          format: email

        - `ip_address: string`

        - `user_agent: string`

        - `user_id: string`

      - `UnauthenticatedUserActor object`

        - `type: optional "unauthenticated_user_actor"`

          default: unauthenticated_user_actor

        - `ip_address: string`

        - `user_agent: string`

        - `unauthenticated_email_address: optional string or null`

          format: email

      - `AnthropicActor object`

        - `type: optional "anthropic_actor"`

          default: anthropic_actor

        - `email_address: optional string or null`

          format: email

      - `SystemActor object`

        Automated background processing performed by Anthropic systems, acting
        without a user or customer credential.

        - `type: optional "system_actor"`

          default: system_actor

        - `service: optional string or null`

          Name of the automated process that performed the action, when known.

      - `AgentActor object`

        An agent acting under its own identity rather than a user's.

        - `type: optional "agent_actor"`

          default: agent_actor

        - `agent_id: string`

          The agent's ID, such as "cagt_01HX...".

      - `AdminAPIKeyActor object`

        - `type: optional "admin_api_key_actor"`

          default: admin_api_key_actor

        - `admin_api_key_id: string`

        - `ip_address: string`

        - `user_agent: string`

      - `ServiceAccountActor object`

        - `type: optional "service_account_actor"`

          default: service_account_actor

        - `ip_address: string`

        - `service_account_id: string`

        - `user_agent: string`

      - `ScimDirectorySyncActor object`

        - `type: optional "scim_directory_sync_actor"`

          default: scim_directory_sync_actor

        - `directory_id: string`

        - `workos_event_id: string`

        - `idp_connection_type: optional string or null`

      - `FederatedIdentityActor object`

        A federated external workload authenticated via a verified OIDC token.

        Carries the verified issuer, subject, and audience claims from the
        presented JWT.

        - `type: optional "federated_identity_actor"`

          default: federated_identity_actor

        - `issuer: string`

        - `subject: string`

        - `audience: optional array of string`

        - `ip_address: optional string or null`

        - `user_agent: optional string or null`

      - `FederatedActor object`

        An external identity asserted by a trusted provider — a cloud-provider
        gateway or a customer-registered federation issuer — acting without an
        Anthropic-provisioned account or service account.

        - `type: optional "federated_actor"`

          default: federated_actor

        - `provider: Aws or Azure or Gcp or Oidc`

          - `Aws object`

            Asserting party: the AWS account the organization is bound to.

            - `type: optional "aws"`

              default: aws

            - `account_id: string`

            - `signed_principal: string`

              The AWS-signed ARN of the IAM principal that requested the token.

          - `Azure object`

            Asserting party: the Azure subscription the organization is bound to.

            - `type: optional "azure"`

              default: azure

            - `subscription_id: string`

          - `Gcp object`

            Asserting party: the GCP project the organization is bound to.

            - `type: optional "gcp"`

              default: gcp

            - `project_number: string`

          - `Oidc object`

            Asserting party: a customer-registered OIDC federation issuer.

            - `type: optional "oidc"`

              default: oidc

            - `issuer: optional string or null`

              The federation issuer's URL. Null when the presented credential failed verification.

        - `ip_address: optional string or null`

        - `subject: optional string or null`

          The provider's verified identifier for the caller; its form depends on the provider.

        - `user_agent: optional string or null`

      - `AttestedDeviceActor object`

        An attested mobile device authenticated via Apple App Attest.

        - `type: optional "attested_device_actor"`

          default: attested_device_actor

        - `external_client_id: string`

        - `kid_hash: string`

        - `ip_address: optional string or null`

        - `user_agent: optional string or null`

    - `domain: string`

      The domain name that was added, e.g. "example.com".

    - `id: optional string`

      Unique identifier for the activity e.g. 'activity_abcd1234'

    - `created_at: optional string`

      When this activity occurred.

      format: date-time

    - `organization_id: optional string or null`

      Organization ID this activity is associated with

    - `organization_uuid: optional string or null`

      Organization UUID where the activity occurred. Null when the activity is not tied to an organization (for example, login and logout events or calls to the Compliance API).

  - `ClaudeDirectoryDomainChecked object`

    A check was made of whether an organization controls a domain name it added; this is separate from the organization's email domains.

    - `type: optional "claude_directory_domain_checked"`

      default: claude_directory_domain_checked

    - `actor: APIActor or UserActor or UnauthenticatedUserActor or 9 more`

      - `APIActor object`

        - `type: optional "api_actor"`

          default: api_actor

        - `api_key_id: string`

        - `ip_address: string`

        - `user_agent: string`

      - `UserActor object`

        - `type: optional "user_actor"`

          default: user_actor

        - `email_address: string`

          format: email

        - `ip_address: string`

        - `user_agent: string`

        - `user_id: string`

      - `UnauthenticatedUserActor object`

        - `type: optional "unauthenticated_user_actor"`

          default: unauthenticated_user_actor

        - `ip_address: string`

        - `user_agent: string`

        - `unauthenticated_email_address: optional string or null`

          format: email

      - `AnthropicActor object`

        - `type: optional "anthropic_actor"`

          default: anthropic_actor

        - `email_address: optional string or null`

          format: email

      - `SystemActor object`

        Automated background processing performed by Anthropic systems, acting
        without a user or customer credential.

        - `type: optional "system_actor"`

          default: system_actor

        - `service: optional string or null`

          Name of the automated process that performed the action, when known.

      - `AgentActor object`

        An agent acting under its own identity rather than a user's.

        - `type: optional "agent_actor"`

          default: agent_actor

        - `agent_id: string`

          The agent's ID, such as "cagt_01HX...".

      - `AdminAPIKeyActor object`

        - `type: optional "admin_api_key_actor"`

          default: admin_api_key_actor

        - `admin_api_key_id: string`

        - `ip_address: string`

        - `user_agent: string`

      - `ServiceAccountActor object`

        - `type: optional "service_account_actor"`

          default: service_account_actor

        - `ip_address: string`

        - `service_account_id: string`

        - `user_agent: string`

      - `ScimDirectorySyncActor object`

        - `type: optional "scim_directory_sync_actor"`

          default: scim_directory_sync_actor

        - `directory_id: string`

        - `workos_event_id: string`

        - `idp_connection_type: optional string or null`

      - `FederatedIdentityActor object`

        A federated external workload authenticated via a verified OIDC token.

        Carries the verified issuer, subject, and audience claims from the
        presented JWT.

        - `type: optional "federated_identity_actor"`

          default: federated_identity_actor

        - `issuer: string`

        - `subject: string`

        - `audience: optional array of string`

        - `ip_address: optional string or null`

        - `user_agent: optional string or null`

      - `FederatedActor object`

        An external identity asserted by a trusted provider — a cloud-provider
        gateway or a customer-registered federation issuer — acting without an
        Anthropic-provisioned account or service account.

        - `type: optional "federated_actor"`

          default: federated_actor

        - `provider: Aws or Azure or Gcp or Oidc`

          - `Aws object`

            Asserting party: the AWS account the organization is bound to.

            - `type: optional "aws"`

              default: aws

            - `account_id: string`

            - `signed_principal: string`

              The AWS-signed ARN of the IAM principal that requested the token.

          - `Azure object`

            Asserting party: the Azure subscription the organization is bound to.

            - `type: optional "azure"`

              default: azure

            - `subscription_id: string`

          - `Gcp object`

            Asserting party: the GCP project the organization is bound to.

            - `type: optional "gcp"`

              default: gcp

            - `project_number: string`

          - `Oidc object`

            Asserting party: a customer-registered OIDC federation issuer.

            - `type: optional "oidc"`

              default: oidc

            - `issuer: optional string or null`

              The federation issuer's URL. Null when the presented credential failed verification.

        - `ip_address: optional string or null`

        - `subject: optional string or null`

          The provider's verified identifier for the caller; its form depends on the provider.

        - `user_agent: optional string or null`

      - `AttestedDeviceActor object`

        An attested mobile device authenticated via Apple App Attest.

        - `type: optional "attested_device_actor"`

          default: attested_device_actor

        - `external_client_id: string`

        - `kid_hash: string`

        - `ip_address: optional string or null`

        - `user_agent: optional string or null`

    - `domain: string`

      The domain name that was checked, e.g. "example.com".

    - `method: "dns_txt" or "unspecified"`

      How the domain name was checked. `dns_txt`: by looking for a DNS TXT record for the domain name.

      - `"dns_txt"`

      - `"unspecified"`

    - `result: "could_not_check" or "not_proven" or "proven" or "unspecified"`

      What the check found. `proven`: the DNS TXT record that proves control was found. `not_proven`: the check got a usable answer from the domain's DNS, and that record was not in it. `could_not_check`: the check got no usable answer from the domain's DNS; this says nothing about who controls the domain name.

      - `"could_not_check"`

      - `"not_proven"`

      - `"proven"`

      - `"unspecified"`

    - `id: optional string`

      Unique identifier for the activity e.g. 'activity_abcd1234'

    - `created_at: optional string`

      When this activity occurred.

      format: date-time

    - `organization_id: optional string or null`

      Organization ID this activity is associated with

    - `organization_uuid: optional string or null`

      Organization UUID where the activity occurred. Null when the activity is not tied to an organization (for example, login and logout events or calls to the Compliance API).

    - `proven_after_check: optional boolean or null`

      Whether the domain name is proven after this check. This can differ from `result`: a domain name that an earlier check proved can stay proven when this check does not find the proof.

  - `ClaudeDirectoryDomainRemoved object`

    An organization removed a domain name it had added; this is separate from the organization's email domains. Also recorded when an organization adds again a domain name that it did not prove in the time allowed: the name is removed and added anew, so a `claude_directory_domain_added` record for the same name is created just after this one.

    - `type: optional "claude_directory_domain_removed"`

      default: claude_directory_domain_removed

    - `actor: APIActor or UserActor or UnauthenticatedUserActor or 9 more`

      - `APIActor object`

        - `type: optional "api_actor"`

          default: api_actor

        - `api_key_id: string`

        - `ip_address: string`

        - `user_agent: string`

      - `UserActor object`

        - `type: optional "user_actor"`

          default: user_actor

        - `email_address: string`

          format: email

        - `ip_address: string`

        - `user_agent: string`

        - `user_id: string`

      - `UnauthenticatedUserActor object`

        - `type: optional "unauthenticated_user_actor"`

          default: unauthenticated_user_actor

        - `ip_address: string`

        - `user_agent: string`

        - `unauthenticated_email_address: optional string or null`

          format: email

      - `AnthropicActor object`

        - `type: optional "anthropic_actor"`

          default: anthropic_actor

        - `email_address: optional string or null`

          format: email

      - `SystemActor object`

        Automated background processing performed by Anthropic systems, acting
        without a user or customer credential.

        - `type: optional "system_actor"`

          default: system_actor

        - `service: optional string or null`

          Name of the automated process that performed the action, when known.

      - `AgentActor object`

        An agent acting under its own identity rather than a user's.

        - `type: optional "agent_actor"`

          default: agent_actor

        - `agent_id: string`

          The agent's ID, such as "cagt_01HX...".

      - `AdminAPIKeyActor object`

        - `type: optional "admin_api_key_actor"`

          default: admin_api_key_actor

        - `admin_api_key_id: string`

        - `ip_address: string`

        - `user_agent: string`

      - `ServiceAccountActor object`

        - `type: optional "service_account_actor"`

          default: service_account_actor

        - `ip_address: string`

        - `service_account_id: string`

        - `user_agent: string`

      - `ScimDirectorySyncActor object`

        - `type: optional "scim_directory_sync_actor"`

          default: scim_directory_sync_actor

        - `directory_id: string`

        - `workos_event_id: string`

        - `idp_connection_type: optional string or null`

      - `FederatedIdentityActor object`

        A federated external workload authenticated via a verified OIDC token.

        Carries the verified issuer, subject, and audience claims from the
        presented JWT.

        - `type: optional "federated_identity_actor"`

          default: federated_identity_actor

        - `issuer: string`

        - `subject: string`

        - `audience: optional array of string`

        - `ip_address: optional string or null`

        - `user_agent: optional string or null`

      - `FederatedActor object`

        An external identity asserted by a trusted provider — a cloud-provider
        gateway or a customer-registered federation issuer — acting without an
        Anthropic-provisioned account or service account.

        - `type: optional "federated_actor"`

          default: federated_actor

        - `provider: Aws or Azure or Gcp or Oidc`

          - `Aws object`

            Asserting party: the AWS account the organization is bound to.

            - `type: optional "aws"`

              default: aws

            - `account_id: string`

            - `signed_principal: string`

              The AWS-signed ARN of the IAM principal that requested the token.

          - `Azure object`

            Asserting party: the Azure subscription the organization is bound to.

            - `type: optional "azure"`

              default: azure

            - `subscription_id: string`

          - `Gcp object`

            Asserting party: the GCP project the organization is bound to.

            - `type: optional "gcp"`

              default: gcp

            - `project_number: string`

          - `Oidc object`

            Asserting party: a customer-registered OIDC federation issuer.

            - `type: optional "oidc"`

              default: oidc

            - `issuer: optional string or null`

              The federation issuer's URL. Null when the presented credential failed verification.

        - `ip_address: optional string or null`

        - `subject: optional string or null`

          The provider's verified identifier for the caller; its form depends on the provider.

        - `user_agent: optional string or null`

      - `AttestedDeviceActor object`

        An attested mobile device authenticated via Apple App Attest.

        - `type: optional "attested_device_actor"`

          default: attested_device_actor

        - `external_client_id: string`

        - `kid_hash: string`

        - `ip_address: optional string or null`

        - `user_agent: optional string or null`

    - `domain: string`

      The domain name that was removed, e.g. "example.com".

    - `id: optional string`

      Unique identifier for the activity e.g. 'activity_abcd1234'

    - `created_at: optional string`

      When this activity occurred.

      format: date-time

    - `organization_id: optional string or null`

      Organization ID this activity is associated with

    - `organization_uuid: optional string or null`

      Organization UUID where the activity occurred. Null when the activity is not tied to an organization (for example, login and logout events or calls to the Compliance API).

  - `ClaudeEnterpriseUpgradeCreditUpdated object`

    An organization admin cancelled, or turned back on, the monthly usage credit the organization receives for upgrading from the Team plan to the Enterprise plan, together with the recurring monthly charge that accompanies it.

    - `type: optional "claude_enterprise_upgrade_credit_updated"`

      default: claude_enterprise_upgrade_credit_updated

    - `action: "cancelled" or "resumed" or "unspecified"`

      Whether the credit was cancelled or turned back on

      - `"cancelled"`

      - `"resumed"`

      - `"unspecified"`

    - `actor: APIActor or UserActor or UnauthenticatedUserActor or 9 more`

      - `APIActor object`

        - `type: optional "api_actor"`

          default: api_actor

        - `api_key_id: string`

        - `ip_address: string`

        - `user_agent: string`

      - `UserActor object`

        - `type: optional "user_actor"`

          default: user_actor

        - `email_address: string`

          format: email

        - `ip_address: string`

        - `user_agent: string`

        - `user_id: string`

      - `UnauthenticatedUserActor object`

        - `type: optional "unauthenticated_user_actor"`

          default: unauthenticated_user_actor

        - `ip_address: string`

        - `user_agent: string`

        - `unauthenticated_email_address: optional string or null`

          format: email

      - `AnthropicActor object`

        - `type: optional "anthropic_actor"`

          default: anthropic_actor

        - `email_address: optional string or null`

          format: email

      - `SystemActor object`

        Automated background processing performed by Anthropic systems, acting
        without a user or customer credential.

        - `type: optional "system_actor"`

          default: system_actor

        - `service: optional string or null`

          Name of the automated process that performed the action, when known.

      - `AgentActor object`

        An agent acting under its own identity rather than a user's.

        - `type: optional "agent_actor"`

          default: agent_actor

        - `agent_id: string`

          The agent's ID, such as "cagt_01HX...".

      - `AdminAPIKeyActor object`

        - `type: optional "admin_api_key_actor"`

          default: admin_api_key_actor

        - `admin_api_key_id: string`

        - `ip_address: string`

        - `user_agent: string`

      - `ServiceAccountActor object`

        - `type: optional "service_account_actor"`

          default: service_account_actor

        - `ip_address: string`

        - `service_account_id: string`

        - `user_agent: string`

      - `ScimDirectorySyncActor object`

        - `type: optional "scim_directory_sync_actor"`

          default: scim_directory_sync_actor

        - `directory_id: string`

        - `workos_event_id: string`

        - `idp_connection_type: optional string or null`

      - `FederatedIdentityActor object`

        A federated external workload authenticated via a verified OIDC token.

        Carries the verified issuer, subject, and audience claims from the
        presented JWT.

        - `type: optional "federated_identity_actor"`

          default: federated_identity_actor

        - `issuer: string`

        - `subject: string`

        - `audience: optional array of string`

        - `ip_address: optional string or null`

        - `user_agent: optional string or null`

      - `FederatedActor object`

        An external identity asserted by a trusted provider — a cloud-provider
        gateway or a customer-registered federation issuer — acting without an
        Anthropic-provisioned account or service account.

        - `type: optional "federated_actor"`

          default: federated_actor

        - `provider: Aws or Azure or Gcp or Oidc`

          - `Aws object`

            Asserting party: the AWS account the organization is bound to.

            - `type: optional "aws"`

              default: aws

            - `account_id: string`

            - `signed_principal: string`

              The AWS-signed ARN of the IAM principal that requested the token.

          - `Azure object`

            Asserting party: the Azure subscription the organization is bound to.

            - `type: optional "azure"`

              default: azure

            - `subscription_id: string`

          - `Gcp object`

            Asserting party: the GCP project the organization is bound to.

            - `type: optional "gcp"`

              default: gcp

            - `project_number: string`

          - `Oidc object`

            Asserting party: a customer-registered OIDC federation issuer.

            - `type: optional "oidc"`

              default: oidc

            - `issuer: optional string or null`

              The federation issuer's URL. Null when the presented credential failed verification.

        - `ip_address: optional string or null`

        - `subject: optional string or null`

          The provider's verified identifier for the caller; its form depends on the provider.

        - `user_agent: optional string or null`

      - `AttestedDeviceActor object`

        An attested mobile device authenticated via Apple App Attest.

        - `type: optional "attested_device_actor"`

          default: attested_device_actor

        - `external_client_id: string`

        - `kid_hash: string`

        - `ip_address: optional string or null`

        - `user_agent: optional string or null`

    - `id: optional string`

      Unique identifier for the activity e.g. 'activity_abcd1234'

    - `created_at: optional string`

      When this activity occurred.

      format: date-time

    - `organization_id: optional string or null`

      Organization ID this activity is associated with

    - `organization_uuid: optional string or null`

      Organization UUID where the activity occurred. Null when the activity is not tied to an organization (for example, login and logout events or calls to the Compliance API).

  - `ClaudeFileAccessFailed object`

    A user was denied access to a file in Claude.ai.

    - `type: optional "claude_file_access_failed"`

      default: claude_file_access_failed

    - `actor: APIActor or UserActor or UnauthenticatedUserActor or 9 more`

      - `APIActor object`

        - `type: optional "api_actor"`

          default: api_actor

        - `api_key_id: string`

        - `ip_address: string`

        - `user_agent: string`

      - `UserActor object`

        - `type: optional "user_actor"`

          default: user_actor

        - `email_address: string`

          format: email

        - `ip_address: string`

        - `user_agent: string`

        - `user_id: string`

      - `UnauthenticatedUserActor object`

        - `type: optional "unauthenticated_user_actor"`

          default: unauthenticated_user_actor

        - `ip_address: string`

        - `user_agent: string`

        - `unauthenticated_email_address: optional string or null`

          format: email

      - `AnthropicActor object`

        - `type: optional "anthropic_actor"`

          default: anthropic_actor

        - `email_address: optional string or null`

          format: email

      - `SystemActor object`

        Automated background processing performed by Anthropic systems, acting
        without a user or customer credential.

        - `type: optional "system_actor"`

          default: system_actor

        - `service: optional string or null`

          Name of the automated process that performed the action, when known.

      - `AgentActor object`

        An agent acting under its own identity rather than a user's.

        - `type: optional "agent_actor"`

          default: agent_actor

        - `agent_id: string`

          The agent's ID, such as "cagt_01HX...".

      - `AdminAPIKeyActor object`

        - `type: optional "admin_api_key_actor"`

          default: admin_api_key_actor

        - `admin_api_key_id: string`

        - `ip_address: string`

        - `user_agent: string`

      - `ServiceAccountActor object`

        - `type: optional "service_account_actor"`

          default: service_account_actor

        - `ip_address: string`

        - `service_account_id: string`

        - `user_agent: string`

      - `ScimDirectorySyncActor object`

        - `type: optional "scim_directory_sync_actor"`

          default: scim_directory_sync_actor

        - `directory_id: string`

        - `workos_event_id: string`

        - `idp_connection_type: optional string or null`

      - `FederatedIdentityActor object`

        A federated external workload authenticated via a verified OIDC token.

        Carries the verified issuer, subject, and audience claims from the
        presented JWT.

        - `type: optional "federated_identity_actor"`

          default: federated_identity_actor

        - `issuer: string`

        - `subject: string`

        - `audience: optional array of string`

        - `ip_address: optional string or null`

        - `user_agent: optional string or null`

      - `FederatedActor object`

        An external identity asserted by a trusted provider — a cloud-provider
        gateway or a customer-registered federation issuer — acting without an
        Anthropic-provisioned account or service account.

        - `type: optional "federated_actor"`

          default: federated_actor

        - `provider: Aws or Azure or Gcp or Oidc`

          - `Aws object`

            Asserting party: the AWS account the organization is bound to.

            - `type: optional "aws"`

              default: aws

            - `account_id: string`

            - `signed_principal: string`

              The AWS-signed ARN of the IAM principal that requested the token.

          - `Azure object`

            Asserting party: the Azure subscription the organization is bound to.

            - `type: optional "azure"`

              default: azure

            - `subscription_id: string`

          - `Gcp object`

            Asserting party: the GCP project the organization is bound to.

            - `type: optional "gcp"`

              default: gcp

            - `project_number: string`

          - `Oidc object`

            Asserting party: a customer-registered OIDC federation issuer.

            - `type: optional "oidc"`

              default: oidc

            - `issuer: optional string or null`

              The federation issuer's URL. Null when the presented credential failed verification.

        - `ip_address: optional string or null`

        - `subject: optional string or null`

          The provider's verified identifier for the caller; its form depends on the provider.

        - `user_agent: optional string or null`

      - `AttestedDeviceActor object`

        An attested mobile device authenticated via Apple App Attest.

        - `type: optional "attested_device_actor"`

          default: attested_device_actor

        - `external_client_id: string`

        - `kid_hash: string`

        - `ip_address: optional string or null`

        - `user_agent: optional string or null`

    - `claude_file_id: string`

      The file the user was denied access to, e.g. "claude_file_01HX...".

    - `id: optional string`

      Unique identifier for the activity e.g. 'activity_abcd1234'

    - `claude_artifact_id: optional string or null`

      The artifact the file was accessed through, if any, e.g. "claude_artifact_01HX...".

    - `claude_project_id: optional string or null`

      The project the file was accessed through, if any, e.g. "claude_proj_01HX...".

    - `created_at: optional string`

      When this activity occurred.

      format: date-time

    - `organization_id: optional string or null`

      Organization ID this activity is associated with

    - `organization_uuid: optional string or null`

      Organization UUID where the activity occurred. Null when the activity is not tied to an organization (for example, login and logout events or calls to the Compliance API).

    - `filename: optional string or null`

      **Deprecated**

      Deprecated — DO NOT USE. Always empty; the file's display name is intentionally omitted.

  - `ClaudeFileExported object`

    A file was exported from Claude to an external storage destination, or a person used a Claude app to download a file from the sandbox of a chat, their own or one shared with them. Downloading several files at once is one activity. A file downloaded by its file ID is recorded as `claude_file_viewed` instead.

    - `type: optional "claude_file_exported"`

      default: claude_file_exported

    - `actor: APIActor or UserActor or UnauthenticatedUserActor or 9 more`

      - `APIActor object`

        - `type: optional "api_actor"`

          default: api_actor

        - `api_key_id: string`

        - `ip_address: string`

        - `user_agent: string`

      - `UserActor object`

        - `type: optional "user_actor"`

          default: user_actor

        - `email_address: string`

          format: email

        - `ip_address: string`

        - `user_agent: string`

        - `user_id: string`

      - `UnauthenticatedUserActor object`

        - `type: optional "unauthenticated_user_actor"`

          default: unauthenticated_user_actor

        - `ip_address: string`

        - `user_agent: string`

        - `unauthenticated_email_address: optional string or null`

          format: email

      - `AnthropicActor object`

        - `type: optional "anthropic_actor"`

          default: anthropic_actor

        - `email_address: optional string or null`

          format: email

      - `SystemActor object`

        Automated background processing performed by Anthropic systems, acting
        without a user or customer credential.

        - `type: optional "system_actor"`

          default: system_actor

        - `service: optional string or null`

          Name of the automated process that performed the action, when known.

      - `AgentActor object`

        An agent acting under its own identity rather than a user's.

        - `type: optional "agent_actor"`

          default: agent_actor

        - `agent_id: string`

          The agent's ID, such as "cagt_01HX...".

      - `AdminAPIKeyActor object`

        - `type: optional "admin_api_key_actor"`

          default: admin_api_key_actor

        - `admin_api_key_id: string`

        - `ip_address: string`

        - `user_agent: string`

      - `ServiceAccountActor object`

        - `type: optional "service_account_actor"`

          default: service_account_actor

        - `ip_address: string`

        - `service_account_id: string`

        - `user_agent: string`

      - `ScimDirectorySyncActor object`

        - `type: optional "scim_directory_sync_actor"`

          default: scim_directory_sync_actor

        - `directory_id: string`

        - `workos_event_id: string`

        - `idp_connection_type: optional string or null`

      - `FederatedIdentityActor object`

        A federated external workload authenticated via a verified OIDC token.

        Carries the verified issuer, subject, and audience claims from the
        presented JWT.

        - `type: optional "federated_identity_actor"`

          default: federated_identity_actor

        - `issuer: string`

        - `subject: string`

        - `audience: optional array of string`

        - `ip_address: optional string or null`

        - `user_agent: optional string or null`

      - `FederatedActor object`

        An external identity asserted by a trusted provider — a cloud-provider
        gateway or a customer-registered federation issuer — acting without an
        Anthropic-provisioned account or service account.

        - `type: optional "federated_actor"`

          default: federated_actor

        - `provider: Aws or Azure or Gcp or Oidc`

          - `Aws object`

            Asserting party: the AWS account the organization is bound to.

            - `type: optional "aws"`

              default: aws

            - `account_id: string`

            - `signed_principal: string`

              The AWS-signed ARN of the IAM principal that requested the token.

          - `Azure object`

            Asserting party: the Azure subscription the organization is bound to.

            - `type: optional "azure"`

              default: azure

            - `subscription_id: string`

          - `Gcp object`

            Asserting party: the GCP project the organization is bound to.

            - `type: optional "gcp"`

              default: gcp

            - `project_number: string`

          - `Oidc object`

            Asserting party: a customer-registered OIDC federation issuer.

            - `type: optional "oidc"`

              default: oidc

            - `issuer: optional string or null`

              The federation issuer's URL. Null when the presented credential failed verification.

        - `ip_address: optional string or null`

        - `subject: optional string or null`

          The provider's verified identifier for the caller; its form depends on the provider.

        - `user_agent: optional string or null`

      - `AttestedDeviceActor object`

        An attested mobile device authenticated via Apple App Attest.

        - `type: optional "attested_device_actor"`

          default: attested_device_actor

        - `external_client_id: string`

        - `kid_hash: string`

        - `ip_address: optional string or null`

        - `user_agent: optional string or null`

    - `export_destination: "connector" or "device" or "google_drive" or "unspecified"`

      The destination the file was exported to.

      - `"connector"`

      - `"device"`

      - `"google_drive"`

      - `"unspecified"`

    - `id: optional string`

      Unique identifier for the activity e.g. 'activity_abcd1234'

    - `claude_chat_id: optional string or null`

      The chat conversation the file was exported from, if the export originated in a chat, e.g. "claude_chat_01HX...".

    - `claude_file_id: optional string or null`

      The exported file, e.g. "claude_file_01HX...", if the file has a stored file record; files that exist only inside a session have no file ID.

    - `created_at: optional string`

      When this activity occurred.

      format: date-time

    - `destination_confirmed: optional boolean or null`

      Whether the destination confirmed that it received the whole file. False means the destination did not confirm receipt of the whole file; some or all of it was sent, and the destination may have kept it. Set when export_destination is connector.

    - `destination_origin: optional string or null`

      Scheme, host and port of the storage the file was sent to, e.g. "https://upload.example.com"; the path and query are never included. If the host could contain a key or token, it is replaced by the connector's listed upload host that it matched, e.g. "*.example.com", or by "credential-redacted.invalid" when that listed host could contain one too; the scheme and port are kept. Set when export_destination is connector, unless the organization has a customer-managed key.

    - `file_sha256: optional string or null`

      SHA-256 digest (lowercase hex) of the exported file's bytes, so an auditor can match the event to a copy of the file; the file itself is never recorded. Set when export_destination is connector, unless the organization has a customer-managed key.

    - `mcp_server_id: optional string or null`

      Tagged ID of the connector (MCP server) the file was sent to, e.g. "mcpsrv_01Ab...". Set when export_destination is connector.

    - `organization_id: optional string or null`

      Organization ID this activity is associated with

    - `organization_uuid: optional string or null`

      Organization UUID where the activity occurred. Null when the activity is not tied to an organization (for example, login and logout events or calls to the Compliance API).

    - `size_bytes: optional number or null`

      Size of the exported file in bytes. Set when export_destination is connector.

    - `filename: string`

      **Deprecated**

      No longer populated. Where `claude_file_id` is present, resolve the name via the Compliance API files endpoint; sandbox and desktop exports carry no file id.

  - `ClaudeFileImported object`

    Claude downloaded a file, or part of one, from a connector.

    - `type: optional "claude_file_imported"`

      default: claude_file_imported

    - `actor: APIActor or UserActor or UnauthenticatedUserActor or 9 more`

      - `APIActor object`

        - `type: optional "api_actor"`

          default: api_actor

        - `api_key_id: string`

        - `ip_address: string`

        - `user_agent: string`

      - `UserActor object`

        - `type: optional "user_actor"`

          default: user_actor

        - `email_address: string`

          format: email

        - `ip_address: string`

        - `user_agent: string`

        - `user_id: string`

      - `UnauthenticatedUserActor object`

        - `type: optional "unauthenticated_user_actor"`

          default: unauthenticated_user_actor

        - `ip_address: string`

        - `user_agent: string`

        - `unauthenticated_email_address: optional string or null`

          format: email

      - `AnthropicActor object`

        - `type: optional "anthropic_actor"`

          default: anthropic_actor

        - `email_address: optional string or null`

          format: email

      - `SystemActor object`

        Automated background processing performed by Anthropic systems, acting
        without a user or customer credential.

        - `type: optional "system_actor"`

          default: system_actor

        - `service: optional string or null`

          Name of the automated process that performed the action, when known.

      - `AgentActor object`

        An agent acting under its own identity rather than a user's.

        - `type: optional "agent_actor"`

          default: agent_actor

        - `agent_id: string`

          The agent's ID, such as "cagt_01HX...".

      - `AdminAPIKeyActor object`

        - `type: optional "admin_api_key_actor"`

          default: admin_api_key_actor

        - `admin_api_key_id: string`

        - `ip_address: string`

        - `user_agent: string`

      - `ServiceAccountActor object`

        - `type: optional "service_account_actor"`

          default: service_account_actor

        - `ip_address: string`

        - `service_account_id: string`

        - `user_agent: string`

      - `ScimDirectorySyncActor object`

        - `type: optional "scim_directory_sync_actor"`

          default: scim_directory_sync_actor

        - `directory_id: string`

        - `workos_event_id: string`

        - `idp_connection_type: optional string or null`

      - `FederatedIdentityActor object`

        A federated external workload authenticated via a verified OIDC token.

        Carries the verified issuer, subject, and audience claims from the
        presented JWT.

        - `type: optional "federated_identity_actor"`

          default: federated_identity_actor

        - `issuer: string`

        - `subject: string`

        - `audience: optional array of string`

        - `ip_address: optional string or null`

        - `user_agent: optional string or null`

      - `FederatedActor object`

        An external identity asserted by a trusted provider — a cloud-provider
        gateway or a customer-registered federation issuer — acting without an
        Anthropic-provisioned account or service account.

        - `type: optional "federated_actor"`

          default: federated_actor

        - `provider: Aws or Azure or Gcp or Oidc`

          - `Aws object`

            Asserting party: the AWS account the organization is bound to.

            - `type: optional "aws"`

              default: aws

            - `account_id: string`

            - `signed_principal: string`

              The AWS-signed ARN of the IAM principal that requested the token.

          - `Azure object`

            Asserting party: the Azure subscription the organization is bound to.

            - `type: optional "azure"`

              default: azure

            - `subscription_id: string`

          - `Gcp object`

            Asserting party: the GCP project the organization is bound to.

            - `type: optional "gcp"`

              default: gcp

            - `project_number: string`

          - `Oidc object`

            Asserting party: a customer-registered OIDC federation issuer.

            - `type: optional "oidc"`

              default: oidc

            - `issuer: optional string or null`

              The federation issuer's URL. Null when the presented credential failed verification.

        - `ip_address: optional string or null`

        - `subject: optional string or null`

          The provider's verified identifier for the caller; its form depends on the provider.

        - `user_agent: optional string or null`

      - `AttestedDeviceActor object`

        An attested mobile device authenticated via Apple App Attest.

        - `type: optional "attested_device_actor"`

          default: attested_device_actor

        - `external_client_id: string`

        - `kid_hash: string`

        - `ip_address: optional string or null`

        - `user_agent: optional string or null`

    - `mcp_server_id: string`

      ID of the connector (MCP server) that the file came from, e.g. "mcpsrv_01Ab...".

    - `size_bytes: number`

      Size of the whole file in bytes.

    - `id: optional string`

      Unique identifier for the activity e.g. 'activity_abcd1234'

    - `claude_chat_id: optional string or null`

      ID of the chat that the file was downloaded for, e.g. "claude_chat_01HX...". Null if it wasn't downloaded for a chat, or if the chat is incognito or couldn't be confirmed.

    - `created_at: optional string`

      When this activity occurred.

      format: date-time

    - `file_sha256: optional string or null`

      SHA-256 digest of the file's contents, in lowercase hex. Null if the file was downloaded in parts, if the download didn't finish, or if the organization has a customer-managed key.

    - `organization_id: optional string or null`

      Organization ID this activity is associated with

    - `organization_uuid: optional string or null`

      Organization UUID where the activity occurred. Null when the activity is not tied to an organization (for example, login and logout events or calls to the Compliance API).

    - `source_origin: optional string or null`

      Scheme, host and port that the file came from, e.g. "https://files.example.com", without the path and query. A host that could contain a key or token appears as its match in the connector's host list, e.g. "*.example.com", or as "credential-redacted.invalid". Null if the organization has a customer-managed key.

  - `ClaudeFileTextExtracted object`

    Text was extracted from a file that a user added, and the file had a Microsoft Purview sensitivity label.

    - `type: optional "claude_file_text_extracted"`

      default: claude_file_text_extracted

    - `actor: APIActor or UserActor or UnauthenticatedUserActor or 9 more`

      - `APIActor object`

        - `type: optional "api_actor"`

          default: api_actor

        - `api_key_id: string`

        - `ip_address: string`

        - `user_agent: string`

      - `UserActor object`

        - `type: optional "user_actor"`

          default: user_actor

        - `email_address: string`

          format: email

        - `ip_address: string`

        - `user_agent: string`

        - `user_id: string`

      - `UnauthenticatedUserActor object`

        - `type: optional "unauthenticated_user_actor"`

          default: unauthenticated_user_actor

        - `ip_address: string`

        - `user_agent: string`

        - `unauthenticated_email_address: optional string or null`

          format: email

      - `AnthropicActor object`

        - `type: optional "anthropic_actor"`

          default: anthropic_actor

        - `email_address: optional string or null`

          format: email

      - `SystemActor object`

        Automated background processing performed by Anthropic systems, acting
        without a user or customer credential.

        - `type: optional "system_actor"`

          default: system_actor

        - `service: optional string or null`

          Name of the automated process that performed the action, when known.

      - `AgentActor object`

        An agent acting under its own identity rather than a user's.

        - `type: optional "agent_actor"`

          default: agent_actor

        - `agent_id: string`

          The agent's ID, such as "cagt_01HX...".

      - `AdminAPIKeyActor object`

        - `type: optional "admin_api_key_actor"`

          default: admin_api_key_actor

        - `admin_api_key_id: string`

        - `ip_address: string`

        - `user_agent: string`

      - `ServiceAccountActor object`

        - `type: optional "service_account_actor"`

          default: service_account_actor

        - `ip_address: string`

        - `service_account_id: string`

        - `user_agent: string`

      - `ScimDirectorySyncActor object`

        - `type: optional "scim_directory_sync_actor"`

          default: scim_directory_sync_actor

        - `directory_id: string`

        - `workos_event_id: string`

        - `idp_connection_type: optional string or null`

      - `FederatedIdentityActor object`

        A federated external workload authenticated via a verified OIDC token.

        Carries the verified issuer, subject, and audience claims from the
        presented JWT.

        - `type: optional "federated_identity_actor"`

          default: federated_identity_actor

        - `issuer: string`

        - `subject: string`

        - `audience: optional array of string`

        - `ip_address: optional string or null`

        - `user_agent: optional string or null`

      - `FederatedActor object`

        An external identity asserted by a trusted provider — a cloud-provider
        gateway or a customer-registered federation issuer — acting without an
        Anthropic-provisioned account or service account.

        - `type: optional "federated_actor"`

          default: federated_actor

        - `provider: Aws or Azure or Gcp or Oidc`

          - `Aws object`

            Asserting party: the AWS account the organization is bound to.

            - `type: optional "aws"`

              default: aws

            - `account_id: string`

            - `signed_principal: string`

              The AWS-signed ARN of the IAM principal that requested the token.

          - `Azure object`

            Asserting party: the Azure subscription the organization is bound to.

            - `type: optional "azure"`

              default: azure

            - `subscription_id: string`

          - `Gcp object`

            Asserting party: the GCP project the organization is bound to.

            - `type: optional "gcp"`

              default: gcp

            - `project_number: string`

          - `Oidc object`

            Asserting party: a customer-registered OIDC federation issuer.

            - `type: optional "oidc"`

              default: oidc

            - `issuer: optional string or null`

              The federation issuer's URL. Null when the presented credential failed verification.

        - `ip_address: optional string or null`

        - `subject: optional string or null`

          The provider's verified identifier for the caller; its form depends on the provider.

        - `user_agent: optional string or null`

      - `AttestedDeviceActor object`

        An attested mobile device authenticated via Apple App Attest.

        - `type: optional "attested_device_actor"`

          default: attested_device_actor

        - `external_client_id: string`

        - `kid_hash: string`

        - `ip_address: optional string or null`

        - `user_agent: optional string or null`

    - `purview_sensitivity_labels: Found or NotApplicable or Unreadable or NotChecked`

      The Microsoft Purview sensitivity labels that the file had when its text was extracted. The original file is not kept, so the record names no file. No record does not mean no label, as the labels of some files are not read. A file that is also uploaded has a separate upload record. The values come from unsigned text inside the file, so they are a signal to alert on and not proof of how the file is classified.

      - `Found object`

        The file's labels were read. If `labels` is empty, every place where a file of this type can store a label was read, and the file has no label other than ones marked disabled or removed.

        - `type: optional "found"`

          default: found

        - `labels: optional array of object`

          The labels that the file applies, in no particular order: at most 16, and no two with the same `label_id` and `entra_tenant_id`. If there is at least one, others may exist, because part of the file could not be read, the file names more than 16, or an ID in it is not a GUID.

          - `label_id: string`

            ID of the label in Microsoft Purview, a lowercase GUID.

          - `entra_tenant_id: optional string or null`

            Directory (tenant) ID of the Microsoft Entra tenant that the label belongs to, a lowercase GUID. Null or absent when the file does not name exactly one tenant for the label, or names something that is not a GUID.

          - `has_protection: optional boolean or null`

            Whether the file says that the label encrypts it. Null or absent when the file does not say.

          - `label_name: optional string or null`

            The name that the file gives the label, at most 256 characters. Returned only in file metadata and on the files of chat messages, not in the Activity Feed. It can differ from the label's display name in Microsoft Purview, so use `label_id` to look that up. Null or absent when no name was recorded, for example because the file stores no usable name or was uploaded before Anthropic began recording names.

          - `set_at: optional string or null`

            When the file says the label was applied, in UTC and whole seconds. Null or absent when it gives no time that can be read.

            format: date-time

      - `NotApplicable object`

        Labels are not read from files of this type, whether or not such a file could hold one.

        - `type: optional "not_applicable"`

          default: not_applicable

      - `Unreadable object`

        No label could be read because of the file itself, for example because it is damaged or in an older Office format such as .doc.

        - `type: optional "unreadable"`

          default: unreadable

      - `NotChecked object`

        The read was not made or not completed for a reason that has nothing to do with the file's content, such as a timeout.

        - `type: optional "not_checked"`

          default: not_checked

    - `id: optional string`

      Unique identifier for the activity e.g. 'activity_abcd1234'

    - `created_at: optional string`

      When this activity occurred.

      format: date-time

    - `organization_id: optional string or null`

      Organization ID this activity is associated with

    - `organization_uuid: optional string or null`

      Organization UUID where the activity occurred. Null when the activity is not tied to an organization (for example, login and logout events or calls to the Compliance API).

  - `ClaudeFileViewed object`

    A user viewed a file in Claude.ai.

    - `type: optional "claude_file_viewed"`

      default: claude_file_viewed

    - `actor: APIActor or UserActor or UnauthenticatedUserActor or 9 more`

      - `APIActor object`

        - `type: optional "api_actor"`

          default: api_actor

        - `api_key_id: string`

        - `ip_address: string`

        - `user_agent: string`

      - `UserActor object`

        - `type: optional "user_actor"`

          default: user_actor

        - `email_address: string`

          format: email

        - `ip_address: string`

        - `user_agent: string`

        - `user_id: string`

      - `UnauthenticatedUserActor object`

        - `type: optional "unauthenticated_user_actor"`

          default: unauthenticated_user_actor

        - `ip_address: string`

        - `user_agent: string`

        - `unauthenticated_email_address: optional string or null`

          format: email

      - `AnthropicActor object`

        - `type: optional "anthropic_actor"`

          default: anthropic_actor

        - `email_address: optional string or null`

          format: email

      - `SystemActor object`

        Automated background processing performed by Anthropic systems, acting
        without a user or customer credential.

        - `type: optional "system_actor"`

          default: system_actor

        - `service: optional string or null`

          Name of the automated process that performed the action, when known.

      - `AgentActor object`

        An agent acting under its own identity rather than a user's.

        - `type: optional "agent_actor"`

          default: agent_actor

        - `agent_id: string`

          The agent's ID, such as "cagt_01HX...".

      - `AdminAPIKeyActor object`

        - `type: optional "admin_api_key_actor"`

          default: admin_api_key_actor

        - `admin_api_key_id: string`

        - `ip_address: string`

        - `user_agent: string`

      - `ServiceAccountActor object`

        - `type: optional "service_account_actor"`

          default: service_account_actor

        - `ip_address: string`

        - `service_account_id: string`

        - `user_agent: string`

      - `ScimDirectorySyncActor object`

        - `type: optional "scim_directory_sync_actor"`

          default: scim_directory_sync_actor

        - `directory_id: string`

        - `workos_event_id: string`

        - `idp_connection_type: optional string or null`

      - `FederatedIdentityActor object`

        A federated external workload authenticated via a verified OIDC token.

        Carries the verified issuer, subject, and audience claims from the
        presented JWT.

        - `type: optional "federated_identity_actor"`

          default: federated_identity_actor

        - `issuer: string`

        - `subject: string`

        - `audience: optional array of string`

        - `ip_address: optional string or null`

        - `user_agent: optional string or null`

      - `FederatedActor object`

        An external identity asserted by a trusted provider — a cloud-provider
        gateway or a customer-registered federation issuer — acting without an
        Anthropic-provisioned account or service account.

        - `type: optional "federated_actor"`

          default: federated_actor

        - `provider: Aws or Azure or Gcp or Oidc`

          - `Aws object`

            Asserting party: the AWS account the organization is bound to.

            - `type: optional "aws"`

              default: aws

            - `account_id: string`

            - `signed_principal: string`

              The AWS-signed ARN of the IAM principal that requested the token.

          - `Azure object`

            Asserting party: the Azure subscription the organization is bound to.

            - `type: optional "azure"`

              default: azure

            - `subscription_id: string`

          - `Gcp object`

            Asserting party: the GCP project the organization is bound to.

            - `type: optional "gcp"`

              default: gcp

            - `project_number: string`

          - `Oidc object`

            Asserting party: a customer-registered OIDC federation issuer.

            - `type: optional "oidc"`

              default: oidc

            - `issuer: optional string or null`

              The federation issuer's URL. Null when the presented credential failed verification.

        - `ip_address: optional string or null`

        - `subject: optional string or null`

          The provider's verified identifier for the caller; its form depends on the provider.

        - `user_agent: optional string or null`

      - `AttestedDeviceActor object`

        An attested mobile device authenticated via Apple App Attest.

        - `type: optional "attested_device_actor"`

          default: attested_device_actor

        - `external_client_id: string`

        - `kid_hash: string`

        - `ip_address: optional string or null`

        - `user_agent: optional string or null`

    - `claude_file_id: string`

      The file that was viewed, e.g. "claude_file_01HX...".

    - `id: optional string`

      Unique identifier for the activity e.g. 'activity_abcd1234'

    - `claude_artifact_id: optional string or null`

      The artifact the file was accessed through, if any, e.g. "claude_artifact_01HX...".

    - `claude_project_id: optional string or null`

      The project the file was accessed through, if any, e.g. "claude_proj_01HX...".

    - `created_at: optional string`

      When this activity occurred.

      format: date-time

    - `organization_id: optional string or null`

      Organization ID this activity is associated with

    - `organization_uuid: optional string or null`

      Organization UUID where the activity occurred. Null when the activity is not tied to an organization (for example, login and logout events or calls to the Compliance API).

    - `filename: optional string or null`

      **Deprecated**

      Deprecated — DO NOT USE. Always empty; the file's display name is intentionally omitted.

  - `ClaudeInsightsAttributionSettingUpdated object`

    An organization admin set the organization's setting that allows Smart Reports to be opened in the rendering that attributes findings to individual, identified members (off: no member can open that rendering). Every write is recorded, so the two values are equal when the setting was written with the value it already had.

    - `type: optional "claude_insights_attribution_setting_updated"`

      default: claude_insights_attribution_setting_updated

    - `actor: APIActor or UserActor or UnauthenticatedUserActor or 9 more`

      - `APIActor object`

        - `type: optional "api_actor"`

          default: api_actor

        - `api_key_id: string`

        - `ip_address: string`

        - `user_agent: string`

      - `UserActor object`

        - `type: optional "user_actor"`

          default: user_actor

        - `email_address: string`

          format: email

        - `ip_address: string`

        - `user_agent: string`

        - `user_id: string`

      - `UnauthenticatedUserActor object`

        - `type: optional "unauthenticated_user_actor"`

          default: unauthenticated_user_actor

        - `ip_address: string`

        - `user_agent: string`

        - `unauthenticated_email_address: optional string or null`

          format: email

      - `AnthropicActor object`

        - `type: optional "anthropic_actor"`

          default: anthropic_actor

        - `email_address: optional string or null`

          format: email

      - `SystemActor object`

        Automated background processing performed by Anthropic systems, acting
        without a user or customer credential.

        - `type: optional "system_actor"`

          default: system_actor

        - `service: optional string or null`

          Name of the automated process that performed the action, when known.

      - `AgentActor object`

        An agent acting under its own identity rather than a user's.

        - `type: optional "agent_actor"`

          default: agent_actor

        - `agent_id: string`

          The agent's ID, such as "cagt_01HX...".

      - `AdminAPIKeyActor object`

        - `type: optional "admin_api_key_actor"`

          default: admin_api_key_actor

        - `admin_api_key_id: string`

        - `ip_address: string`

        - `user_agent: string`

      - `ServiceAccountActor object`

        - `type: optional "service_account_actor"`

          default: service_account_actor

        - `ip_address: string`

        - `service_account_id: string`

        - `user_agent: string`

      - `ScimDirectorySyncActor object`

        - `type: optional "scim_directory_sync_actor"`

          default: scim_directory_sync_actor

        - `directory_id: string`

        - `workos_event_id: string`

        - `idp_connection_type: optional string or null`

      - `FederatedIdentityActor object`

        A federated external workload authenticated via a verified OIDC token.

        Carries the verified issuer, subject, and audience claims from the
        presented JWT.

        - `type: optional "federated_identity_actor"`

          default: federated_identity_actor

        - `issuer: string`

        - `subject: string`

        - `audience: optional array of string`

        - `ip_address: optional string or null`

        - `user_agent: optional string or null`

      - `FederatedActor object`

        An external identity asserted by a trusted provider — a cloud-provider
        gateway or a customer-registered federation issuer — acting without an
        Anthropic-provisioned account or service account.

        - `type: optional "federated_actor"`

          default: federated_actor

        - `provider: Aws or Azure or Gcp or Oidc`

          - `Aws object`

            Asserting party: the AWS account the organization is bound to.

            - `type: optional "aws"`

              default: aws

            - `account_id: string`

            - `signed_principal: string`

              The AWS-signed ARN of the IAM principal that requested the token.

          - `Azure object`

            Asserting party: the Azure subscription the organization is bound to.

            - `type: optional "azure"`

              default: azure

            - `subscription_id: string`

          - `Gcp object`

            Asserting party: the GCP project the organization is bound to.

            - `type: optional "gcp"`

              default: gcp

            - `project_number: string`

          - `Oidc object`

            Asserting party: a customer-registered OIDC federation issuer.

            - `type: optional "oidc"`

              default: oidc

            - `issuer: optional string or null`

              The federation issuer's URL. Null when the presented credential failed verification.

        - `ip_address: optional string or null`

        - `subject: optional string or null`

          The provider's verified identifier for the caller; its form depends on the provider.

        - `user_agent: optional string or null`

      - `AttestedDeviceActor object`

        An attested mobile device authenticated via Apple App Attest.

        - `type: optional "attested_device_actor"`

          default: attested_device_actor

        - `external_client_id: string`

        - `kid_hash: string`

        - `ip_address: optional string or null`

        - `user_agent: optional string or null`

    - `id: optional string`

      Unique identifier for the activity e.g. 'activity_abcd1234'

    - `created_at: optional string`

      When this activity occurred.

      format: date-time

    - `current_value: optional boolean or null`

      Setting value immediately after this write

    - `organization_id: optional string or null`

      Organization ID this activity is associated with

    - `organization_uuid: optional string or null`

      Organization UUID where the activity occurred. Null when the activity is not tied to an organization (for example, login and logout events or calls to the Compliance API).

    - `previous_value: optional boolean or null`

      Setting value immediately before this write

  - `ClaudeInsightsReportArchived object`

    A Smart Report was archived, hiding it from the organization's default report list, by an organization admin or by the delegate who ran it (a member the organization allowed to run reports on a limited scope).

    - `type: optional "claude_insights_report_archived"`

      default: claude_insights_report_archived

    - `actor: APIActor or UserActor or UnauthenticatedUserActor or 9 more`

      - `APIActor object`

        - `type: optional "api_actor"`

          default: api_actor

        - `api_key_id: string`

        - `ip_address: string`

        - `user_agent: string`

      - `UserActor object`

        - `type: optional "user_actor"`

          default: user_actor

        - `email_address: string`

          format: email

        - `ip_address: string`

        - `user_agent: string`

        - `user_id: string`

      - `UnauthenticatedUserActor object`

        - `type: optional "unauthenticated_user_actor"`

          default: unauthenticated_user_actor

        - `ip_address: string`

        - `user_agent: string`

        - `unauthenticated_email_address: optional string or null`

          format: email

      - `AnthropicActor object`

        - `type: optional "anthropic_actor"`

          default: anthropic_actor

        - `email_address: optional string or null`

          format: email

      - `SystemActor object`

        Automated background processing performed by Anthropic systems, acting
        without a user or customer credential.

        - `type: optional "system_actor"`

          default: system_actor

        - `service: optional string or null`

          Name of the automated process that performed the action, when known.

      - `AgentActor object`

        An agent acting under its own identity rather than a user's.

        - `type: optional "agent_actor"`

          default: agent_actor

        - `agent_id: string`

          The agent's ID, such as "cagt_01HX...".

      - `AdminAPIKeyActor object`

        - `type: optional "admin_api_key_actor"`

          default: admin_api_key_actor

        - `admin_api_key_id: string`

        - `ip_address: string`

        - `user_agent: string`

      - `ServiceAccountActor object`

        - `type: optional "service_account_actor"`

          default: service_account_actor

        - `ip_address: string`

        - `service_account_id: string`

        - `user_agent: string`

      - `ScimDirectorySyncActor object`

        - `type: optional "scim_directory_sync_actor"`

          default: scim_directory_sync_actor

        - `directory_id: string`

        - `workos_event_id: string`

        - `idp_connection_type: optional string or null`

      - `FederatedIdentityActor object`

        A federated external workload authenticated via a verified OIDC token.

        Carries the verified issuer, subject, and audience claims from the
        presented JWT.

        - `type: optional "federated_identity_actor"`

          default: federated_identity_actor

        - `issuer: string`

        - `subject: string`

        - `audience: optional array of string`

        - `ip_address: optional string or null`

        - `user_agent: optional string or null`

      - `FederatedActor object`

        An external identity asserted by a trusted provider — a cloud-provider
        gateway or a customer-registered federation issuer — acting without an
        Anthropic-provisioned account or service account.

        - `type: optional "federated_actor"`

          default: federated_actor

        - `provider: Aws or Azure or Gcp or Oidc`

          - `Aws object`

            Asserting party: the AWS account the organization is bound to.

            - `type: optional "aws"`

              default: aws

            - `account_id: string`

            - `signed_principal: string`

              The AWS-signed ARN of the IAM principal that requested the token.

          - `Azure object`

            Asserting party: the Azure subscription the organization is bound to.

            - `type: optional "azure"`

              default: azure

            - `subscription_id: string`

          - `Gcp object`

            Asserting party: the GCP project the organization is bound to.

            - `type: optional "gcp"`

              default: gcp

            - `project_number: string`

          - `Oidc object`

            Asserting party: a customer-registered OIDC federation issuer.

            - `type: optional "oidc"`

              default: oidc

            - `issuer: optional string or null`

              The federation issuer's URL. Null when the presented credential failed verification.

        - `ip_address: optional string or null`

        - `subject: optional string or null`

          The provider's verified identifier for the caller; its form depends on the provider.

        - `user_agent: optional string or null`

      - `AttestedDeviceActor object`

        An attested mobile device authenticated via Apple App Attest.

        - `type: optional "attested_device_actor"`

          default: attested_device_actor

        - `external_client_id: string`

        - `kid_hash: string`

        - `ip_address: optional string or null`

        - `user_agent: optional string or null`

    - `report_id: string`

      The report that was archived, e.g. "insr_01HX...".

    - `id: optional string`

      Unique identifier for the activity e.g. 'activity_abcd1234'

    - `created_at: optional string`

      When this activity occurred.

      format: date-time

    - `organization_id: optional string or null`

      Organization ID this activity is associated with

    - `organization_uuid: optional string or null`

      Organization UUID where the activity occurred. Null when the activity is not tied to an organization (for example, login and logout events or calls to the Compliance API).

  - `ClaudeInsightsReportAttributionViewed object`

    A Smart Report was viewed or downloaded with its usage findings attributed to individual, identified members of the organization (rather than in the default rendering, which identifies no member), one session it lists was inspected from that attributed rendering, or an organization admin was shown which members one of its recommendations suggests.

    - `type: optional "claude_insights_report_attribution_viewed"`

      default: claude_insights_report_attribution_viewed

    - `actor: APIActor or UserActor or UnauthenticatedUserActor or 9 more`

      - `APIActor object`

        - `type: optional "api_actor"`

          default: api_actor

        - `api_key_id: string`

        - `ip_address: string`

        - `user_agent: string`

      - `UserActor object`

        - `type: optional "user_actor"`

          default: user_actor

        - `email_address: string`

          format: email

        - `ip_address: string`

        - `user_agent: string`

        - `user_id: string`

      - `UnauthenticatedUserActor object`

        - `type: optional "unauthenticated_user_actor"`

          default: unauthenticated_user_actor

        - `ip_address: string`

        - `user_agent: string`

        - `unauthenticated_email_address: optional string or null`

          format: email

      - `AnthropicActor object`

        - `type: optional "anthropic_actor"`

          default: anthropic_actor

        - `email_address: optional string or null`

          format: email

      - `SystemActor object`

        Automated background processing performed by Anthropic systems, acting
        without a user or customer credential.

        - `type: optional "system_actor"`

          default: system_actor

        - `service: optional string or null`

          Name of the automated process that performed the action, when known.

      - `AgentActor object`

        An agent acting under its own identity rather than a user's.

        - `type: optional "agent_actor"`

          default: agent_actor

        - `agent_id: string`

          The agent's ID, such as "cagt_01HX...".

      - `AdminAPIKeyActor object`

        - `type: optional "admin_api_key_actor"`

          default: admin_api_key_actor

        - `admin_api_key_id: string`

        - `ip_address: string`

        - `user_agent: string`

      - `ServiceAccountActor object`

        - `type: optional "service_account_actor"`

          default: service_account_actor

        - `ip_address: string`

        - `service_account_id: string`

        - `user_agent: string`

      - `ScimDirectorySyncActor object`

        - `type: optional "scim_directory_sync_actor"`

          default: scim_directory_sync_actor

        - `directory_id: string`

        - `workos_event_id: string`

        - `idp_connection_type: optional string or null`

      - `FederatedIdentityActor object`

        A federated external workload authenticated via a verified OIDC token.

        Carries the verified issuer, subject, and audience claims from the
        presented JWT.

        - `type: optional "federated_identity_actor"`

          default: federated_identity_actor

        - `issuer: string`

        - `subject: string`

        - `audience: optional array of string`

        - `ip_address: optional string or null`

        - `user_agent: optional string or null`

      - `FederatedActor object`

        An external identity asserted by a trusted provider — a cloud-provider
        gateway or a customer-registered federation issuer — acting without an
        Anthropic-provisioned account or service account.

        - `type: optional "federated_actor"`

          default: federated_actor

        - `provider: Aws or Azure or Gcp or Oidc`

          - `Aws object`

            Asserting party: the AWS account the organization is bound to.

            - `type: optional "aws"`

              default: aws

            - `account_id: string`

            - `signed_principal: string`

              The AWS-signed ARN of the IAM principal that requested the token.

          - `Azure object`

            Asserting party: the Azure subscription the organization is bound to.

            - `type: optional "azure"`

              default: azure

            - `subscription_id: string`

          - `Gcp object`

            Asserting party: the GCP project the organization is bound to.

            - `type: optional "gcp"`

              default: gcp

            - `project_number: string`

          - `Oidc object`

            Asserting party: a customer-registered OIDC federation issuer.

            - `type: optional "oidc"`

              default: oidc

            - `issuer: optional string or null`

              The federation issuer's URL. Null when the presented credential failed verification.

        - `ip_address: optional string or null`

        - `subject: optional string or null`

          The provider's verified identifier for the caller; its form depends on the provider.

        - `user_agent: optional string or null`

      - `AttestedDeviceActor object`

        An attested mobile device authenticated via Apple App Attest.

        - `type: optional "attested_device_actor"`

          default: attested_device_actor

        - `external_client_id: string`

        - `kid_hash: string`

        - `ip_address: optional string or null`

        - `user_agent: optional string or null`

    - `report_id: string`

      The report that was viewed with attribution, e.g. "insr_01HX...".

    - `id: optional string`

      Unique identifier for the activity e.g. 'activity_abcd1234'

    - `admission_arm: optional "admin" or "delegate" or "share_recipient" or "unspecified" or null`

      How the member who viewed the attributed rendering was admitted: an organization admin, a delegate (a member allowed to run reports on a limited scope), or a member the report was shared with. Not set on events recorded before this field existed.

      - `"admin"`

      - `"delegate"`

      - `"share_recipient"`

      - `"unspecified"`

    - `created_at: optional string`

      When this activity occurred.

      format: date-time

    - `organization_id: optional string or null`

      Organization ID this activity is associated with

    - `organization_uuid: optional string or null`

      Organization UUID where the activity occurred. Null when the activity is not tied to an organization (for example, login and logout events or calls to the Compliance API).

  - `ClaudeInsightsReportDeleted object`

    An archived Smart Report was permanently deleted, by an organization admin or by the delegate who ran it (a member the organization allowed to run reports on a limited scope): its document was removed; purge_confirmed says whether it was also removed from the organization's report list.

    - `type: optional "claude_insights_report_deleted"`

      default: claude_insights_report_deleted

    - `actor: APIActor or UserActor or UnauthenticatedUserActor or 9 more`

      - `APIActor object`

        - `type: optional "api_actor"`

          default: api_actor

        - `api_key_id: string`

        - `ip_address: string`

        - `user_agent: string`

      - `UserActor object`

        - `type: optional "user_actor"`

          default: user_actor

        - `email_address: string`

          format: email

        - `ip_address: string`

        - `user_agent: string`

        - `user_id: string`

      - `UnauthenticatedUserActor object`

        - `type: optional "unauthenticated_user_actor"`

          default: unauthenticated_user_actor

        - `ip_address: string`

        - `user_agent: string`

        - `unauthenticated_email_address: optional string or null`

          format: email

      - `AnthropicActor object`

        - `type: optional "anthropic_actor"`

          default: anthropic_actor

        - `email_address: optional string or null`

          format: email

      - `SystemActor object`

        Automated background processing performed by Anthropic systems, acting
        without a user or customer credential.

        - `type: optional "system_actor"`

          default: system_actor

        - `service: optional string or null`

          Name of the automated process that performed the action, when known.

      - `AgentActor object`

        An agent acting under its own identity rather than a user's.

        - `type: optional "agent_actor"`

          default: agent_actor

        - `agent_id: string`

          The agent's ID, such as "cagt_01HX...".

      - `AdminAPIKeyActor object`

        - `type: optional "admin_api_key_actor"`

          default: admin_api_key_actor

        - `admin_api_key_id: string`

        - `ip_address: string`

        - `user_agent: string`

      - `ServiceAccountActor object`

        - `type: optional "service_account_actor"`

          default: service_account_actor

        - `ip_address: string`

        - `service_account_id: string`

        - `user_agent: string`

      - `ScimDirectorySyncActor object`

        - `type: optional "scim_directory_sync_actor"`

          default: scim_directory_sync_actor

        - `directory_id: string`

        - `workos_event_id: string`

        - `idp_connection_type: optional string or null`

      - `FederatedIdentityActor object`

        A federated external workload authenticated via a verified OIDC token.

        Carries the verified issuer, subject, and audience claims from the
        presented JWT.

        - `type: optional "federated_identity_actor"`

          default: federated_identity_actor

        - `issuer: string`

        - `subject: string`

        - `audience: optional array of string`

        - `ip_address: optional string or null`

        - `user_agent: optional string or null`

      - `FederatedActor object`

        An external identity asserted by a trusted provider — a cloud-provider
        gateway or a customer-registered federation issuer — acting without an
        Anthropic-provisioned account or service account.

        - `type: optional "federated_actor"`

          default: federated_actor

        - `provider: Aws or Azure or Gcp or Oidc`

          - `Aws object`

            Asserting party: the AWS account the organization is bound to.

            - `type: optional "aws"`

              default: aws

            - `account_id: string`

            - `signed_principal: string`

              The AWS-signed ARN of the IAM principal that requested the token.

          - `Azure object`

            Asserting party: the Azure subscription the organization is bound to.

            - `type: optional "azure"`

              default: azure

            - `subscription_id: string`

          - `Gcp object`

            Asserting party: the GCP project the organization is bound to.

            - `type: optional "gcp"`

              default: gcp

            - `project_number: string`

          - `Oidc object`

            Asserting party: a customer-registered OIDC federation issuer.

            - `type: optional "oidc"`

              default: oidc

            - `issuer: optional string or null`

              The federation issuer's URL. Null when the presented credential failed verification.

        - `ip_address: optional string or null`

        - `subject: optional string or null`

          The provider's verified identifier for the caller; its form depends on the provider.

        - `user_agent: optional string or null`

      - `AttestedDeviceActor object`

        An attested mobile device authenticated via Apple App Attest.

        - `type: optional "attested_device_actor"`

          default: attested_device_actor

        - `external_client_id: string`

        - `kid_hash: string`

        - `ip_address: optional string or null`

        - `user_agent: optional string or null`

    - `report_id: string`

      The report that was deleted, e.g. "insr_01HX...".

    - `id: optional string`

      Unique identifier for the activity e.g. 'activity_abcd1234'

    - `created_at: optional string`

      When this activity occurred.

      format: date-time

    - `organization_id: optional string or null`

      Organization ID this activity is associated with

    - `organization_uuid: optional string or null`

      Organization UUID where the activity occurred. Null when the activity is not tied to an organization (for example, login and logout events or calls to the Compliance API).

    - `purge_confirmed: optional boolean or null`

      Whether the report was also removed from the organization's report list. False means the report document was removed but the report was not removed from the list (for example it was unarchived at the same time), so it may still appear there until a later delete succeeds. Not set on events recorded before this field existed.

  - `ClaudeInsightsReportFeedbackSubmitted object`

    Feedback was submitted on a Smart Report by an organization admin, by the delegate who ran it (a member the organization allowed to run reports on a limited scope), or by a member it was shared with. The event records which report was rated, not the ratings themselves or the member's written comment.

    - `type: optional "claude_insights_report_feedback_submitted"`

      default: claude_insights_report_feedback_submitted

    - `actor: APIActor or UserActor or UnauthenticatedUserActor or 9 more`

      - `APIActor object`

        - `type: optional "api_actor"`

          default: api_actor

        - `api_key_id: string`

        - `ip_address: string`

        - `user_agent: string`

      - `UserActor object`

        - `type: optional "user_actor"`

          default: user_actor

        - `email_address: string`

          format: email

        - `ip_address: string`

        - `user_agent: string`

        - `user_id: string`

      - `UnauthenticatedUserActor object`

        - `type: optional "unauthenticated_user_actor"`

          default: unauthenticated_user_actor

        - `ip_address: string`

        - `user_agent: string`

        - `unauthenticated_email_address: optional string or null`

          format: email

      - `AnthropicActor object`

        - `type: optional "anthropic_actor"`

          default: anthropic_actor

        - `email_address: optional string or null`

          format: email

      - `SystemActor object`

        Automated background processing performed by Anthropic systems, acting
        without a user or customer credential.

        - `type: optional "system_actor"`

          default: system_actor

        - `service: optional string or null`

          Name of the automated process that performed the action, when known.

      - `AgentActor object`

        An agent acting under its own identity rather than a user's.

        - `type: optional "agent_actor"`

          default: agent_actor

        - `agent_id: string`

          The agent's ID, such as "cagt_01HX...".

      - `AdminAPIKeyActor object`

        - `type: optional "admin_api_key_actor"`

          default: admin_api_key_actor

        - `admin_api_key_id: string`

        - `ip_address: string`

        - `user_agent: string`

      - `ServiceAccountActor object`

        - `type: optional "service_account_actor"`

          default: service_account_actor

        - `ip_address: string`

        - `service_account_id: string`

        - `user_agent: string`

      - `ScimDirectorySyncActor object`

        - `type: optional "scim_directory_sync_actor"`

          default: scim_directory_sync_actor

        - `directory_id: string`

        - `workos_event_id: string`

        - `idp_connection_type: optional string or null`

      - `FederatedIdentityActor object`

        A federated external workload authenticated via a verified OIDC token.

        Carries the verified issuer, subject, and audience claims from the
        presented JWT.

        - `type: optional "federated_identity_actor"`

          default: federated_identity_actor

        - `issuer: string`

        - `subject: string`

        - `audience: optional array of string`

        - `ip_address: optional string or null`

        - `user_agent: optional string or null`

      - `FederatedActor object`

        An external identity asserted by a trusted provider — a cloud-provider
        gateway or a customer-registered federation issuer — acting without an
        Anthropic-provisioned account or service account.

        - `type: optional "federated_actor"`

          default: federated_actor

        - `provider: Aws or Azure or Gcp or Oidc`

          - `Aws object`

            Asserting party: the AWS account the organization is bound to.

            - `type: optional "aws"`

              default: aws

            - `account_id: string`

            - `signed_principal: string`

              The AWS-signed ARN of the IAM principal that requested the token.

          - `Azure object`

            Asserting party: the Azure subscription the organization is bound to.

            - `type: optional "azure"`

              default: azure

            - `subscription_id: string`

          - `Gcp object`

            Asserting party: the GCP project the organization is bound to.

            - `type: optional "gcp"`

              default: gcp

            - `project_number: string`

          - `Oidc object`

            Asserting party: a customer-registered OIDC federation issuer.

            - `type: optional "oidc"`

              default: oidc

            - `issuer: optional string or null`

              The federation issuer's URL. Null when the presented credential failed verification.

        - `ip_address: optional string or null`

        - `subject: optional string or null`

          The provider's verified identifier for the caller; its form depends on the provider.

        - `user_agent: optional string or null`

      - `AttestedDeviceActor object`

        An attested mobile device authenticated via Apple App Attest.

        - `type: optional "attested_device_actor"`

          default: attested_device_actor

        - `external_client_id: string`

        - `kid_hash: string`

        - `ip_address: optional string or null`

        - `user_agent: optional string or null`

    - `report_id: string`

      The report the feedback was submitted on, e.g. "insr_01HX...".

    - `id: optional string`

      Unique identifier for the activity e.g. 'activity_abcd1234'

    - `created_at: optional string`

      When this activity occurred.

      format: date-time

    - `organization_id: optional string or null`

      Organization ID this activity is associated with

    - `organization_uuid: optional string or null`

      Organization UUID where the activity occurred. Null when the activity is not tied to an organization (for example, login and logout events or calls to the Compliance API).

  - `ClaudeInsightsReportRenamed object`

    A Smart Report was renamed, by an organization admin or by the delegate who ran it (a member the organization allowed to run reports on a limited scope).

    - `type: optional "claude_insights_report_renamed"`

      default: claude_insights_report_renamed

    - `actor: APIActor or UserActor or UnauthenticatedUserActor or 9 more`

      - `APIActor object`

        - `type: optional "api_actor"`

          default: api_actor

        - `api_key_id: string`

        - `ip_address: string`

        - `user_agent: string`

      - `UserActor object`

        - `type: optional "user_actor"`

          default: user_actor

        - `email_address: string`

          format: email

        - `ip_address: string`

        - `user_agent: string`

        - `user_id: string`

      - `UnauthenticatedUserActor object`

        - `type: optional "unauthenticated_user_actor"`

          default: unauthenticated_user_actor

        - `ip_address: string`

        - `user_agent: string`

        - `unauthenticated_email_address: optional string or null`

          format: email

      - `AnthropicActor object`

        - `type: optional "anthropic_actor"`

          default: anthropic_actor

        - `email_address: optional string or null`

          format: email

      - `SystemActor object`

        Automated background processing performed by Anthropic systems, acting
        without a user or customer credential.

        - `type: optional "system_actor"`

          default: system_actor

        - `service: optional string or null`

          Name of the automated process that performed the action, when known.

      - `AgentActor object`

        An agent acting under its own identity rather than a user's.

        - `type: optional "agent_actor"`

          default: agent_actor

        - `agent_id: string`

          The agent's ID, such as "cagt_01HX...".

      - `AdminAPIKeyActor object`

        - `type: optional "admin_api_key_actor"`

          default: admin_api_key_actor

        - `admin_api_key_id: string`

        - `ip_address: string`

        - `user_agent: string`

      - `ServiceAccountActor object`

        - `type: optional "service_account_actor"`

          default: service_account_actor

        - `ip_address: string`

        - `service_account_id: string`

        - `user_agent: string`

      - `ScimDirectorySyncActor object`

        - `type: optional "scim_directory_sync_actor"`

          default: scim_directory_sync_actor

        - `directory_id: string`

        - `workos_event_id: string`

        - `idp_connection_type: optional string or null`

      - `FederatedIdentityActor object`

        A federated external workload authenticated via a verified OIDC token.

        Carries the verified issuer, subject, and audience claims from the
        presented JWT.

        - `type: optional "federated_identity_actor"`

          default: federated_identity_actor

        - `issuer: string`

        - `subject: string`

        - `audience: optional array of string`

        - `ip_address: optional string or null`

        - `user_agent: optional string or null`

      - `FederatedActor object`

        An external identity asserted by a trusted provider — a cloud-provider
        gateway or a customer-registered federation issuer — acting without an
        Anthropic-provisioned account or service account.

        - `type: optional "federated_actor"`

          default: federated_actor

        - `provider: Aws or Azure or Gcp or Oidc`

          - `Aws object`

            Asserting party: the AWS account the organization is bound to.

            - `type: optional "aws"`

              default: aws

            - `account_id: string`

            - `signed_principal: string`

              The AWS-signed ARN of the IAM principal that requested the token.

          - `Azure object`

            Asserting party: the Azure subscription the organization is bound to.

            - `type: optional "azure"`

              default: azure

            - `subscription_id: string`

          - `Gcp object`

            Asserting party: the GCP project the organization is bound to.

            - `type: optional "gcp"`

              default: gcp

            - `project_number: string`

          - `Oidc object`

            Asserting party: a customer-registered OIDC federation issuer.

            - `type: optional "oidc"`

              default: oidc

            - `issuer: optional string or null`

              The federation issuer's URL. Null when the presented credential failed verification.

        - `ip_address: optional string or null`

        - `subject: optional string or null`

          The provider's verified identifier for the caller; its form depends on the provider.

        - `user_agent: optional string or null`

      - `AttestedDeviceActor object`

        An attested mobile device authenticated via Apple App Attest.

        - `type: optional "attested_device_actor"`

          default: attested_device_actor

        - `external_client_id: string`

        - `kid_hash: string`

        - `ip_address: optional string or null`

        - `user_agent: optional string or null`

    - `report_id: string`

      The report that was renamed, e.g. "insr_01HX...".

    - `id: optional string`

      Unique identifier for the activity e.g. 'activity_abcd1234'

    - `created_at: optional string`

      When this activity occurred.

      format: date-time

    - `organization_id: optional string or null`

      Organization ID this activity is associated with

    - `organization_uuid: optional string or null`

      Organization UUID where the activity occurred. Null when the activity is not tied to an organization (for example, login and logout events or calls to the Compliance API).

  - `ClaudeInsightsReportSharingUpdated object`

    An organization admin, or the delegate who ran the report (a member the organization allowed to run reports on a limited scope), changed who a Smart Report is shared with: the organization members who may open the report by link, and whether they may open the rendering that attributes findings to individual members.

    - `type: optional "claude_insights_report_sharing_updated"`

      default: claude_insights_report_sharing_updated

    - `actor: APIActor or UserActor or UnauthenticatedUserActor or 9 more`

      - `APIActor object`

        - `type: optional "api_actor"`

          default: api_actor

        - `api_key_id: string`

        - `ip_address: string`

        - `user_agent: string`

      - `UserActor object`

        - `type: optional "user_actor"`

          default: user_actor

        - `email_address: string`

          format: email

        - `ip_address: string`

        - `user_agent: string`

        - `user_id: string`

      - `UnauthenticatedUserActor object`

        - `type: optional "unauthenticated_user_actor"`

          default: unauthenticated_user_actor

        - `ip_address: string`

        - `user_agent: string`

        - `unauthenticated_email_address: optional string or null`

          format: email

      - `AnthropicActor object`

        - `type: optional "anthropic_actor"`

          default: anthropic_actor

        - `email_address: optional string or null`

          format: email

      - `SystemActor object`

        Automated background processing performed by Anthropic systems, acting
        without a user or customer credential.

        - `type: optional "system_actor"`

          default: system_actor

        - `service: optional string or null`

          Name of the automated process that performed the action, when known.

      - `AgentActor object`

        An agent acting under its own identity rather than a user's.

        - `type: optional "agent_actor"`

          default: agent_actor

        - `agent_id: string`

          The agent's ID, such as "cagt_01HX...".

      - `AdminAPIKeyActor object`

        - `type: optional "admin_api_key_actor"`

          default: admin_api_key_actor

        - `admin_api_key_id: string`

        - `ip_address: string`

        - `user_agent: string`

      - `ServiceAccountActor object`

        - `type: optional "service_account_actor"`

          default: service_account_actor

        - `ip_address: string`

        - `service_account_id: string`

        - `user_agent: string`

      - `ScimDirectorySyncActor object`

        - `type: optional "scim_directory_sync_actor"`

          default: scim_directory_sync_actor

        - `directory_id: string`

        - `workos_event_id: string`

        - `idp_connection_type: optional string or null`

      - `FederatedIdentityActor object`

        A federated external workload authenticated via a verified OIDC token.

        Carries the verified issuer, subject, and audience claims from the
        presented JWT.

        - `type: optional "federated_identity_actor"`

          default: federated_identity_actor

        - `issuer: string`

        - `subject: string`

        - `audience: optional array of string`

        - `ip_address: optional string or null`

        - `user_agent: optional string or null`

      - `FederatedActor object`

        An external identity asserted by a trusted provider — a cloud-provider
        gateway or a customer-registered federation issuer — acting without an
        Anthropic-provisioned account or service account.

        - `type: optional "federated_actor"`

          default: federated_actor

        - `provider: Aws or Azure or Gcp or Oidc`

          - `Aws object`

            Asserting party: the AWS account the organization is bound to.

            - `type: optional "aws"`

              default: aws

            - `account_id: string`

            - `signed_principal: string`

              The AWS-signed ARN of the IAM principal that requested the token.

          - `Azure object`

            Asserting party: the Azure subscription the organization is bound to.

            - `type: optional "azure"`

              default: azure

            - `subscription_id: string`

          - `Gcp object`

            Asserting party: the GCP project the organization is bound to.

            - `type: optional "gcp"`

              default: gcp

            - `project_number: string`

          - `Oidc object`

            Asserting party: a customer-registered OIDC federation issuer.

            - `type: optional "oidc"`

              default: oidc

            - `issuer: optional string or null`

              The federation issuer's URL. Null when the presented credential failed verification.

        - `ip_address: optional string or null`

        - `subject: optional string or null`

          The provider's verified identifier for the caller; its form depends on the provider.

        - `user_agent: optional string or null`

      - `AttestedDeviceActor object`

        An attested mobile device authenticated via Apple App Attest.

        - `type: optional "attested_device_actor"`

          default: attested_device_actor

        - `external_client_id: string`

        - `kid_hash: string`

        - `ip_address: optional string or null`

        - `user_agent: optional string or null`

    - `attributed_view_allowed: boolean`

      Whether, after the change, the members the report is shared with may open the rendering that attributes findings to individual members.

    - `report_id: string`

      The report whose sharing was changed, e.g. "insr_01HX...".

    - `id: optional string`

      Unique identifier for the activity e.g. 'activity_abcd1234'

    - `added_account_ids: optional array of string`

      The members granted access by this change, e.g. "user_01HX...".

    - `created_at: optional string`

      When this activity occurred.

      format: date-time

    - `organization_id: optional string or null`

      Organization ID this activity is associated with

    - `organization_uuid: optional string or null`

      Organization UUID where the activity occurred. Null when the activity is not tied to an organization (for example, login and logout events or calls to the Compliance API).

    - `removed_account_ids: optional array of string`

      The members whose access was removed by this change, e.g. "user_01HX...".

  - `ClaudeInsightsReportTemplateCreated object`

    An organization admin saved a new Smart Reports template that reports can be started from.

    - `type: optional "claude_insights_report_template_created"`

      default: claude_insights_report_template_created

    - `actor: APIActor or UserActor or UnauthenticatedUserActor or 9 more`

      - `APIActor object`

        - `type: optional "api_actor"`

          default: api_actor

        - `api_key_id: string`

        - `ip_address: string`

        - `user_agent: string`

      - `UserActor object`

        - `type: optional "user_actor"`

          default: user_actor

        - `email_address: string`

          format: email

        - `ip_address: string`

        - `user_agent: string`

        - `user_id: string`

      - `UnauthenticatedUserActor object`

        - `type: optional "unauthenticated_user_actor"`

          default: unauthenticated_user_actor

        - `ip_address: string`

        - `user_agent: string`

        - `unauthenticated_email_address: optional string or null`

          format: email

      - `AnthropicActor object`

        - `type: optional "anthropic_actor"`

          default: anthropic_actor

        - `email_address: optional string or null`

          format: email

      - `SystemActor object`

        Automated background processing performed by Anthropic systems, acting
        without a user or customer credential.

        - `type: optional "system_actor"`

          default: system_actor

        - `service: optional string or null`

          Name of the automated process that performed the action, when known.

      - `AgentActor object`

        An agent acting under its own identity rather than a user's.

        - `type: optional "agent_actor"`

          default: agent_actor

        - `agent_id: string`

          The agent's ID, such as "cagt_01HX...".

      - `AdminAPIKeyActor object`

        - `type: optional "admin_api_key_actor"`

          default: admin_api_key_actor

        - `admin_api_key_id: string`

        - `ip_address: string`

        - `user_agent: string`

      - `ServiceAccountActor object`

        - `type: optional "service_account_actor"`

          default: service_account_actor

        - `ip_address: string`

        - `service_account_id: string`

        - `user_agent: string`

      - `ScimDirectorySyncActor object`

        - `type: optional "scim_directory_sync_actor"`

          default: scim_directory_sync_actor

        - `directory_id: string`

        - `workos_event_id: string`

        - `idp_connection_type: optional string or null`

      - `FederatedIdentityActor object`

        A federated external workload authenticated via a verified OIDC token.

        Carries the verified issuer, subject, and audience claims from the
        presented JWT.

        - `type: optional "federated_identity_actor"`

          default: federated_identity_actor

        - `issuer: string`

        - `subject: string`

        - `audience: optional array of string`

        - `ip_address: optional string or null`

        - `user_agent: optional string or null`

      - `FederatedActor object`

        An external identity asserted by a trusted provider — a cloud-provider
        gateway or a customer-registered federation issuer — acting without an
        Anthropic-provisioned account or service account.

        - `type: optional "federated_actor"`

          default: federated_actor

        - `provider: Aws or Azure or Gcp or Oidc`

          - `Aws object`

            Asserting party: the AWS account the organization is bound to.

            - `type: optional "aws"`

              default: aws

            - `account_id: string`

            - `signed_principal: string`

              The AWS-signed ARN of the IAM principal that requested the token.

          - `Azure object`

            Asserting party: the Azure subscription the organization is bound to.

            - `type: optional "azure"`

              default: azure

            - `subscription_id: string`

          - `Gcp object`

            Asserting party: the GCP project the organization is bound to.

            - `type: optional "gcp"`

              default: gcp

            - `project_number: string`

          - `Oidc object`

            Asserting party: a customer-registered OIDC federation issuer.

            - `type: optional "oidc"`

              default: oidc

            - `issuer: optional string or null`

              The federation issuer's URL. Null when the presented credential failed verification.

        - `ip_address: optional string or null`

        - `subject: optional string or null`

          The provider's verified identifier for the caller; its form depends on the provider.

        - `user_agent: optional string or null`

      - `AttestedDeviceActor object`

        An attested mobile device authenticated via Apple App Attest.

        - `type: optional "attested_device_actor"`

          default: attested_device_actor

        - `external_client_id: string`

        - `kid_hash: string`

        - `ip_address: optional string or null`

        - `user_agent: optional string or null`

    - `template_id: string`

      The template that was created, e.g. "itpl_01HX...".

    - `id: optional string`

      Unique identifier for the activity e.g. 'activity_abcd1234'

    - `created_at: optional string`

      When this activity occurred.

      format: date-time

    - `organization_id: optional string or null`

      Organization ID this activity is associated with

    - `organization_uuid: optional string or null`

      Organization UUID where the activity occurred. Null when the activity is not tied to an organization (for example, login and logout events or calls to the Compliance API).

  - `ClaudeInsightsReportTemplateDeleted object`

    An organization admin permanently deleted one of the organization's Smart Reports templates; reports already started from it are kept.

    - `type: optional "claude_insights_report_template_deleted"`

      default: claude_insights_report_template_deleted

    - `actor: APIActor or UserActor or UnauthenticatedUserActor or 9 more`

      - `APIActor object`

        - `type: optional "api_actor"`

          default: api_actor

        - `api_key_id: string`

        - `ip_address: string`

        - `user_agent: string`

      - `UserActor object`

        - `type: optional "user_actor"`

          default: user_actor

        - `email_address: string`

          format: email

        - `ip_address: string`

        - `user_agent: string`

        - `user_id: string`

      - `UnauthenticatedUserActor object`

        - `type: optional "unauthenticated_user_actor"`

          default: unauthenticated_user_actor

        - `ip_address: string`

        - `user_agent: string`

        - `unauthenticated_email_address: optional string or null`

          format: email

      - `AnthropicActor object`

        - `type: optional "anthropic_actor"`

          default: anthropic_actor

        - `email_address: optional string or null`

          format: email

      - `SystemActor object`

        Automated background processing performed by Anthropic systems, acting
        without a user or customer credential.

        - `type: optional "system_actor"`

          default: system_actor

        - `service: optional string or null`

          Name of the automated process that performed the action, when known.

      - `AgentActor object`

        An agent acting under its own identity rather than a user's.

        - `type: optional "agent_actor"`

          default: agent_actor

        - `agent_id: string`

          The agent's ID, such as "cagt_01HX...".

      - `AdminAPIKeyActor object`

        - `type: optional "admin_api_key_actor"`

          default: admin_api_key_actor

        - `admin_api_key_id: string`

        - `ip_address: string`

        - `user_agent: string`

      - `ServiceAccountActor object`

        - `type: optional "service_account_actor"`

          default: service_account_actor

        - `ip_address: string`

        - `service_account_id: string`

        - `user_agent: string`

      - `ScimDirectorySyncActor object`

        - `type: optional "scim_directory_sync_actor"`

          default: scim_directory_sync_actor

        - `directory_id: string`

        - `workos_event_id: string`

        - `idp_connection_type: optional string or null`

      - `FederatedIdentityActor object`

        A federated external workload authenticated via a verified OIDC token.

        Carries the verified issuer, subject, and audience claims from the
        presented JWT.

        - `type: optional "federated_identity_actor"`

          default: federated_identity_actor

        - `issuer: string`

        - `subject: string`

        - `audience: optional array of string`

        - `ip_address: optional string or null`

        - `user_agent: optional string or null`

      - `FederatedActor object`

        An external identity asserted by a trusted provider — a cloud-provider
        gateway or a customer-registered federation issuer — acting without an
        Anthropic-provisioned account or service account.

        - `type: optional "federated_actor"`

          default: federated_actor

        - `provider: Aws or Azure or Gcp or Oidc`

          - `Aws object`

            Asserting party: the AWS account the organization is bound to.

            - `type: optional "aws"`

              default: aws

            - `account_id: string`

            - `signed_principal: string`

              The AWS-signed ARN of the IAM principal that requested the token.

          - `Azure object`

            Asserting party: the Azure subscription the organization is bound to.

            - `type: optional "azure"`

              default: azure

            - `subscription_id: string`

          - `Gcp object`

            Asserting party: the GCP project the organization is bound to.

            - `type: optional "gcp"`

              default: gcp

            - `project_number: string`

          - `Oidc object`

            Asserting party: a customer-registered OIDC federation issuer.

            - `type: optional "oidc"`

              default: oidc

            - `issuer: optional string or null`

              The federation issuer's URL. Null when the presented credential failed verification.

        - `ip_address: optional string or null`

        - `subject: optional string or null`

          The provider's verified identifier for the caller; its form depends on the provider.

        - `user_agent: optional string or null`

      - `AttestedDeviceActor object`

        An attested mobile device authenticated via Apple App Attest.

        - `type: optional "attested_device_actor"`

          default: attested_device_actor

        - `external_client_id: string`

        - `kid_hash: string`

        - `ip_address: optional string or null`

        - `user_agent: optional string or null`

    - `template_id: string`

      The template that was deleted, e.g. "itpl_01HX...".

    - `id: optional string`

      Unique identifier for the activity e.g. 'activity_abcd1234'

    - `created_at: optional string`

      When this activity occurred.

      format: date-time

    - `organization_id: optional string or null`

      Organization ID this activity is associated with

    - `organization_uuid: optional string or null`

      Organization UUID where the activity occurred. Null when the activity is not tied to an organization (for example, login and logout events or calls to the Compliance API).

  - `ClaudeInsightsReportTemplateUpdated object`

    An organization admin saved changes to one of the organization's Smart Reports templates.

    - `type: optional "claude_insights_report_template_updated"`

      default: claude_insights_report_template_updated

    - `actor: APIActor or UserActor or UnauthenticatedUserActor or 9 more`

      - `APIActor object`

        - `type: optional "api_actor"`

          default: api_actor

        - `api_key_id: string`

        - `ip_address: string`

        - `user_agent: string`

      - `UserActor object`

        - `type: optional "user_actor"`

          default: user_actor

        - `email_address: string`

          format: email

        - `ip_address: string`

        - `user_agent: string`

        - `user_id: string`

      - `UnauthenticatedUserActor object`

        - `type: optional "unauthenticated_user_actor"`

          default: unauthenticated_user_actor

        - `ip_address: string`

        - `user_agent: string`

        - `unauthenticated_email_address: optional string or null`

          format: email

      - `AnthropicActor object`

        - `type: optional "anthropic_actor"`

          default: anthropic_actor

        - `email_address: optional string or null`

          format: email

      - `SystemActor object`

        Automated background processing performed by Anthropic systems, acting
        without a user or customer credential.

        - `type: optional "system_actor"`

          default: system_actor

        - `service: optional string or null`

          Name of the automated process that performed the action, when known.

      - `AgentActor object`

        An agent acting under its own identity rather than a user's.

        - `type: optional "agent_actor"`

          default: agent_actor

        - `agent_id: string`

          The agent's ID, such as "cagt_01HX...".

      - `AdminAPIKeyActor object`

        - `type: optional "admin_api_key_actor"`

          default: admin_api_key_actor

        - `admin_api_key_id: string`

        - `ip_address: string`

        - `user_agent: string`

      - `ServiceAccountActor object`

        - `type: optional "service_account_actor"`

          default: service_account_actor

        - `ip_address: string`

        - `service_account_id: string`

        - `user_agent: string`

      - `ScimDirectorySyncActor object`

        - `type: optional "scim_directory_sync_actor"`

          default: scim_directory_sync_actor

        - `directory_id: string`

        - `workos_event_id: string`

        - `idp_connection_type: optional string or null`

      - `FederatedIdentityActor object`

        A federated external workload authenticated via a verified OIDC token.

        Carries the verified issuer, subject, and audience claims from the
        presented JWT.

        - `type: optional "federated_identity_actor"`

          default: federated_identity_actor

        - `issuer: string`

        - `subject: string`

        - `audience: optional array of string`

        - `ip_address: optional string or null`

        - `user_agent: optional string or null`

      - `FederatedActor object`

        An external identity asserted by a trusted provider — a cloud-provider
        gateway or a customer-registered federation issuer — acting without an
        Anthropic-provisioned account or service account.

        - `type: optional "federated_actor"`

          default: federated_actor

        - `provider: Aws or Azure or Gcp or Oidc`

          - `Aws object`

            Asserting party: the AWS account the organization is bound to.

            - `type: optional "aws"`

              default: aws

            - `account_id: string`

            - `signed_principal: string`

              The AWS-signed ARN of the IAM principal that requested the token.

          - `Azure object`

            Asserting party: the Azure subscription the organization is bound to.

            - `type: optional "azure"`

              default: azure

            - `subscription_id: string`

          - `Gcp object`

            Asserting party: the GCP project the organization is bound to.

            - `type: optional "gcp"`

              default: gcp

            - `project_number: string`

          - `Oidc object`

            Asserting party: a customer-registered OIDC federation issuer.

            - `type: optional "oidc"`

              default: oidc

            - `issuer: optional string or null`

              The federation issuer's URL. Null when the presented credential failed verification.

        - `ip_address: optional string or null`

        - `subject: optional string or null`

          The provider's verified identifier for the caller; its form depends on the provider.

        - `user_agent: optional string or null`

      - `AttestedDeviceActor object`

        An attested mobile device authenticated via Apple App Attest.

        - `type: optional "attested_device_actor"`

          default: attested_device_actor

        - `external_client_id: string`

        - `kid_hash: string`

        - `ip_address: optional string or null`

        - `user_agent: optional string or null`

    - `template_id: string`

      The template that was changed, e.g. "itpl_01HX...".

    - `version: number`

      The template's version number after this save: its first save is version 1, and each later save adds one.

    - `id: optional string`

      Unique identifier for the activity e.g. 'activity_abcd1234'

    - `created_at: optional string`

      When this activity occurred.

      format: date-time

    - `organization_id: optional string or null`

      Organization ID this activity is associated with

    - `organization_uuid: optional string or null`

      Organization UUID where the activity occurred. Null when the activity is not tied to an organization (for example, login and logout events or calls to the Compliance API).

  - `ClaudeInsightsReportTriggered object`

    A Smart Report was triggered by an organization admin, or by a delegate: a member the organization allowed to run reports on a limited scope. A Smart Report is an aggregate analysis of the organization's usage over a date range, optionally scoped to one or more directory groups, to a directory attribute's values, or to product surfaces.

    - `type: optional "claude_insights_report_triggered"`

      default: claude_insights_report_triggered

    - `actor: APIActor or UserActor or UnauthenticatedUserActor or 9 more`

      - `APIActor object`

        - `type: optional "api_actor"`

          default: api_actor

        - `api_key_id: string`

        - `ip_address: string`

        - `user_agent: string`

      - `UserActor object`

        - `type: optional "user_actor"`

          default: user_actor

        - `email_address: string`

          format: email

        - `ip_address: string`

        - `user_agent: string`

        - `user_id: string`

      - `UnauthenticatedUserActor object`

        - `type: optional "unauthenticated_user_actor"`

          default: unauthenticated_user_actor

        - `ip_address: string`

        - `user_agent: string`

        - `unauthenticated_email_address: optional string or null`

          format: email

      - `AnthropicActor object`

        - `type: optional "anthropic_actor"`

          default: anthropic_actor

        - `email_address: optional string or null`

          format: email

      - `SystemActor object`

        Automated background processing performed by Anthropic systems, acting
        without a user or customer credential.

        - `type: optional "system_actor"`

          default: system_actor

        - `service: optional string or null`

          Name of the automated process that performed the action, when known.

      - `AgentActor object`

        An agent acting under its own identity rather than a user's.

        - `type: optional "agent_actor"`

          default: agent_actor

        - `agent_id: string`

          The agent's ID, such as "cagt_01HX...".

      - `AdminAPIKeyActor object`

        - `type: optional "admin_api_key_actor"`

          default: admin_api_key_actor

        - `admin_api_key_id: string`

        - `ip_address: string`

        - `user_agent: string`

      - `ServiceAccountActor object`

        - `type: optional "service_account_actor"`

          default: service_account_actor

        - `ip_address: string`

        - `service_account_id: string`

        - `user_agent: string`

      - `ScimDirectorySyncActor object`

        - `type: optional "scim_directory_sync_actor"`

          default: scim_directory_sync_actor

        - `directory_id: string`

        - `workos_event_id: string`

        - `idp_connection_type: optional string or null`

      - `FederatedIdentityActor object`

        A federated external workload authenticated via a verified OIDC token.

        Carries the verified issuer, subject, and audience claims from the
        presented JWT.

        - `type: optional "federated_identity_actor"`

          default: federated_identity_actor

        - `issuer: string`

        - `subject: string`

        - `audience: optional array of string`

        - `ip_address: optional string or null`

        - `user_agent: optional string or null`

      - `FederatedActor object`

        An external identity asserted by a trusted provider — a cloud-provider
        gateway or a customer-registered federation issuer — acting without an
        Anthropic-provisioned account or service account.

        - `type: optional "federated_actor"`

          default: federated_actor

        - `provider: Aws or Azure or Gcp or Oidc`

          - `Aws object`

            Asserting party: the AWS account the organization is bound to.

            - `type: optional "aws"`

              default: aws

            - `account_id: string`

            - `signed_principal: string`

              The AWS-signed ARN of the IAM principal that requested the token.

          - `Azure object`

            Asserting party: the Azure subscription the organization is bound to.

            - `type: optional "azure"`

              default: azure

            - `subscription_id: string`

          - `Gcp object`

            Asserting party: the GCP project the organization is bound to.

            - `type: optional "gcp"`

              default: gcp

            - `project_number: string`

          - `Oidc object`

            Asserting party: a customer-registered OIDC federation issuer.

            - `type: optional "oidc"`

              default: oidc

            - `issuer: optional string or null`

              The federation issuer's URL. Null when the presented credential failed verification.

        - `ip_address: optional string or null`

        - `subject: optional string or null`

          The provider's verified identifier for the caller; its form depends on the provider.

        - `user_agent: optional string or null`

      - `AttestedDeviceActor object`

        An attested mobile device authenticated via Apple App Attest.

        - `type: optional "attested_device_actor"`

          default: attested_device_actor

        - `external_client_id: string`

        - `kid_hash: string`

        - `ip_address: optional string or null`

        - `user_agent: optional string or null`

    - `report_id: string`

      The report that was triggered, e.g. "insr_01HX...".

    - `id: optional string`

      Unique identifier for the activity e.g. 'activity_abcd1234'

    - `admission_arm: optional "admin" or "delegate" or "unspecified" or null`

      How the member who triggered the report was admitted: an organization admin or a delegate. Not set on events recorded before this field existed.

      - `"admin"`

      - `"delegate"`

      - `"unspecified"`

    - `created_at: optional string`

      When this activity occurred.

      format: date-time

    - `end_date: optional string or null`

      Last day (ISO 8601 date) of the date range the report covers, when specified.

    - `organization_id: optional string or null`

      Organization ID this activity is associated with

    - `organization_uuid: optional string or null`

      Organization UUID where the activity occurred. Null when the activity is not tied to an organization (for example, login and logout events or calls to the Compliance API).

    - `products: optional array of string`

      Product surfaces the report was scoped to, for example "chat", "cc" (Claude Code) or "cowork". Empty when the report covers all products.

    - `requester_account_id: optional string or null`

      The member who triggered the report, e.g. "user_01HX...". Not set on events recorded before this field existed.

    - `resolved_population: optional number or null`

      How many accounts the directory listed under the selected groups or attribute values when the report was triggered. Not set for a report covering the whole organization, nor on events recorded before this field existed.

    - `scim_group_ids: optional array of string`

      Directory groups the report was scoped to. Empty when the report covers the whole organization.

    - `scope_attribute: optional string or null`

      Directory attribute ("department" / "cost_center") the report was scoped to. Unset when the report is not attribute-scoped.

    - `scope_attribute_values: optional array of string`

      The selected values of that attribute as the directory carries them (customer directory text). Empty when the report is not attribute-scoped.

    - `scope_kind: optional "attribute" or "groups" or "unspecified" or "whole_organization" or null`

      What the report's population was scoped to. Not set on events recorded before this field existed.

      - `"attribute"`

      - `"groups"`

      - `"unspecified"`

      - `"whole_organization"`

    - `start_date: optional string or null`

      First day (ISO 8601 date) of the date range the report covers, when specified.

  - `ClaudeInsightsReportUnarchived object`

    An archived Smart Report was restored to the organization's default report list, by an organization admin or by the delegate who ran it (a member the organization allowed to run reports on a limited scope).

    - `type: optional "claude_insights_report_unarchived"`

      default: claude_insights_report_unarchived

    - `actor: APIActor or UserActor or UnauthenticatedUserActor or 9 more`

      - `APIActor object`

        - `type: optional "api_actor"`

          default: api_actor

        - `api_key_id: string`

        - `ip_address: string`

        - `user_agent: string`

      - `UserActor object`

        - `type: optional "user_actor"`

          default: user_actor

        - `email_address: string`

          format: email

        - `ip_address: string`

        - `user_agent: string`

        - `user_id: string`

      - `UnauthenticatedUserActor object`

        - `type: optional "unauthenticated_user_actor"`

          default: unauthenticated_user_actor

        - `ip_address: string`

        - `user_agent: string`

        - `unauthenticated_email_address: optional string or null`

          format: email

      - `AnthropicActor object`

        - `type: optional "anthropic_actor"`

          default: anthropic_actor

        - `email_address: optional string or null`

          format: email

      - `SystemActor object`

        Automated background processing performed by Anthropic systems, acting
        without a user or customer credential.

        - `type: optional "system_actor"`

          default: system_actor

        - `service: optional string or null`

          Name of the automated process that performed the action, when known.

      - `AgentActor object`

        An agent acting under its own identity rather than a user's.

        - `type: optional "agent_actor"`

          default: agent_actor

        - `agent_id: string`

          The agent's ID, such as "cagt_01HX...".

      - `AdminAPIKeyActor object`

        - `type: optional "admin_api_key_actor"`

          default: admin_api_key_actor

        - `admin_api_key_id: string`

        - `ip_address: string`

        - `user_agent: string`

      - `ServiceAccountActor object`

        - `type: optional "service_account_actor"`

          default: service_account_actor

        - `ip_address: string`

        - `service_account_id: string`

        - `user_agent: string`

      - `ScimDirectorySyncActor object`

        - `type: optional "scim_directory_sync_actor"`

          default: scim_directory_sync_actor

        - `directory_id: string`

        - `workos_event_id: string`

        - `idp_connection_type: optional string or null`

      - `FederatedIdentityActor object`

        A federated external workload authenticated via a verified OIDC token.

        Carries the verified issuer, subject, and audience claims from the
        presented JWT.

        - `type: optional "federated_identity_actor"`

          default: federated_identity_actor

        - `issuer: string`

        - `subject: string`

        - `audience: optional array of string`

        - `ip_address: optional string or null`

        - `user_agent: optional string or null`

      - `FederatedActor object`

        An external identity asserted by a trusted provider — a cloud-provider
        gateway or a customer-registered federation issuer — acting without an
        Anthropic-provisioned account or service account.

        - `type: optional "federated_actor"`

          default: federated_actor

        - `provider: Aws or Azure or Gcp or Oidc`

          - `Aws object`

            Asserting party: the AWS account the organization is bound to.

            - `type: optional "aws"`

              default: aws

            - `account_id: string`

            - `signed_principal: string`

              The AWS-signed ARN of the IAM principal that requested the token.

          - `Azure object`

            Asserting party: the Azure subscription the organization is bound to.

            - `type: optional "azure"`

              default: azure

            - `subscription_id: string`

          - `Gcp object`

            Asserting party: the GCP project the organization is bound to.

            - `type: optional "gcp"`

              default: gcp

            - `project_number: string`

          - `Oidc object`

            Asserting party: a customer-registered OIDC federation issuer.

            - `type: optional "oidc"`

              default: oidc

            - `issuer: optional string or null`

              The federation issuer's URL. Null when the presented credential failed verification.

        - `ip_address: optional string or null`

        - `subject: optional string or null`

          The provider's verified identifier for the caller; its form depends on the provider.

        - `user_agent: optional string or null`

      - `AttestedDeviceActor object`

        An attested mobile device authenticated via Apple App Attest.

        - `type: optional "attested_device_actor"`

          default: attested_device_actor

        - `external_client_id: string`

        - `kid_hash: string`

        - `ip_address: optional string or null`

        - `user_agent: optional string or null`

    - `report_id: string`

      The report that was restored, e.g. "insr_01HX...".

    - `id: optional string`

      Unique identifier for the activity e.g. 'activity_abcd1234'

    - `created_at: optional string`

      When this activity occurred.

      format: date-time

    - `organization_id: optional string or null`

      Organization ID this activity is associated with

    - `organization_uuid: optional string or null`

      Organization UUID where the activity occurred. Null when the activity is not tied to an organization (for example, login and logout events or calls to the Compliance API).

  - `ClaudeInsightsReportViewed object`

    A Smart Report was viewed or downloaded in its default rendering, which identifies no member of the organization (viewing or downloading the rendering that attributes findings to individual members is recorded as a separate activity).

    - `type: optional "claude_insights_report_viewed"`

      default: claude_insights_report_viewed

    - `actor: APIActor or UserActor or UnauthenticatedUserActor or 9 more`

      - `APIActor object`

        - `type: optional "api_actor"`

          default: api_actor

        - `api_key_id: string`

        - `ip_address: string`

        - `user_agent: string`

      - `UserActor object`

        - `type: optional "user_actor"`

          default: user_actor

        - `email_address: string`

          format: email

        - `ip_address: string`

        - `user_agent: string`

        - `user_id: string`

      - `UnauthenticatedUserActor object`

        - `type: optional "unauthenticated_user_actor"`

          default: unauthenticated_user_actor

        - `ip_address: string`

        - `user_agent: string`

        - `unauthenticated_email_address: optional string or null`

          format: email

      - `AnthropicActor object`

        - `type: optional "anthropic_actor"`

          default: anthropic_actor

        - `email_address: optional string or null`

          format: email

      - `SystemActor object`

        Automated background processing performed by Anthropic systems, acting
        without a user or customer credential.

        - `type: optional "system_actor"`

          default: system_actor

        - `service: optional string or null`

          Name of the automated process that performed the action, when known.

      - `AgentActor object`

        An agent acting under its own identity rather than a user's.

        - `type: optional "agent_actor"`

          default: agent_actor

        - `agent_id: string`

          The agent's ID, such as "cagt_01HX...".

      - `AdminAPIKeyActor object`

        - `type: optional "admin_api_key_actor"`

          default: admin_api_key_actor

        - `admin_api_key_id: string`

        - `ip_address: string`

        - `user_agent: string`

      - `ServiceAccountActor object`

        - `type: optional "service_account_actor"`

          default: service_account_actor

        - `ip_address: string`

        - `service_account_id: string`

        - `user_agent: string`

      - `ScimDirectorySyncActor object`

        - `type: optional "scim_directory_sync_actor"`

          default: scim_directory_sync_actor

        - `directory_id: string`

        - `workos_event_id: string`

        - `idp_connection_type: optional string or null`

      - `FederatedIdentityActor object`

        A federated external workload authenticated via a verified OIDC token.

        Carries the verified issuer, subject, and audience claims from the
        presented JWT.

        - `type: optional "federated_identity_actor"`

          default: federated_identity_actor

        - `issuer: string`

        - `subject: string`

        - `audience: optional array of string`

        - `ip_address: optional string or null`

        - `user_agent: optional string or null`

      - `FederatedActor object`

        An external identity asserted by a trusted provider — a cloud-provider
        gateway or a customer-registered federation issuer — acting without an
        Anthropic-provisioned account or service account.

        - `type: optional "federated_actor"`

          default: federated_actor

        - `provider: Aws or Azure or Gcp or Oidc`

          - `Aws object`

            Asserting party: the AWS account the organization is bound to.

            - `type: optional "aws"`

              default: aws

            - `account_id: string`

            - `signed_principal: string`

              The AWS-signed ARN of the IAM principal that requested the token.

          - `Azure object`

            Asserting party: the Azure subscription the organization is bound to.

            - `type: optional "azure"`

              default: azure

            - `subscription_id: string`

          - `Gcp object`

            Asserting party: the GCP project the organization is bound to.

            - `type: optional "gcp"`

              default: gcp

            - `project_number: string`

          - `Oidc object`

            Asserting party: a customer-registered OIDC federation issuer.

            - `type: optional "oidc"`

              default: oidc

            - `issuer: optional string or null`

              The federation issuer's URL. Null when the presented credential failed verification.

        - `ip_address: optional string or null`

        - `subject: optional string or null`

          The provider's verified identifier for the caller; its form depends on the provider.

        - `user_agent: optional string or null`

      - `AttestedDeviceActor object`

        An attested mobile device authenticated via Apple App Attest.

        - `type: optional "attested_device_actor"`

          default: attested_device_actor

        - `external_client_id: string`

        - `kid_hash: string`

        - `ip_address: optional string or null`

        - `user_agent: optional string or null`

    - `report_id: string`

      The report that was viewed, e.g. "insr_01HX...".

    - `id: optional string`

      Unique identifier for the activity e.g. 'activity_abcd1234'

    - `admission_arm: optional "admin" or "delegate" or "share_recipient" or "unspecified" or null`

      How the member who viewed the report was admitted: an organization admin, a delegate (a member allowed to run reports on a limited scope), or a member the report was shared with.

      - `"admin"`

      - `"delegate"`

      - `"share_recipient"`

      - `"unspecified"`

    - `created_at: optional string`

      When this activity occurred.

      format: date-time

    - `organization_id: optional string or null`

      Organization ID this activity is associated with

    - `organization_uuid: optional string or null`

      Organization UUID where the activity occurred. Null when the activity is not tied to an organization (for example, login and logout events or calls to the Compliance API).

  - `ClaudeInsightsResourceAccessUpdated object`

    Which directory groups, or which values of one directory attribute, a member may run Smart Reports on (the member's delegated scope) changed: an organization admin set or revoked it, or Smart Reports itself (a system actor) revoked it when the member left the organization.

    - `type: optional "claude_insights_resource_access_updated"`

      default: claude_insights_resource_access_updated

    - `account_id: string`

      The member whose delegated scope changed, e.g. "user_01HX...".

    - `actor: APIActor or UserActor or UnauthenticatedUserActor or 9 more`

      - `APIActor object`

        - `type: optional "api_actor"`

          default: api_actor

        - `api_key_id: string`

        - `ip_address: string`

        - `user_agent: string`

      - `UserActor object`

        - `type: optional "user_actor"`

          default: user_actor

        - `email_address: string`

          format: email

        - `ip_address: string`

        - `user_agent: string`

        - `user_id: string`

      - `UnauthenticatedUserActor object`

        - `type: optional "unauthenticated_user_actor"`

          default: unauthenticated_user_actor

        - `ip_address: string`

        - `user_agent: string`

        - `unauthenticated_email_address: optional string or null`

          format: email

      - `AnthropicActor object`

        - `type: optional "anthropic_actor"`

          default: anthropic_actor

        - `email_address: optional string or null`

          format: email

      - `SystemActor object`

        Automated background processing performed by Anthropic systems, acting
        without a user or customer credential.

        - `type: optional "system_actor"`

          default: system_actor

        - `service: optional string or null`

          Name of the automated process that performed the action, when known.

      - `AgentActor object`

        An agent acting under its own identity rather than a user's.

        - `type: optional "agent_actor"`

          default: agent_actor

        - `agent_id: string`

          The agent's ID, such as "cagt_01HX...".

      - `AdminAPIKeyActor object`

        - `type: optional "admin_api_key_actor"`

          default: admin_api_key_actor

        - `admin_api_key_id: string`

        - `ip_address: string`

        - `user_agent: string`

      - `ServiceAccountActor object`

        - `type: optional "service_account_actor"`

          default: service_account_actor

        - `ip_address: string`

        - `service_account_id: string`

        - `user_agent: string`

      - `ScimDirectorySyncActor object`

        - `type: optional "scim_directory_sync_actor"`

          default: scim_directory_sync_actor

        - `directory_id: string`

        - `workos_event_id: string`

        - `idp_connection_type: optional string or null`

      - `FederatedIdentityActor object`

        A federated external workload authenticated via a verified OIDC token.

        Carries the verified issuer, subject, and audience claims from the
        presented JWT.

        - `type: optional "federated_identity_actor"`

          default: federated_identity_actor

        - `issuer: string`

        - `subject: string`

        - `audience: optional array of string`

        - `ip_address: optional string or null`

        - `user_agent: optional string or null`

      - `FederatedActor object`

        An external identity asserted by a trusted provider — a cloud-provider
        gateway or a customer-registered federation issuer — acting without an
        Anthropic-provisioned account or service account.

        - `type: optional "federated_actor"`

          default: federated_actor

        - `provider: Aws or Azure or Gcp or Oidc`

          - `Aws object`

            Asserting party: the AWS account the organization is bound to.

            - `type: optional "aws"`

              default: aws

            - `account_id: string`

            - `signed_principal: string`

              The AWS-signed ARN of the IAM principal that requested the token.

          - `Azure object`

            Asserting party: the Azure subscription the organization is bound to.

            - `type: optional "azure"`

              default: azure

            - `subscription_id: string`

          - `Gcp object`

            Asserting party: the GCP project the organization is bound to.

            - `type: optional "gcp"`

              default: gcp

            - `project_number: string`

          - `Oidc object`

            Asserting party: a customer-registered OIDC federation issuer.

            - `type: optional "oidc"`

              default: oidc

            - `issuer: optional string or null`

              The federation issuer's URL. Null when the presented credential failed verification.

        - `ip_address: optional string or null`

        - `subject: optional string or null`

          The provider's verified identifier for the caller; its form depends on the provider.

        - `user_agent: optional string or null`

      - `AttestedDeviceActor object`

        An attested mobile device authenticated via Apple App Attest.

        - `type: optional "attested_device_actor"`

          default: attested_device_actor

        - `external_client_id: string`

        - `kid_hash: string`

        - `ip_address: optional string or null`

        - `user_agent: optional string or null`

    - `id: optional string`

      Unique identifier for the activity e.g. 'activity_abcd1234'

    - `added_scim_group_ids: optional array of string`

      Directory groups this change added to the member's scope.

    - `added_scope_attribute: optional string or null`

      Directory attribute ("department" / "cost_center") of the added values below. Unset when no attribute value was added.

    - `added_scope_attribute_values: optional array of string`

      The values of that attribute this change added, as the directory carries them (customer directory text).

    - `created_at: optional string`

      When this activity occurred.

      format: date-time

    - `organization_id: optional string or null`

      Organization ID this activity is associated with

    - `organization_uuid: optional string or null`

      Organization UUID where the activity occurred. Null when the activity is not tied to an organization (for example, login and logout events or calls to the Compliance API).

    - `removed_scim_group_ids: optional array of string`

      Directory groups this change removed from the member's scope.

    - `removed_scope_attribute: optional string or null`

      Directory attribute of the removed values below. Unset when no attribute value was removed.

    - `removed_scope_attribute_values: optional array of string`

      The values of that attribute this change removed.

  - `ClaudePluginArchiveAccessed object`

    A version archive of a member-owned plugin, containing that member's own files, was downloaded.

    - `type: optional "claude_plugin_archive_accessed"`

      default: claude_plugin_archive_accessed

    - `actor: APIActor or UserActor or UnauthenticatedUserActor or 9 more`

      - `APIActor object`

        - `type: optional "api_actor"`

          default: api_actor

        - `api_key_id: string`

        - `ip_address: string`

        - `user_agent: string`

      - `UserActor object`

        - `type: optional "user_actor"`

          default: user_actor

        - `email_address: string`

          format: email

        - `ip_address: string`

        - `user_agent: string`

        - `user_id: string`

      - `UnauthenticatedUserActor object`

        - `type: optional "unauthenticated_user_actor"`

          default: unauthenticated_user_actor

        - `ip_address: string`

        - `user_agent: string`

        - `unauthenticated_email_address: optional string or null`

          format: email

      - `AnthropicActor object`

        - `type: optional "anthropic_actor"`

          default: anthropic_actor

        - `email_address: optional string or null`

          format: email

      - `SystemActor object`

        Automated background processing performed by Anthropic systems, acting
        without a user or customer credential.

        - `type: optional "system_actor"`

          default: system_actor

        - `service: optional string or null`

          Name of the automated process that performed the action, when known.

      - `AgentActor object`

        An agent acting under its own identity rather than a user's.

        - `type: optional "agent_actor"`

          default: agent_actor

        - `agent_id: string`

          The agent's ID, such as "cagt_01HX...".

      - `AdminAPIKeyActor object`

        - `type: optional "admin_api_key_actor"`

          default: admin_api_key_actor

        - `admin_api_key_id: string`

        - `ip_address: string`

        - `user_agent: string`

      - `ServiceAccountActor object`

        - `type: optional "service_account_actor"`

          default: service_account_actor

        - `ip_address: string`

        - `service_account_id: string`

        - `user_agent: string`

      - `ScimDirectorySyncActor object`

        - `type: optional "scim_directory_sync_actor"`

          default: scim_directory_sync_actor

        - `directory_id: string`

        - `workos_event_id: string`

        - `idp_connection_type: optional string or null`

      - `FederatedIdentityActor object`

        A federated external workload authenticated via a verified OIDC token.

        Carries the verified issuer, subject, and audience claims from the
        presented JWT.

        - `type: optional "federated_identity_actor"`

          default: federated_identity_actor

        - `issuer: string`

        - `subject: string`

        - `audience: optional array of string`

        - `ip_address: optional string or null`

        - `user_agent: optional string or null`

      - `FederatedActor object`

        An external identity asserted by a trusted provider — a cloud-provider
        gateway or a customer-registered federation issuer — acting without an
        Anthropic-provisioned account or service account.

        - `type: optional "federated_actor"`

          default: federated_actor

        - `provider: Aws or Azure or Gcp or Oidc`

          - `Aws object`

            Asserting party: the AWS account the organization is bound to.

            - `type: optional "aws"`

              default: aws

            - `account_id: string`

            - `signed_principal: string`

              The AWS-signed ARN of the IAM principal that requested the token.

          - `Azure object`

            Asserting party: the Azure subscription the organization is bound to.

            - `type: optional "azure"`

              default: azure

            - `subscription_id: string`

          - `Gcp object`

            Asserting party: the GCP project the organization is bound to.

            - `type: optional "gcp"`

              default: gcp

            - `project_number: string`

          - `Oidc object`

            Asserting party: a customer-registered OIDC federation issuer.

            - `type: optional "oidc"`

              default: oidc

            - `issuer: optional string or null`

              The federation issuer's URL. Null when the presented credential failed verification.

        - `ip_address: optional string or null`

        - `subject: optional string or null`

          The provider's verified identifier for the caller; its form depends on the provider.

        - `user_agent: optional string or null`

      - `AttestedDeviceActor object`

        An attested mobile device authenticated via Apple App Attest.

        - `type: optional "attested_device_actor"`

          default: attested_device_actor

        - `external_client_id: string`

        - `kid_hash: string`

        - `ip_address: optional string or null`

        - `user_agent: optional string or null`

    - `marketplace_id: string`

      The member's personal marketplace the plugin belongs to.

    - `owner_user_id: string`

      The member who owns the plugin.

    - `plugin_id: string`

      The plugin whose archive was downloaded.

    - `plugin_version_id: string`

      The version whose archive was downloaded.

    - `id: optional string`

      Unique identifier for the activity e.g. 'activity_abcd1234'

    - `created_at: optional string`

      When this activity occurred.

      format: date-time

    - `organization_id: optional string or null`

      Organization ID this activity is associated with

    - `organization_uuid: optional string or null`

      Organization UUID where the activity occurred. Null when the activity is not tied to an organization (for example, login and logout events or calls to the Compliance API).

  - `ClaudePluginDownloaded object`

    The archive of the plugin version a member was served was downloaded to install or update the plugin in one of the member's Claude apps (Claude in the browser, the Claude desktop app, Claude Code, or a cloud session). Recorded when the member explicitly installs, updates or downloads the plugin (user_action), and when a fetch creates the member's install record for the plugin — its first delivery to them, whether a background sync of a plugin distributed to them or their own first install, which then carries both records (first_delivery). A plugin the member enabled in Claude is on the feed as claude_plugin_enabled and its later delivery by a client's background sync is not recorded again; nor are re-syncs, or fetches that only display the plugin's files in the browser.

    - `type: optional "claude_plugin_downloaded"`

      default: claude_plugin_downloaded

    - `actor: APIActor or UserActor or UnauthenticatedUserActor or 9 more`

      - `APIActor object`

        - `type: optional "api_actor"`

          default: api_actor

        - `api_key_id: string`

        - `ip_address: string`

        - `user_agent: string`

      - `UserActor object`

        - `type: optional "user_actor"`

          default: user_actor

        - `email_address: string`

          format: email

        - `ip_address: string`

        - `user_agent: string`

        - `user_id: string`

      - `UnauthenticatedUserActor object`

        - `type: optional "unauthenticated_user_actor"`

          default: unauthenticated_user_actor

        - `ip_address: string`

        - `user_agent: string`

        - `unauthenticated_email_address: optional string or null`

          format: email

      - `AnthropicActor object`

        - `type: optional "anthropic_actor"`

          default: anthropic_actor

        - `email_address: optional string or null`

          format: email

      - `SystemActor object`

        Automated background processing performed by Anthropic systems, acting
        without a user or customer credential.

        - `type: optional "system_actor"`

          default: system_actor

        - `service: optional string or null`

          Name of the automated process that performed the action, when known.

      - `AgentActor object`

        An agent acting under its own identity rather than a user's.

        - `type: optional "agent_actor"`

          default: agent_actor

        - `agent_id: string`

          The agent's ID, such as "cagt_01HX...".

      - `AdminAPIKeyActor object`

        - `type: optional "admin_api_key_actor"`

          default: admin_api_key_actor

        - `admin_api_key_id: string`

        - `ip_address: string`

        - `user_agent: string`

      - `ServiceAccountActor object`

        - `type: optional "service_account_actor"`

          default: service_account_actor

        - `ip_address: string`

        - `service_account_id: string`

        - `user_agent: string`

      - `ScimDirectorySyncActor object`

        - `type: optional "scim_directory_sync_actor"`

          default: scim_directory_sync_actor

        - `directory_id: string`

        - `workos_event_id: string`

        - `idp_connection_type: optional string or null`

      - `FederatedIdentityActor object`

        A federated external workload authenticated via a verified OIDC token.

        Carries the verified issuer, subject, and audience claims from the
        presented JWT.

        - `type: optional "federated_identity_actor"`

          default: federated_identity_actor

        - `issuer: string`

        - `subject: string`

        - `audience: optional array of string`

        - `ip_address: optional string or null`

        - `user_agent: optional string or null`

      - `FederatedActor object`

        An external identity asserted by a trusted provider — a cloud-provider
        gateway or a customer-registered federation issuer — acting without an
        Anthropic-provisioned account or service account.

        - `type: optional "federated_actor"`

          default: federated_actor

        - `provider: Aws or Azure or Gcp or Oidc`

          - `Aws object`

            Asserting party: the AWS account the organization is bound to.

            - `type: optional "aws"`

              default: aws

            - `account_id: string`

            - `signed_principal: string`

              The AWS-signed ARN of the IAM principal that requested the token.

          - `Azure object`

            Asserting party: the Azure subscription the organization is bound to.

            - `type: optional "azure"`

              default: azure

            - `subscription_id: string`

          - `Gcp object`

            Asserting party: the GCP project the organization is bound to.

            - `type: optional "gcp"`

              default: gcp

            - `project_number: string`

          - `Oidc object`

            Asserting party: a customer-registered OIDC federation issuer.

            - `type: optional "oidc"`

              default: oidc

            - `issuer: optional string or null`

              The federation issuer's URL. Null when the presented credential failed verification.

        - `ip_address: optional string or null`

        - `subject: optional string or null`

          The provider's verified identifier for the caller; its form depends on the provider.

        - `user_agent: optional string or null`

      - `AttestedDeviceActor object`

        An attested mobile device authenticated via Apple App Attest.

        - `type: optional "attested_device_actor"`

          default: attested_device_actor

        - `external_client_id: string`

        - `kid_hash: string`

        - `ip_address: optional string or null`

        - `user_agent: optional string or null`

    - `marketplace_id: string`

      The marketplace the plugin belongs to.

    - `plugin_id: string`

      The plugin that was downloaded.

    - `id: optional string`

      Unique identifier for the activity e.g. 'activity_abcd1234'

    - `created_at: optional string`

      When this activity occurred.

      format: date-time

    - `organization_id: optional string or null`

      Organization ID this activity is associated with

    - `organization_uuid: optional string or null`

      Organization UUID where the activity occurred. Null when the activity is not tied to an organization (for example, login and logout events or calls to the Compliance API).

    - `plugin_version_id: optional string or null`

      The version whose archive was downloaded; unset for a plugin that predates version records.

    - `reason: optional "first_delivery" or "unspecified" or "user_action" or null`

      Why this download was recorded: the member's explicit action, or the archive's first delivery to them.

      - `"first_delivery"`

      - `"unspecified"`

      - `"user_action"`

  - `ClaudePluginListedWebRequestSitesAccepted object`

    The new sites in a plugin version were accepted for the organization by an admin, so Claude can reach them.

    - `type: optional "claude_plugin_listed_web_request_sites_accepted"`

      default: claude_plugin_listed_web_request_sites_accepted

    - `actor: APIActor or UserActor or UnauthenticatedUserActor or 9 more`

      - `APIActor object`

        - `type: optional "api_actor"`

          default: api_actor

        - `api_key_id: string`

        - `ip_address: string`

        - `user_agent: string`

      - `UserActor object`

        - `type: optional "user_actor"`

          default: user_actor

        - `email_address: string`

          format: email

        - `ip_address: string`

        - `user_agent: string`

        - `user_id: string`

      - `UnauthenticatedUserActor object`

        - `type: optional "unauthenticated_user_actor"`

          default: unauthenticated_user_actor

        - `ip_address: string`

        - `user_agent: string`

        - `unauthenticated_email_address: optional string or null`

          format: email

      - `AnthropicActor object`

        - `type: optional "anthropic_actor"`

          default: anthropic_actor

        - `email_address: optional string or null`

          format: email

      - `SystemActor object`

        Automated background processing performed by Anthropic systems, acting
        without a user or customer credential.

        - `type: optional "system_actor"`

          default: system_actor

        - `service: optional string or null`

          Name of the automated process that performed the action, when known.

      - `AgentActor object`

        An agent acting under its own identity rather than a user's.

        - `type: optional "agent_actor"`

          default: agent_actor

        - `agent_id: string`

          The agent's ID, such as "cagt_01HX...".

      - `AdminAPIKeyActor object`

        - `type: optional "admin_api_key_actor"`

          default: admin_api_key_actor

        - `admin_api_key_id: string`

        - `ip_address: string`

        - `user_agent: string`

      - `ServiceAccountActor object`

        - `type: optional "service_account_actor"`

          default: service_account_actor

        - `ip_address: string`

        - `service_account_id: string`

        - `user_agent: string`

      - `ScimDirectorySyncActor object`

        - `type: optional "scim_directory_sync_actor"`

          default: scim_directory_sync_actor

        - `directory_id: string`

        - `workos_event_id: string`

        - `idp_connection_type: optional string or null`

      - `FederatedIdentityActor object`

        A federated external workload authenticated via a verified OIDC token.

        Carries the verified issuer, subject, and audience claims from the
        presented JWT.

        - `type: optional "federated_identity_actor"`

          default: federated_identity_actor

        - `issuer: string`

        - `subject: string`

        - `audience: optional array of string`

        - `ip_address: optional string or null`

        - `user_agent: optional string or null`

      - `FederatedActor object`

        An external identity asserted by a trusted provider — a cloud-provider
        gateway or a customer-registered federation issuer — acting without an
        Anthropic-provisioned account or service account.

        - `type: optional "federated_actor"`

          default: federated_actor

        - `provider: Aws or Azure or Gcp or Oidc`

          - `Aws object`

            Asserting party: the AWS account the organization is bound to.

            - `type: optional "aws"`

              default: aws

            - `account_id: string`

            - `signed_principal: string`

              The AWS-signed ARN of the IAM principal that requested the token.

          - `Azure object`

            Asserting party: the Azure subscription the organization is bound to.

            - `type: optional "azure"`

              default: azure

            - `subscription_id: string`

          - `Gcp object`

            Asserting party: the GCP project the organization is bound to.

            - `type: optional "gcp"`

              default: gcp

            - `project_number: string`

          - `Oidc object`

            Asserting party: a customer-registered OIDC federation issuer.

            - `type: optional "oidc"`

              default: oidc

            - `issuer: optional string or null`

              The federation issuer's URL. Null when the presented credential failed verification.

        - `ip_address: optional string or null`

        - `subject: optional string or null`

          The provider's verified identifier for the caller; its form depends on the provider.

        - `user_agent: optional string or null`

      - `AttestedDeviceActor object`

        An attested mobile device authenticated via Apple App Attest.

        - `type: optional "attested_device_actor"`

          default: attested_device_actor

        - `external_client_id: string`

        - `kid_hash: string`

        - `ip_address: optional string or null`

        - `user_agent: optional string or null`

    - `marketplace_id: string`

      The marketplace the plugin belongs to.

    - `opened_site_count: number`

      How many sites this change opened for the organization.

    - `plugin_id: string`

      The plugin whose new sites were accepted.

    - `plugin_version_id: string`

      The version whose sites were accepted.

    - `id: optional string`

      Unique identifier for the activity e.g. 'activity_abcd1234'

    - `created_at: optional string`

      When this activity occurred.

      format: date-time

    - `organization_id: optional string or null`

      Organization ID this activity is associated with

    - `organization_uuid: optional string or null`

      Organization UUID where the activity occurred. Null when the activity is not tied to an organization (for example, login and logout events or calls to the Compliance API).

    - `previous_plugin_version_id: optional string or null`

      The version whose sites the organization had accepted before this change. Unset when there was none.

  - `ClaudePluginSecurityScanOverrideUpdated object`

    An administrator allowed a plugin version despite its security scan's verdict, or that allowance was revoked.

    - `type: optional "claude_plugin_security_scan_override_updated"`

      default: claude_plugin_security_scan_override_updated

    - `action: "allowed" or "revoked" or "unspecified"`

      Whether the allowance was recorded or revoked.

      - `"allowed"`

      - `"revoked"`

      - `"unspecified"`

    - `actor: APIActor or UserActor or UnauthenticatedUserActor or 9 more`

      - `APIActor object`

        - `type: optional "api_actor"`

          default: api_actor

        - `api_key_id: string`

        - `ip_address: string`

        - `user_agent: string`

      - `UserActor object`

        - `type: optional "user_actor"`

          default: user_actor

        - `email_address: string`

          format: email

        - `ip_address: string`

        - `user_agent: string`

        - `user_id: string`

      - `UnauthenticatedUserActor object`

        - `type: optional "unauthenticated_user_actor"`

          default: unauthenticated_user_actor

        - `ip_address: string`

        - `user_agent: string`

        - `unauthenticated_email_address: optional string or null`

          format: email

      - `AnthropicActor object`

        - `type: optional "anthropic_actor"`

          default: anthropic_actor

        - `email_address: optional string or null`

          format: email

      - `SystemActor object`

        Automated background processing performed by Anthropic systems, acting
        without a user or customer credential.

        - `type: optional "system_actor"`

          default: system_actor

        - `service: optional string or null`

          Name of the automated process that performed the action, when known.

      - `AgentActor object`

        An agent acting under its own identity rather than a user's.

        - `type: optional "agent_actor"`

          default: agent_actor

        - `agent_id: string`

          The agent's ID, such as "cagt_01HX...".

      - `AdminAPIKeyActor object`

        - `type: optional "admin_api_key_actor"`

          default: admin_api_key_actor

        - `admin_api_key_id: string`

        - `ip_address: string`

        - `user_agent: string`

      - `ServiceAccountActor object`

        - `type: optional "service_account_actor"`

          default: service_account_actor

        - `ip_address: string`

        - `service_account_id: string`

        - `user_agent: string`

      - `ScimDirectorySyncActor object`

        - `type: optional "scim_directory_sync_actor"`

          default: scim_directory_sync_actor

        - `directory_id: string`

        - `workos_event_id: string`

        - `idp_connection_type: optional string or null`

      - `FederatedIdentityActor object`

        A federated external workload authenticated via a verified OIDC token.

        Carries the verified issuer, subject, and audience claims from the
        presented JWT.

        - `type: optional "federated_identity_actor"`

          default: federated_identity_actor

        - `issuer: string`

        - `subject: string`

        - `audience: optional array of string`

        - `ip_address: optional string or null`

        - `user_agent: optional string or null`

      - `FederatedActor object`

        An external identity asserted by a trusted provider — a cloud-provider
        gateway or a customer-registered federation issuer — acting without an
        Anthropic-provisioned account or service account.

        - `type: optional "federated_actor"`

          default: federated_actor

        - `provider: Aws or Azure or Gcp or Oidc`

          - `Aws object`

            Asserting party: the AWS account the organization is bound to.

            - `type: optional "aws"`

              default: aws

            - `account_id: string`

            - `signed_principal: string`

              The AWS-signed ARN of the IAM principal that requested the token.

          - `Azure object`

            Asserting party: the Azure subscription the organization is bound to.

            - `type: optional "azure"`

              default: azure

            - `subscription_id: string`

          - `Gcp object`

            Asserting party: the GCP project the organization is bound to.

            - `type: optional "gcp"`

              default: gcp

            - `project_number: string`

          - `Oidc object`

            Asserting party: a customer-registered OIDC federation issuer.

            - `type: optional "oidc"`

              default: oidc

            - `issuer: optional string or null`

              The federation issuer's URL. Null when the presented credential failed verification.

        - `ip_address: optional string or null`

        - `subject: optional string or null`

          The provider's verified identifier for the caller; its form depends on the provider.

        - `user_agent: optional string or null`

      - `AttestedDeviceActor object`

        An attested mobile device authenticated via Apple App Attest.

        - `type: optional "attested_device_actor"`

          default: attested_device_actor

        - `external_client_id: string`

        - `kid_hash: string`

        - `ip_address: optional string or null`

        - `user_agent: optional string or null`

    - `marketplace_id: string`

      The marketplace the plugin belongs to.

    - `plugin_id: string`

      Identifier of the plugin.

    - `plugin_version: string`

      Version of the plugin the decision applies to, as the security scan reported it.

    - `plugin_version_id: string`

      Identifier of the plugin version the decision applies to.

    - `revocation_reason: "admin" or "superseded" or "unspecified"`

      Why the allowance was revoked: admin when an administrator revoked it; superseded when the system revoked it because a newer completed scan replaced the allowed one or the allowed scan was no longer on record; unspecified when the allowance was recorded. The system records a superseded revocation only when an administrator next allows or revokes on the version, so the event can come long after the allowance stopped applying, or not at all.

      - `"admin"`

      - `"superseded"`

      - `"unspecified"`

    - `scan_id: string`

      Identifier of the security scan whose verdict the decision applies to.

    - `id: optional string`

      Unique identifier for the activity e.g. 'activity_abcd1234'

    - `allowed_at: optional string or null`

      When the allowance was recorded (on a revocation, when the revoked allowance had been recorded).

      format: date-time

    - `allowed_by_user_id: optional string or null`

      On a revocation, the administrator who had recorded the allowance; null on an allow, where the event's actor is the administrator who allowed it.

    - `created_at: optional string`

      When this activity occurred.

      format: date-time

    - `organization_id: optional string or null`

      Organization ID this activity is associated with

    - `organization_uuid: optional string or null`

      Organization UUID where the activity occurred. Null when the activity is not tied to an organization (for example, login and logout events or calls to the Compliance API).

    - `scan: optional object or null`

      A snapshot of the security scan in effect for the version at that moment; null when the version had no scan or the scan's result could not be read.

      - `assessment: "fail" or "pass" or "unknown" or 2 more`

        The Anthropic security scan's own verdict.

        - `"fail"`

        - `"pass"`

        - `"unknown"`

        - `"unspecified"`

        - `"warn"`

      - `combined_assessment: "fail" or "pass" or "unknown" or 2 more`

        The scan's overall verdict; never less strict than assessment. From least to most strict: pass, warn, unknown, fail.

        - `"fail"`

        - `"pass"`

        - `"unknown"`

        - `"unspecified"`

        - `"warn"`

      - `scan_id: string`

        Identifier of the scan described here. It differs from the event's scan_id when a newer completed scan had replaced the allowed one, or the allowed scan was no longer on record.

      - `content_hash: optional string or null`

        A fingerprint of the scanned files: scans with the same value scanned the same content. Null when the scan had not completed, or was recorded before fingerprints were kept.

      - `reason: optional string or null`

        The main reason code behind the scan's own warn or fail verdict, for example "covert-record-tampering".

      - `secondary_reasons: optional array of string`

        Further reason codes the scan reported.

  - `ClaudePluginServedVersionUpdated object`

    A plugin's served version was updated: an administrator or the owner chose a version, a saved or synchronized version became the served version, or an accepted library submission was published into the plugin.

    - `type: optional "claude_plugin_served_version_updated"`

      default: claude_plugin_served_version_updated

    - `actor: APIActor or UserActor or UnauthenticatedUserActor or 9 more`

      - `APIActor object`

        - `type: optional "api_actor"`

          default: api_actor

        - `api_key_id: string`

        - `ip_address: string`

        - `user_agent: string`

      - `UserActor object`

        - `type: optional "user_actor"`

          default: user_actor

        - `email_address: string`

          format: email

        - `ip_address: string`

        - `user_agent: string`

        - `user_id: string`

      - `UnauthenticatedUserActor object`

        - `type: optional "unauthenticated_user_actor"`

          default: unauthenticated_user_actor

        - `ip_address: string`

        - `user_agent: string`

        - `unauthenticated_email_address: optional string or null`

          format: email

      - `AnthropicActor object`

        - `type: optional "anthropic_actor"`

          default: anthropic_actor

        - `email_address: optional string or null`

          format: email

      - `SystemActor object`

        Automated background processing performed by Anthropic systems, acting
        without a user or customer credential.

        - `type: optional "system_actor"`

          default: system_actor

        - `service: optional string or null`

          Name of the automated process that performed the action, when known.

      - `AgentActor object`

        An agent acting under its own identity rather than a user's.

        - `type: optional "agent_actor"`

          default: agent_actor

        - `agent_id: string`

          The agent's ID, such as "cagt_01HX...".

      - `AdminAPIKeyActor object`

        - `type: optional "admin_api_key_actor"`

          default: admin_api_key_actor

        - `admin_api_key_id: string`

        - `ip_address: string`

        - `user_agent: string`

      - `ServiceAccountActor object`

        - `type: optional "service_account_actor"`

          default: service_account_actor

        - `ip_address: string`

        - `service_account_id: string`

        - `user_agent: string`

      - `ScimDirectorySyncActor object`

        - `type: optional "scim_directory_sync_actor"`

          default: scim_directory_sync_actor

        - `directory_id: string`

        - `workos_event_id: string`

        - `idp_connection_type: optional string or null`

      - `FederatedIdentityActor object`

        A federated external workload authenticated via a verified OIDC token.

        Carries the verified issuer, subject, and audience claims from the
        presented JWT.

        - `type: optional "federated_identity_actor"`

          default: federated_identity_actor

        - `issuer: string`

        - `subject: string`

        - `audience: optional array of string`

        - `ip_address: optional string or null`

        - `user_agent: optional string or null`

      - `FederatedActor object`

        An external identity asserted by a trusted provider — a cloud-provider
        gateway or a customer-registered federation issuer — acting without an
        Anthropic-provisioned account or service account.

        - `type: optional "federated_actor"`

          default: federated_actor

        - `provider: Aws or Azure or Gcp or Oidc`

          - `Aws object`

            Asserting party: the AWS account the organization is bound to.

            - `type: optional "aws"`

              default: aws

            - `account_id: string`

            - `signed_principal: string`

              The AWS-signed ARN of the IAM principal that requested the token.

          - `Azure object`

            Asserting party: the Azure subscription the organization is bound to.

            - `type: optional "azure"`

              default: azure

            - `subscription_id: string`

          - `Gcp object`

            Asserting party: the GCP project the organization is bound to.

            - `type: optional "gcp"`

              default: gcp

            - `project_number: string`

          - `Oidc object`

            Asserting party: a customer-registered OIDC federation issuer.

            - `type: optional "oidc"`

              default: oidc

            - `issuer: optional string or null`

              The federation issuer's URL. Null when the presented credential failed verification.

        - `ip_address: optional string or null`

        - `subject: optional string or null`

          The provider's verified identifier for the caller; its form depends on the provider.

        - `user_agent: optional string or null`

      - `AttestedDeviceActor object`

        An attested mobile device authenticated via Apple App Attest.

        - `type: optional "attested_device_actor"`

          default: attested_device_actor

        - `external_client_id: string`

        - `kid_hash: string`

        - `ip_address: optional string or null`

        - `user_agent: optional string or null`

    - `marketplace_id: string`

      The marketplace the plugin belongs to.

    - `plugin_id: string`

      The plugin whose served version was updated.

    - `to_plugin_version_id: string`

      The served version after the update.

    - `trigger: "library_publish" or "manual" or "marketplace_sync" or 2 more`

      What caused the update.

      - `"library_publish"`

      - `"manual"`

      - `"marketplace_sync"`

      - `"save"`

      - `"unspecified"`

    - `id: optional string`

      Unique identifier for the activity e.g. 'activity_abcd1234'

    - `created_at: optional string`

      When this activity occurred.

      format: date-time

    - `from_plugin_version_id: optional string or null`

      The served version before the update; the same as to_plugin_version_id when the update kept the served version. Unset when the plugin had no served version.

    - `organization_id: optional string or null`

      Organization ID this activity is associated with

    - `organization_uuid: optional string or null`

      Organization UUID where the activity occurred. Null when the activity is not tied to an organization (for example, login and logout events or calls to the Compliance API).

  - `ClaudePluginVersionCreated object`

    A new version of a plugin was created.

    - `type: optional "claude_plugin_version_created"`

      default: claude_plugin_version_created

    - `actor: APIActor or UserActor or UnauthenticatedUserActor or 9 more`

      - `APIActor object`

        - `type: optional "api_actor"`

          default: api_actor

        - `api_key_id: string`

        - `ip_address: string`

        - `user_agent: string`

      - `UserActor object`

        - `type: optional "user_actor"`

          default: user_actor

        - `email_address: string`

          format: email

        - `ip_address: string`

        - `user_agent: string`

        - `user_id: string`

      - `UnauthenticatedUserActor object`

        - `type: optional "unauthenticated_user_actor"`

          default: unauthenticated_user_actor

        - `ip_address: string`

        - `user_agent: string`

        - `unauthenticated_email_address: optional string or null`

          format: email

      - `AnthropicActor object`

        - `type: optional "anthropic_actor"`

          default: anthropic_actor

        - `email_address: optional string or null`

          format: email

      - `SystemActor object`

        Automated background processing performed by Anthropic systems, acting
        without a user or customer credential.

        - `type: optional "system_actor"`

          default: system_actor

        - `service: optional string or null`

          Name of the automated process that performed the action, when known.

      - `AgentActor object`

        An agent acting under its own identity rather than a user's.

        - `type: optional "agent_actor"`

          default: agent_actor

        - `agent_id: string`

          The agent's ID, such as "cagt_01HX...".

      - `AdminAPIKeyActor object`

        - `type: optional "admin_api_key_actor"`

          default: admin_api_key_actor

        - `admin_api_key_id: string`

        - `ip_address: string`

        - `user_agent: string`

      - `ServiceAccountActor object`

        - `type: optional "service_account_actor"`

          default: service_account_actor

        - `ip_address: string`

        - `service_account_id: string`

        - `user_agent: string`

      - `ScimDirectorySyncActor object`

        - `type: optional "scim_directory_sync_actor"`

          default: scim_directory_sync_actor

        - `directory_id: string`

        - `workos_event_id: string`

        - `idp_connection_type: optional string or null`

      - `FederatedIdentityActor object`

        A federated external workload authenticated via a verified OIDC token.

        Carries the verified issuer, subject, and audience claims from the
        presented JWT.

        - `type: optional "federated_identity_actor"`

          default: federated_identity_actor

        - `issuer: string`

        - `subject: string`

        - `audience: optional array of string`

        - `ip_address: optional string or null`

        - `user_agent: optional string or null`

      - `FederatedActor object`

        An external identity asserted by a trusted provider — a cloud-provider
        gateway or a customer-registered federation issuer — acting without an
        Anthropic-provisioned account or service account.

        - `type: optional "federated_actor"`

          default: federated_actor

        - `provider: Aws or Azure or Gcp or Oidc`

          - `Aws object`

            Asserting party: the AWS account the organization is bound to.

            - `type: optional "aws"`

              default: aws

            - `account_id: string`

            - `signed_principal: string`

              The AWS-signed ARN of the IAM principal that requested the token.

          - `Azure object`

            Asserting party: the Azure subscription the organization is bound to.

            - `type: optional "azure"`

              default: azure

            - `subscription_id: string`

          - `Gcp object`

            Asserting party: the GCP project the organization is bound to.

            - `type: optional "gcp"`

              default: gcp

            - `project_number: string`

          - `Oidc object`

            Asserting party: a customer-registered OIDC federation issuer.

            - `type: optional "oidc"`

              default: oidc

            - `issuer: optional string or null`

              The federation issuer's URL. Null when the presented credential failed verification.

        - `ip_address: optional string or null`

        - `subject: optional string or null`

          The provider's verified identifier for the caller; its form depends on the provider.

        - `user_agent: optional string or null`

      - `AttestedDeviceActor object`

        An attested mobile device authenticated via Apple App Attest.

        - `type: optional "attested_device_actor"`

          default: attested_device_actor

        - `external_client_id: string`

        - `kid_hash: string`

        - `ip_address: optional string or null`

        - `user_agent: optional string or null`

    - `is_initial_version: boolean`

      Whether this version also created the plugin (its first version).

    - `marketplace_id: string`

      The marketplace the plugin belongs to.

    - `origin: "library_publish" or "marketplace_sync" or "unspecified" or "upload"`

      How the version came to exist.

      - `"library_publish"`

      - `"marketplace_sync"`

      - `"unspecified"`

      - `"upload"`

    - `plugin_id: string`

      The plugin that gained a version.

    - `plugin_version_id: string`

      The new version.

    - `id: optional string`

      Unique identifier for the activity e.g. 'activity_abcd1234'

    - `became_served_version: optional boolean or null`

      Whether this became the plugin's served version as soon as it was created; if so, there may be no claude_plugin_served_version_updated record for the change. When false, the served version stayed as it was, and making this the served version later is recorded as claude_plugin_served_version_updated.

    - `created_at: optional string`

      When this activity occurred.

      format: date-time

    - `organization_id: optional string or null`

      Organization ID this activity is associated with

    - `organization_uuid: optional string or null`

      Organization UUID where the activity occurred. Null when the activity is not tied to an organization (for example, login and logout events or calls to the Compliance API).

  - `ClaudeProjectSyncSourceCreated object`

    A sync source was connected to a Claude project's knowledge base.

    - `type: optional "claude_project_sync_source_created"`

      default: claude_project_sync_source_created

    - `actor: APIActor or UserActor or UnauthenticatedUserActor or 9 more`

      - `APIActor object`

        - `type: optional "api_actor"`

          default: api_actor

        - `api_key_id: string`

        - `ip_address: string`

        - `user_agent: string`

      - `UserActor object`

        - `type: optional "user_actor"`

          default: user_actor

        - `email_address: string`

          format: email

        - `ip_address: string`

        - `user_agent: string`

        - `user_id: string`

      - `UnauthenticatedUserActor object`

        - `type: optional "unauthenticated_user_actor"`

          default: unauthenticated_user_actor

        - `ip_address: string`

        - `user_agent: string`

        - `unauthenticated_email_address: optional string or null`

          format: email

      - `AnthropicActor object`

        - `type: optional "anthropic_actor"`

          default: anthropic_actor

        - `email_address: optional string or null`

          format: email

      - `SystemActor object`

        Automated background processing performed by Anthropic systems, acting
        without a user or customer credential.

        - `type: optional "system_actor"`

          default: system_actor

        - `service: optional string or null`

          Name of the automated process that performed the action, when known.

      - `AgentActor object`

        An agent acting under its own identity rather than a user's.

        - `type: optional "agent_actor"`

          default: agent_actor

        - `agent_id: string`

          The agent's ID, such as "cagt_01HX...".

      - `AdminAPIKeyActor object`

        - `type: optional "admin_api_key_actor"`

          default: admin_api_key_actor

        - `admin_api_key_id: string`

        - `ip_address: string`

        - `user_agent: string`

      - `ServiceAccountActor object`

        - `type: optional "service_account_actor"`

          default: service_account_actor

        - `ip_address: string`

        - `service_account_id: string`

        - `user_agent: string`

      - `ScimDirectorySyncActor object`

        - `type: optional "scim_directory_sync_actor"`

          default: scim_directory_sync_actor

        - `directory_id: string`

        - `workos_event_id: string`

        - `idp_connection_type: optional string or null`

      - `FederatedIdentityActor object`

        A federated external workload authenticated via a verified OIDC token.

        Carries the verified issuer, subject, and audience claims from the
        presented JWT.

        - `type: optional "federated_identity_actor"`

          default: federated_identity_actor

        - `issuer: string`

        - `subject: string`

        - `audience: optional array of string`

        - `ip_address: optional string or null`

        - `user_agent: optional string or null`

      - `FederatedActor object`

        An external identity asserted by a trusted provider — a cloud-provider
        gateway or a customer-registered federation issuer — acting without an
        Anthropic-provisioned account or service account.

        - `type: optional "federated_actor"`

          default: federated_actor

        - `provider: Aws or Azure or Gcp or Oidc`

          - `Aws object`

            Asserting party: the AWS account the organization is bound to.

            - `type: optional "aws"`

              default: aws

            - `account_id: string`

            - `signed_principal: string`

              The AWS-signed ARN of the IAM principal that requested the token.

          - `Azure object`

            Asserting party: the Azure subscription the organization is bound to.

            - `type: optional "azure"`

              default: azure

            - `subscription_id: string`

          - `Gcp object`

            Asserting party: the GCP project the organization is bound to.

            - `type: optional "gcp"`

              default: gcp

            - `project_number: string`

          - `Oidc object`

            Asserting party: a customer-registered OIDC federation issuer.

            - `type: optional "oidc"`

              default: oidc

            - `issuer: optional string or null`

              The federation issuer's URL. Null when the presented credential failed verification.

        - `ip_address: optional string or null`

        - `subject: optional string or null`

          The provider's verified identifier for the caller; its form depends on the provider.

        - `user_agent: optional string or null`

      - `AttestedDeviceActor object`

        An attested mobile device authenticated via Apple App Attest.

        - `type: optional "attested_device_actor"`

          default: attested_device_actor

        - `external_client_id: string`

        - `kid_hash: string`

        - `ip_address: optional string or null`

        - `user_agent: optional string or null`

    - `claude_project_id: string`

      Tagged ID of the project the sync source was connected to.

    - `claude_project_sync_source_id: string`

      Tagged ID of the per-project sync source that was created.

    - `provider: string`

      The external provider backing the sync source, e.g. `github`, `google_drive`, `outline`, `slack`, `salesforce`, `google_calendar`, `gmail`, `asana`, or `mcp_resources`.

    - `id: optional string`

      Unique identifier for the activity e.g. 'activity_abcd1234'

    - `created_at: optional string`

      When this activity occurred.

      format: date-time

    - `organization_id: optional string or null`

      Organization ID this activity is associated with

    - `organization_uuid: optional string or null`

      Organization UUID where the activity occurred. Null when the activity is not tied to an organization (for example, login and logout events or calls to the Compliance API).

    - `resource_descriptor: optional string or null`

      A short provider-specific identifier for the external resource that was connected, e.g. `owner/repo` for GitHub or a file ID for Google Drive.

  - `ClaudeProjectSyncSourceDeleted object`

    A sync source was disconnected from a Claude project's knowledge base.

    - `type: optional "claude_project_sync_source_deleted"`

      default: claude_project_sync_source_deleted

    - `actor: APIActor or UserActor or UnauthenticatedUserActor or 9 more`

      - `APIActor object`

        - `type: optional "api_actor"`

          default: api_actor

        - `api_key_id: string`

        - `ip_address: string`

        - `user_agent: string`

      - `UserActor object`

        - `type: optional "user_actor"`

          default: user_actor

        - `email_address: string`

          format: email

        - `ip_address: string`

        - `user_agent: string`

        - `user_id: string`

      - `UnauthenticatedUserActor object`

        - `type: optional "unauthenticated_user_actor"`

          default: unauthenticated_user_actor

        - `ip_address: string`

        - `user_agent: string`

        - `unauthenticated_email_address: optional string or null`

          format: email

      - `AnthropicActor object`

        - `type: optional "anthropic_actor"`

          default: anthropic_actor

        - `email_address: optional string or null`

          format: email

      - `SystemActor object`

        Automated background processing performed by Anthropic systems, acting
        without a user or customer credential.

        - `type: optional "system_actor"`

          default: system_actor

        - `service: optional string or null`

          Name of the automated process that performed the action, when known.

      - `AgentActor object`

        An agent acting under its own identity rather than a user's.

        - `type: optional "agent_actor"`

          default: agent_actor

        - `agent_id: string`

          The agent's ID, such as "cagt_01HX...".

      - `AdminAPIKeyActor object`

        - `type: optional "admin_api_key_actor"`

          default: admin_api_key_actor

        - `admin_api_key_id: string`

        - `ip_address: string`

        - `user_agent: string`

      - `ServiceAccountActor object`

        - `type: optional "service_account_actor"`

          default: service_account_actor

        - `ip_address: string`

        - `service_account_id: string`

        - `user_agent: string`

      - `ScimDirectorySyncActor object`

        - `type: optional "scim_directory_sync_actor"`

          default: scim_directory_sync_actor

        - `directory_id: string`

        - `workos_event_id: string`

        - `idp_connection_type: optional string or null`

      - `FederatedIdentityActor object`

        A federated external workload authenticated via a verified OIDC token.

        Carries the verified issuer, subject, and audience claims from the
        presented JWT.

        - `type: optional "federated_identity_actor"`

          default: federated_identity_actor

        - `issuer: string`

        - `subject: string`

        - `audience: optional array of string`

        - `ip_address: optional string or null`

        - `user_agent: optional string or null`

      - `FederatedActor object`

        An external identity asserted by a trusted provider — a cloud-provider
        gateway or a customer-registered federation issuer — acting without an
        Anthropic-provisioned account or service account.

        - `type: optional "federated_actor"`

          default: federated_actor

        - `provider: Aws or Azure or Gcp or Oidc`

          - `Aws object`

            Asserting party: the AWS account the organization is bound to.

            - `type: optional "aws"`

              default: aws

            - `account_id: string`

            - `signed_principal: string`

              The AWS-signed ARN of the IAM principal that requested the token.

          - `Azure object`

            Asserting party: the Azure subscription the organization is bound to.

            - `type: optional "azure"`

              default: azure

            - `subscription_id: string`

          - `Gcp object`

            Asserting party: the GCP project the organization is bound to.

            - `type: optional "gcp"`

              default: gcp

            - `project_number: string`

          - `Oidc object`

            Asserting party: a customer-registered OIDC federation issuer.

            - `type: optional "oidc"`

              default: oidc

            - `issuer: optional string or null`

              The federation issuer's URL. Null when the presented credential failed verification.

        - `ip_address: optional string or null`

        - `subject: optional string or null`

          The provider's verified identifier for the caller; its form depends on the provider.

        - `user_agent: optional string or null`

      - `AttestedDeviceActor object`

        An attested mobile device authenticated via Apple App Attest.

        - `type: optional "attested_device_actor"`

          default: attested_device_actor

        - `external_client_id: string`

        - `kid_hash: string`

        - `ip_address: optional string or null`

        - `user_agent: optional string or null`

    - `claude_project_id: string`

      Tagged ID of the project the sync source was disconnected from.

    - `claude_project_sync_source_id: string`

      Tagged ID of the per-project sync source that was deleted.

    - `provider: string`

      The external provider backing the sync source. Always `unspecified` for deletion events.

    - `id: optional string`

      Unique identifier for the activity e.g. 'activity_abcd1234'

    - `created_at: optional string`

      When this activity occurred.

      format: date-time

    - `organization_id: optional string or null`

      Organization ID this activity is associated with

    - `organization_uuid: optional string or null`

      Organization UUID where the activity occurred. Null when the activity is not tied to an organization (for example, login and logout events or calls to the Compliance API).

  - `ClaudeProjectSyncSourceUpdated object`

    A Claude project sync source's configuration was updated.

    - `type: optional "claude_project_sync_source_updated"`

      default: claude_project_sync_source_updated

    - `actor: APIActor or UserActor or UnauthenticatedUserActor or 9 more`

      - `APIActor object`

        - `type: optional "api_actor"`

          default: api_actor

        - `api_key_id: string`

        - `ip_address: string`

        - `user_agent: string`

      - `UserActor object`

        - `type: optional "user_actor"`

          default: user_actor

        - `email_address: string`

          format: email

        - `ip_address: string`

        - `user_agent: string`

        - `user_id: string`

      - `UnauthenticatedUserActor object`

        - `type: optional "unauthenticated_user_actor"`

          default: unauthenticated_user_actor

        - `ip_address: string`

        - `user_agent: string`

        - `unauthenticated_email_address: optional string or null`

          format: email

      - `AnthropicActor object`

        - `type: optional "anthropic_actor"`

          default: anthropic_actor

        - `email_address: optional string or null`

          format: email

      - `SystemActor object`

        Automated background processing performed by Anthropic systems, acting
        without a user or customer credential.

        - `type: optional "system_actor"`

          default: system_actor

        - `service: optional string or null`

          Name of the automated process that performed the action, when known.

      - `AgentActor object`

        An agent acting under its own identity rather than a user's.

        - `type: optional "agent_actor"`

          default: agent_actor

        - `agent_id: string`

          The agent's ID, such as "cagt_01HX...".

      - `AdminAPIKeyActor object`

        - `type: optional "admin_api_key_actor"`

          default: admin_api_key_actor

        - `admin_api_key_id: string`

        - `ip_address: string`

        - `user_agent: string`

      - `ServiceAccountActor object`

        - `type: optional "service_account_actor"`

          default: service_account_actor

        - `ip_address: string`

        - `service_account_id: string`

        - `user_agent: string`

      - `ScimDirectorySyncActor object`

        - `type: optional "scim_directory_sync_actor"`

          default: scim_directory_sync_actor

        - `directory_id: string`

        - `workos_event_id: string`

        - `idp_connection_type: optional string or null`

      - `FederatedIdentityActor object`

        A federated external workload authenticated via a verified OIDC token.

        Carries the verified issuer, subject, and audience claims from the
        presented JWT.

        - `type: optional "federated_identity_actor"`

          default: federated_identity_actor

        - `issuer: string`

        - `subject: string`

        - `audience: optional array of string`

        - `ip_address: optional string or null`

        - `user_agent: optional string or null`

      - `FederatedActor object`

        An external identity asserted by a trusted provider — a cloud-provider
        gateway or a customer-registered federation issuer — acting without an
        Anthropic-provisioned account or service account.

        - `type: optional "federated_actor"`

          default: federated_actor

        - `provider: Aws or Azure or Gcp or Oidc`

          - `Aws object`

            Asserting party: the AWS account the organization is bound to.

            - `type: optional "aws"`

              default: aws

            - `account_id: string`

            - `signed_principal: string`

              The AWS-signed ARN of the IAM principal that requested the token.

          - `Azure object`

            Asserting party: the Azure subscription the organization is bound to.

            - `type: optional "azure"`

              default: azure

            - `subscription_id: string`

          - `Gcp object`

            Asserting party: the GCP project the organization is bound to.

            - `type: optional "gcp"`

              default: gcp

            - `project_number: string`

          - `Oidc object`

            Asserting party: a customer-registered OIDC federation issuer.

            - `type: optional "oidc"`

              default: oidc

            - `issuer: optional string or null`

              The federation issuer's URL. Null when the presented credential failed verification.

        - `ip_address: optional string or null`

        - `subject: optional string or null`

          The provider's verified identifier for the caller; its form depends on the provider.

        - `user_agent: optional string or null`

      - `AttestedDeviceActor object`

        An attested mobile device authenticated via Apple App Attest.

        - `type: optional "attested_device_actor"`

          default: attested_device_actor

        - `external_client_id: string`

        - `kid_hash: string`

        - `ip_address: optional string or null`

        - `user_agent: optional string or null`

    - `claude_project_id: string`

      Tagged ID of the project the sync source belongs to.

    - `claude_project_sync_source_id: string`

      Tagged ID of the per-project sync source that was updated.

    - `provider: string`

      The external provider backing the sync source, e.g. `github`, `google_drive`, `outline`, `slack`, `salesforce`, `google_calendar`, `gmail`, `asana`, or `mcp_resources`.

    - `id: optional string`

      Unique identifier for the activity e.g. 'activity_abcd1234'

    - `config_changed: optional boolean or null`

      Whether the update changed the stored sync-source configuration, including sync settings such as path filters. False for a re-sync or a metadata-only refresh of the same resource.

    - `created_at: optional string`

      When this activity occurred.

      format: date-time

    - `organization_id: optional string or null`

      Organization ID this activity is associated with

    - `organization_uuid: optional string or null`

      Organization UUID where the activity occurred. Null when the activity is not tied to an organization (for example, login and logout events or calls to the Compliance API).

    - `resource_descriptor: optional string or null`

      A short provider-specific identifier for the external resource after the update, e.g. `owner/repo` for GitHub or a file ID for Google Drive.

  - `ClaudeProjectTagKeyCreated object`

    A tag key for Claude projects, such as a cost code, was created.

    - `type: optional "claude_project_tag_key_created"`

      default: claude_project_tag_key_created

    - `actor: APIActor or UserActor or UnauthenticatedUserActor or 9 more`

      - `APIActor object`

        - `type: optional "api_actor"`

          default: api_actor

        - `api_key_id: string`

        - `ip_address: string`

        - `user_agent: string`

      - `UserActor object`

        - `type: optional "user_actor"`

          default: user_actor

        - `email_address: string`

          format: email

        - `ip_address: string`

        - `user_agent: string`

        - `user_id: string`

      - `UnauthenticatedUserActor object`

        - `type: optional "unauthenticated_user_actor"`

          default: unauthenticated_user_actor

        - `ip_address: string`

        - `user_agent: string`

        - `unauthenticated_email_address: optional string or null`

          format: email

      - `AnthropicActor object`

        - `type: optional "anthropic_actor"`

          default: anthropic_actor

        - `email_address: optional string or null`

          format: email

      - `SystemActor object`

        Automated background processing performed by Anthropic systems, acting
        without a user or customer credential.

        - `type: optional "system_actor"`

          default: system_actor

        - `service: optional string or null`

          Name of the automated process that performed the action, when known.

      - `AgentActor object`

        An agent acting under its own identity rather than a user's.

        - `type: optional "agent_actor"`

          default: agent_actor

        - `agent_id: string`

          The agent's ID, such as "cagt_01HX...".

      - `AdminAPIKeyActor object`

        - `type: optional "admin_api_key_actor"`

          default: admin_api_key_actor

        - `admin_api_key_id: string`

        - `ip_address: string`

        - `user_agent: string`

      - `ServiceAccountActor object`

        - `type: optional "service_account_actor"`

          default: service_account_actor

        - `ip_address: string`

        - `service_account_id: string`

        - `user_agent: string`

      - `ScimDirectorySyncActor object`

        - `type: optional "scim_directory_sync_actor"`

          default: scim_directory_sync_actor

        - `directory_id: string`

        - `workos_event_id: string`

        - `idp_connection_type: optional string or null`

      - `FederatedIdentityActor object`

        A federated external workload authenticated via a verified OIDC token.

        Carries the verified issuer, subject, and audience claims from the
        presented JWT.

        - `type: optional "federated_identity_actor"`

          default: federated_identity_actor

        - `issuer: string`

        - `subject: string`

        - `audience: optional array of string`

        - `ip_address: optional string or null`

        - `user_agent: optional string or null`

      - `FederatedActor object`

        An external identity asserted by a trusted provider — a cloud-provider
        gateway or a customer-registered federation issuer — acting without an
        Anthropic-provisioned account or service account.

        - `type: optional "federated_actor"`

          default: federated_actor

        - `provider: Aws or Azure or Gcp or Oidc`

          - `Aws object`

            Asserting party: the AWS account the organization is bound to.

            - `type: optional "aws"`

              default: aws

            - `account_id: string`

            - `signed_principal: string`

              The AWS-signed ARN of the IAM principal that requested the token.

          - `Azure object`

            Asserting party: the Azure subscription the organization is bound to.

            - `type: optional "azure"`

              default: azure

            - `subscription_id: string`

          - `Gcp object`

            Asserting party: the GCP project the organization is bound to.

            - `type: optional "gcp"`

              default: gcp

            - `project_number: string`

          - `Oidc object`

            Asserting party: a customer-registered OIDC federation issuer.

            - `type: optional "oidc"`

              default: oidc

            - `issuer: optional string or null`

              The federation issuer's URL. Null when the presented credential failed verification.

        - `ip_address: optional string or null`

        - `subject: optional string or null`

          The provider's verified identifier for the caller; its form depends on the provider.

        - `user_agent: optional string or null`

      - `AttestedDeviceActor object`

        An attested mobile device authenticated via Apple App Attest.

        - `type: optional "attested_device_actor"`

          default: attested_device_actor

        - `external_client_id: string`

        - `kid_hash: string`

        - `ip_address: optional string or null`

        - `user_agent: optional string or null`

    - `claude_project_tag_key_id: string`

      Tagged ID of the tag key, e.g. "tkey_01Ab...".

    - `id: optional string`

      Unique identifier for the activity e.g. 'activity_abcd1234'

    - `created_at: optional string`

      When this activity occurred.

      format: date-time

    - `organization_id: optional string or null`

      Organization ID this activity is associated with

    - `organization_uuid: optional string or null`

      Organization UUID where the activity occurred. Null when the activity is not tied to an organization (for example, login and logout events or calls to the Compliance API).

  - `ClaudeProjectTagKeyUpdated object`

    A tag key for Claude projects was archived or made active again, its setting for asking for a value on new projects or for allowing or requiring the key on chats and sessions was changed, or it was switched between accepting any value and accepting only values from its list.

    - `type: optional "claude_project_tag_key_updated"`

      default: claude_project_tag_key_updated

    - `action: "allow_on_chats_and_sessions_updated" or "allowed_values_changed" or "archived" or 4 more`

      What changed: "archived" (the key can no longer be given a new value on a project, and projects keep the value they have), "unarchived" (the archived key is active again), "prompt_on_new_projects_updated" (the setting for asking for a value on new projects was changed), "allow_on_chats_and_sessions_updated" (the setting for allowing the key on chats and sessions was changed), "require_on_chats_and_sessions_updated" (the setting for requiring the key on chats and sessions was changed) or "allowed_values_changed" (the key was switched between accepting any value and accepting only values from its list).

      - `"allow_on_chats_and_sessions_updated"`

      - `"allowed_values_changed"`

      - `"archived"`

      - `"prompt_on_new_projects_updated"`

      - `"require_on_chats_and_sessions_updated"`

      - `"unarchived"`

      - `"unspecified"`

    - `actor: APIActor or UserActor or UnauthenticatedUserActor or 9 more`

      - `APIActor object`

        - `type: optional "api_actor"`

          default: api_actor

        - `api_key_id: string`

        - `ip_address: string`

        - `user_agent: string`

      - `UserActor object`

        - `type: optional "user_actor"`

          default: user_actor

        - `email_address: string`

          format: email

        - `ip_address: string`

        - `user_agent: string`

        - `user_id: string`

      - `UnauthenticatedUserActor object`

        - `type: optional "unauthenticated_user_actor"`

          default: unauthenticated_user_actor

        - `ip_address: string`

        - `user_agent: string`

        - `unauthenticated_email_address: optional string or null`

          format: email

      - `AnthropicActor object`

        - `type: optional "anthropic_actor"`

          default: anthropic_actor

        - `email_address: optional string or null`

          format: email

      - `SystemActor object`

        Automated background processing performed by Anthropic systems, acting
        without a user or customer credential.

        - `type: optional "system_actor"`

          default: system_actor

        - `service: optional string or null`

          Name of the automated process that performed the action, when known.

      - `AgentActor object`

        An agent acting under its own identity rather than a user's.

        - `type: optional "agent_actor"`

          default: agent_actor

        - `agent_id: string`

          The agent's ID, such as "cagt_01HX...".

      - `AdminAPIKeyActor object`

        - `type: optional "admin_api_key_actor"`

          default: admin_api_key_actor

        - `admin_api_key_id: string`

        - `ip_address: string`

        - `user_agent: string`

      - `ServiceAccountActor object`

        - `type: optional "service_account_actor"`

          default: service_account_actor

        - `ip_address: string`

        - `service_account_id: string`

        - `user_agent: string`

      - `ScimDirectorySyncActor object`

        - `type: optional "scim_directory_sync_actor"`

          default: scim_directory_sync_actor

        - `directory_id: string`

        - `workos_event_id: string`

        - `idp_connection_type: optional string or null`

      - `FederatedIdentityActor object`

        A federated external workload authenticated via a verified OIDC token.

        Carries the verified issuer, subject, and audience claims from the
        presented JWT.

        - `type: optional "federated_identity_actor"`

          default: federated_identity_actor

        - `issuer: string`

        - `subject: string`

        - `audience: optional array of string`

        - `ip_address: optional string or null`

        - `user_agent: optional string or null`

      - `FederatedActor object`

        An external identity asserted by a trusted provider — a cloud-provider
        gateway or a customer-registered federation issuer — acting without an
        Anthropic-provisioned account or service account.

        - `type: optional "federated_actor"`

          default: federated_actor

        - `provider: Aws or Azure or Gcp or Oidc`

          - `Aws object`

            Asserting party: the AWS account the organization is bound to.

            - `type: optional "aws"`

              default: aws

            - `account_id: string`

            - `signed_principal: string`

              The AWS-signed ARN of the IAM principal that requested the token.

          - `Azure object`

            Asserting party: the Azure subscription the organization is bound to.

            - `type: optional "azure"`

              default: azure

            - `subscription_id: string`

          - `Gcp object`

            Asserting party: the GCP project the organization is bound to.

            - `type: optional "gcp"`

              default: gcp

            - `project_number: string`

          - `Oidc object`

            Asserting party: a customer-registered OIDC federation issuer.

            - `type: optional "oidc"`

              default: oidc

            - `issuer: optional string or null`

              The federation issuer's URL. Null when the presented credential failed verification.

        - `ip_address: optional string or null`

        - `subject: optional string or null`

          The provider's verified identifier for the caller; its form depends on the provider.

        - `user_agent: optional string or null`

      - `AttestedDeviceActor object`

        An attested mobile device authenticated via Apple App Attest.

        - `type: optional "attested_device_actor"`

          default: attested_device_actor

        - `external_client_id: string`

        - `kid_hash: string`

        - `ip_address: optional string or null`

        - `user_agent: optional string or null`

    - `claude_project_tag_key_id: string`

      Tagged ID of the tag key, e.g. "tkey_01Ab...".

    - `id: optional string`

      Unique identifier for the activity e.g. 'activity_abcd1234'

    - `allow_on_chats_and_sessions: optional boolean or null`

      True when people can now put this key on chats and sessions; null unless action is "allow_on_chats_and_sessions_updated".

    - `allowed_values_type: optional "any" or "list" or "unspecified" or null`

      Which values the key accepts after the change: "any" (a value need not be on the key's list) or "list" (only values from the key's list); present only when action is "allowed_values_changed".

      - `"any"`

      - `"list"`

      - `"unspecified"`

    - `created_at: optional string`

      When this activity occurred.

      format: date-time

    - `organization_id: optional string or null`

      Organization ID this activity is associated with

    - `organization_uuid: optional string or null`

      Organization UUID where the activity occurred. Null when the activity is not tied to an organization (for example, login and logout events or calls to the Compliance API).

    - `prompt_on_new_projects: optional boolean or null`

      True when someone creating a project is now asked for a value for this key; present only when action is "prompt_on_new_projects_updated" or "unarchived".

    - `require_on_chats_and_sessions: optional boolean or null`

      True when an admin now requires this key on chats and sessions; null unless action is "require_on_chats_and_sessions_updated".

  - `ClaudeProjectTagKeyValuesUpdated object`

    Values were added to, put back on or archived from the list of values a tag key for Claude projects accepts.

    - `type: optional "claude_project_tag_key_values_updated"`

      default: claude_project_tag_key_values_updated

    - `actor: APIActor or UserActor or UnauthenticatedUserActor or 9 more`

      - `APIActor object`

        - `type: optional "api_actor"`

          default: api_actor

        - `api_key_id: string`

        - `ip_address: string`

        - `user_agent: string`

      - `UserActor object`

        - `type: optional "user_actor"`

          default: user_actor

        - `email_address: string`

          format: email

        - `ip_address: string`

        - `user_agent: string`

        - `user_id: string`

      - `UnauthenticatedUserActor object`

        - `type: optional "unauthenticated_user_actor"`

          default: unauthenticated_user_actor

        - `ip_address: string`

        - `user_agent: string`

        - `unauthenticated_email_address: optional string or null`

          format: email

      - `AnthropicActor object`

        - `type: optional "anthropic_actor"`

          default: anthropic_actor

        - `email_address: optional string or null`

          format: email

      - `SystemActor object`

        Automated background processing performed by Anthropic systems, acting
        without a user or customer credential.

        - `type: optional "system_actor"`

          default: system_actor

        - `service: optional string or null`

          Name of the automated process that performed the action, when known.

      - `AgentActor object`

        An agent acting under its own identity rather than a user's.

        - `type: optional "agent_actor"`

          default: agent_actor

        - `agent_id: string`

          The agent's ID, such as "cagt_01HX...".

      - `AdminAPIKeyActor object`

        - `type: optional "admin_api_key_actor"`

          default: admin_api_key_actor

        - `admin_api_key_id: string`

        - `ip_address: string`

        - `user_agent: string`

      - `ServiceAccountActor object`

        - `type: optional "service_account_actor"`

          default: service_account_actor

        - `ip_address: string`

        - `service_account_id: string`

        - `user_agent: string`

      - `ScimDirectorySyncActor object`

        - `type: optional "scim_directory_sync_actor"`

          default: scim_directory_sync_actor

        - `directory_id: string`

        - `workos_event_id: string`

        - `idp_connection_type: optional string or null`

      - `FederatedIdentityActor object`

        A federated external workload authenticated via a verified OIDC token.

        Carries the verified issuer, subject, and audience claims from the
        presented JWT.

        - `type: optional "federated_identity_actor"`

          default: federated_identity_actor

        - `issuer: string`

        - `subject: string`

        - `audience: optional array of string`

        - `ip_address: optional string or null`

        - `user_agent: optional string or null`

      - `FederatedActor object`

        An external identity asserted by a trusted provider — a cloud-provider
        gateway or a customer-registered federation issuer — acting without an
        Anthropic-provisioned account or service account.

        - `type: optional "federated_actor"`

          default: federated_actor

        - `provider: Aws or Azure or Gcp or Oidc`

          - `Aws object`

            Asserting party: the AWS account the organization is bound to.

            - `type: optional "aws"`

              default: aws

            - `account_id: string`

            - `signed_principal: string`

              The AWS-signed ARN of the IAM principal that requested the token.

          - `Azure object`

            Asserting party: the Azure subscription the organization is bound to.

            - `type: optional "azure"`

              default: azure

            - `subscription_id: string`

          - `Gcp object`

            Asserting party: the GCP project the organization is bound to.

            - `type: optional "gcp"`

              default: gcp

            - `project_number: string`

          - `Oidc object`

            Asserting party: a customer-registered OIDC federation issuer.

            - `type: optional "oidc"`

              default: oidc

            - `issuer: optional string or null`

              The federation issuer's URL. Null when the presented credential failed verification.

        - `ip_address: optional string or null`

        - `subject: optional string or null`

          The provider's verified identifier for the caller; its form depends on the provider.

        - `user_agent: optional string or null`

      - `AttestedDeviceActor object`

        An attested mobile device authenticated via Apple App Attest.

        - `type: optional "attested_device_actor"`

          default: attested_device_actor

        - `external_client_id: string`

        - `kid_hash: string`

        - `ip_address: optional string or null`

        - `user_agent: optional string or null`

    - `added_count: number`

      Number of values added to the list.

    - `archived_count: number`

      Number of values archived from the list.

    - `claude_project_tag_key_id: string`

      Tagged ID of the tag key whose list changed, e.g. "tkey_01Ab...".

    - `unarchived_count: number`

      Number of archived values put back on the list.

    - `id: optional string`

      Unique identifier for the activity e.g. 'activity_abcd1234'

    - `created_at: optional string`

      When this activity occurred.

      format: date-time

    - `organization_id: optional string or null`

      Organization ID this activity is associated with

    - `organization_uuid: optional string or null`

      Organization UUID where the activity occurred. Null when the activity is not tied to an organization (for example, login and logout events or calls to the Compliance API).

  - `ClaudeProjectTagsUpdated object`

    The tags on a Claude project were changed: a value was set or changed for some tag keys, or removed for others.

    - `type: optional "claude_project_tags_updated"`

      default: claude_project_tags_updated

    - `actor: APIActor or UserActor or UnauthenticatedUserActor or 9 more`

      - `APIActor object`

        - `type: optional "api_actor"`

          default: api_actor

        - `api_key_id: string`

        - `ip_address: string`

        - `user_agent: string`

      - `UserActor object`

        - `type: optional "user_actor"`

          default: user_actor

        - `email_address: string`

          format: email

        - `ip_address: string`

        - `user_agent: string`

        - `user_id: string`

      - `UnauthenticatedUserActor object`

        - `type: optional "unauthenticated_user_actor"`

          default: unauthenticated_user_actor

        - `ip_address: string`

        - `user_agent: string`

        - `unauthenticated_email_address: optional string or null`

          format: email

      - `AnthropicActor object`

        - `type: optional "anthropic_actor"`

          default: anthropic_actor

        - `email_address: optional string or null`

          format: email

      - `SystemActor object`

        Automated background processing performed by Anthropic systems, acting
        without a user or customer credential.

        - `type: optional "system_actor"`

          default: system_actor

        - `service: optional string or null`

          Name of the automated process that performed the action, when known.

      - `AgentActor object`

        An agent acting under its own identity rather than a user's.

        - `type: optional "agent_actor"`

          default: agent_actor

        - `agent_id: string`

          The agent's ID, such as "cagt_01HX...".

      - `AdminAPIKeyActor object`

        - `type: optional "admin_api_key_actor"`

          default: admin_api_key_actor

        - `admin_api_key_id: string`

        - `ip_address: string`

        - `user_agent: string`

      - `ServiceAccountActor object`

        - `type: optional "service_account_actor"`

          default: service_account_actor

        - `ip_address: string`

        - `service_account_id: string`

        - `user_agent: string`

      - `ScimDirectorySyncActor object`

        - `type: optional "scim_directory_sync_actor"`

          default: scim_directory_sync_actor

        - `directory_id: string`

        - `workos_event_id: string`

        - `idp_connection_type: optional string or null`

      - `FederatedIdentityActor object`

        A federated external workload authenticated via a verified OIDC token.

        Carries the verified issuer, subject, and audience claims from the
        presented JWT.

        - `type: optional "federated_identity_actor"`

          default: federated_identity_actor

        - `issuer: string`

        - `subject: string`

        - `audience: optional array of string`

        - `ip_address: optional string or null`

        - `user_agent: optional string or null`

      - `FederatedActor object`

        An external identity asserted by a trusted provider — a cloud-provider
        gateway or a customer-registered federation issuer — acting without an
        Anthropic-provisioned account or service account.

        - `type: optional "federated_actor"`

          default: federated_actor

        - `provider: Aws or Azure or Gcp or Oidc`

          - `Aws object`

            Asserting party: the AWS account the organization is bound to.

            - `type: optional "aws"`

              default: aws

            - `account_id: string`

            - `signed_principal: string`

              The AWS-signed ARN of the IAM principal that requested the token.

          - `Azure object`

            Asserting party: the Azure subscription the organization is bound to.

            - `type: optional "azure"`

              default: azure

            - `subscription_id: string`

          - `Gcp object`

            Asserting party: the GCP project the organization is bound to.

            - `type: optional "gcp"`

              default: gcp

            - `project_number: string`

          - `Oidc object`

            Asserting party: a customer-registered OIDC federation issuer.

            - `type: optional "oidc"`

              default: oidc

            - `issuer: optional string or null`

              The federation issuer's URL. Null when the presented credential failed verification.

        - `ip_address: optional string or null`

        - `subject: optional string or null`

          The provider's verified identifier for the caller; its form depends on the provider.

        - `user_agent: optional string or null`

      - `AttestedDeviceActor object`

        An attested mobile device authenticated via Apple App Attest.

        - `type: optional "attested_device_actor"`

          default: attested_device_actor

        - `external_client_id: string`

        - `kid_hash: string`

        - `ip_address: optional string or null`

        - `user_agent: optional string or null`

    - `claude_project_id: string`

      Tagged ID of the project.

    - `id: optional string`

      Unique identifier for the activity e.g. 'activity_abcd1234'

    - `created_at: optional string`

      When this activity occurred.

      format: date-time

    - `organization_id: optional string or null`

      Organization ID this activity is associated with

    - `organization_uuid: optional string or null`

      Organization UUID where the activity occurred. Null when the activity is not tied to an organization (for example, login and logout events or calls to the Compliance API).

    - `removed_claude_project_tag_key_ids: optional array of string`

      Tagged IDs of the tag keys whose value was removed from the project.

    - `set_claude_project_tag_key_ids: optional array of string`

      Tagged IDs of the tag keys whose value on the project was set or changed.

  - `ClaudePublishedArtifactRestored object`

    A published artifact that Anthropic had unpublished was made available again by Anthropic, reversing any `claude_published_artifact_deleted` activity recorded for it.

    - `type: optional "claude_published_artifact_restored"`

      default: claude_published_artifact_restored

    - `actor: APIActor or UserActor or UnauthenticatedUserActor or 9 more`

      - `APIActor object`

        - `type: optional "api_actor"`

          default: api_actor

        - `api_key_id: string`

        - `ip_address: string`

        - `user_agent: string`

      - `UserActor object`

        - `type: optional "user_actor"`

          default: user_actor

        - `email_address: string`

          format: email

        - `ip_address: string`

        - `user_agent: string`

        - `user_id: string`

      - `UnauthenticatedUserActor object`

        - `type: optional "unauthenticated_user_actor"`

          default: unauthenticated_user_actor

        - `ip_address: string`

        - `user_agent: string`

        - `unauthenticated_email_address: optional string or null`

          format: email

      - `AnthropicActor object`

        - `type: optional "anthropic_actor"`

          default: anthropic_actor

        - `email_address: optional string or null`

          format: email

      - `SystemActor object`

        Automated background processing performed by Anthropic systems, acting
        without a user or customer credential.

        - `type: optional "system_actor"`

          default: system_actor

        - `service: optional string or null`

          Name of the automated process that performed the action, when known.

      - `AgentActor object`

        An agent acting under its own identity rather than a user's.

        - `type: optional "agent_actor"`

          default: agent_actor

        - `agent_id: string`

          The agent's ID, such as "cagt_01HX...".

      - `AdminAPIKeyActor object`

        - `type: optional "admin_api_key_actor"`

          default: admin_api_key_actor

        - `admin_api_key_id: string`

        - `ip_address: string`

        - `user_agent: string`

      - `ServiceAccountActor object`

        - `type: optional "service_account_actor"`

          default: service_account_actor

        - `ip_address: string`

        - `service_account_id: string`

        - `user_agent: string`

      - `ScimDirectorySyncActor object`

        - `type: optional "scim_directory_sync_actor"`

          default: scim_directory_sync_actor

        - `directory_id: string`

        - `workos_event_id: string`

        - `idp_connection_type: optional string or null`

      - `FederatedIdentityActor object`

        A federated external workload authenticated via a verified OIDC token.

        Carries the verified issuer, subject, and audience claims from the
        presented JWT.

        - `type: optional "federated_identity_actor"`

          default: federated_identity_actor

        - `issuer: string`

        - `subject: string`

        - `audience: optional array of string`

        - `ip_address: optional string or null`

        - `user_agent: optional string or null`

      - `FederatedActor object`

        An external identity asserted by a trusted provider — a cloud-provider
        gateway or a customer-registered federation issuer — acting without an
        Anthropic-provisioned account or service account.

        - `type: optional "federated_actor"`

          default: federated_actor

        - `provider: Aws or Azure or Gcp or Oidc`

          - `Aws object`

            Asserting party: the AWS account the organization is bound to.

            - `type: optional "aws"`

              default: aws

            - `account_id: string`

            - `signed_principal: string`

              The AWS-signed ARN of the IAM principal that requested the token.

          - `Azure object`

            Asserting party: the Azure subscription the organization is bound to.

            - `type: optional "azure"`

              default: azure

            - `subscription_id: string`

          - `Gcp object`

            Asserting party: the GCP project the organization is bound to.

            - `type: optional "gcp"`

              default: gcp

            - `project_number: string`

          - `Oidc object`

            Asserting party: a customer-registered OIDC federation issuer.

            - `type: optional "oidc"`

              default: oidc

            - `issuer: optional string or null`

              The federation issuer's URL. Null when the presented credential failed verification.

        - `ip_address: optional string or null`

        - `subject: optional string or null`

          The provider's verified identifier for the caller; its form depends on the provider.

        - `user_agent: optional string or null`

      - `AttestedDeviceActor object`

        An attested mobile device authenticated via Apple App Attest.

        - `type: optional "attested_device_actor"`

          default: attested_device_actor

        - `external_client_id: string`

        - `kid_hash: string`

        - `ip_address: optional string or null`

        - `user_agent: optional string or null`

    - `claude_published_artifact_id: string`

      The published artifact's identifier.

    - `id: optional string`

      Unique identifier for the activity e.g. 'activity_abcd1234'

    - `created_at: optional string`

      When this activity occurred.

      format: date-time

    - `organization_id: optional string or null`

      Organization ID this activity is associated with

    - `organization_uuid: optional string or null`

      Organization UUID where the activity occurred. Null when the activity is not tied to an organization (for example, login and logout events or calls to the Compliance API).

  - `ClaudeSecurityAccessTokenCreated object`

    A user created a personal access token for the Claude Security API.

    - `type: optional "claude_security_access_token_created"`

      default: claude_security_access_token_created

    - `actor: APIActor or UserActor or UnauthenticatedUserActor or 9 more`

      - `APIActor object`

        - `type: optional "api_actor"`

          default: api_actor

        - `api_key_id: string`

        - `ip_address: string`

        - `user_agent: string`

      - `UserActor object`

        - `type: optional "user_actor"`

          default: user_actor

        - `email_address: string`

          format: email

        - `ip_address: string`

        - `user_agent: string`

        - `user_id: string`

      - `UnauthenticatedUserActor object`

        - `type: optional "unauthenticated_user_actor"`

          default: unauthenticated_user_actor

        - `ip_address: string`

        - `user_agent: string`

        - `unauthenticated_email_address: optional string or null`

          format: email

      - `AnthropicActor object`

        - `type: optional "anthropic_actor"`

          default: anthropic_actor

        - `email_address: optional string or null`

          format: email

      - `SystemActor object`

        Automated background processing performed by Anthropic systems, acting
        without a user or customer credential.

        - `type: optional "system_actor"`

          default: system_actor

        - `service: optional string or null`

          Name of the automated process that performed the action, when known.

      - `AgentActor object`

        An agent acting under its own identity rather than a user's.

        - `type: optional "agent_actor"`

          default: agent_actor

        - `agent_id: string`

          The agent's ID, such as "cagt_01HX...".

      - `AdminAPIKeyActor object`

        - `type: optional "admin_api_key_actor"`

          default: admin_api_key_actor

        - `admin_api_key_id: string`

        - `ip_address: string`

        - `user_agent: string`

      - `ServiceAccountActor object`

        - `type: optional "service_account_actor"`

          default: service_account_actor

        - `ip_address: string`

        - `service_account_id: string`

        - `user_agent: string`

      - `ScimDirectorySyncActor object`

        - `type: optional "scim_directory_sync_actor"`

          default: scim_directory_sync_actor

        - `directory_id: string`

        - `workos_event_id: string`

        - `idp_connection_type: optional string or null`

      - `FederatedIdentityActor object`

        A federated external workload authenticated via a verified OIDC token.

        Carries the verified issuer, subject, and audience claims from the
        presented JWT.

        - `type: optional "federated_identity_actor"`

          default: federated_identity_actor

        - `issuer: string`

        - `subject: string`

        - `audience: optional array of string`

        - `ip_address: optional string or null`

        - `user_agent: optional string or null`

      - `FederatedActor object`

        An external identity asserted by a trusted provider — a cloud-provider
        gateway or a customer-registered federation issuer — acting without an
        Anthropic-provisioned account or service account.

        - `type: optional "federated_actor"`

          default: federated_actor

        - `provider: Aws or Azure or Gcp or Oidc`

          - `Aws object`

            Asserting party: the AWS account the organization is bound to.

            - `type: optional "aws"`

              default: aws

            - `account_id: string`

            - `signed_principal: string`

              The AWS-signed ARN of the IAM principal that requested the token.

          - `Azure object`

            Asserting party: the Azure subscription the organization is bound to.

            - `type: optional "azure"`

              default: azure

            - `subscription_id: string`

          - `Gcp object`

            Asserting party: the GCP project the organization is bound to.

            - `type: optional "gcp"`

              default: gcp

            - `project_number: string`

          - `Oidc object`

            Asserting party: a customer-registered OIDC federation issuer.

            - `type: optional "oidc"`

              default: oidc

            - `issuer: optional string or null`

              The federation issuer's URL. Null when the presented credential failed verification.

        - `ip_address: optional string or null`

        - `subject: optional string or null`

          The provider's verified identifier for the caller; its form depends on the provider.

        - `user_agent: optional string or null`

      - `AttestedDeviceActor object`

        An attested mobile device authenticated via Apple App Attest.

        - `type: optional "attested_device_actor"`

          default: attested_device_actor

        - `external_client_id: string`

        - `kid_hash: string`

        - `ip_address: optional string or null`

        - `user_agent: optional string or null`

    - `token_id: string`

      Tagged ID of the created token, e.g. "sctk_...". The token itself is never recorded.

    - `id: optional string`

      Unique identifier for the activity e.g. 'activity_abcd1234'

    - `created_at: optional string`

      When this activity occurred.

      format: date-time

    - `expires_at: optional string or null`

      When the token expires.

      format: date-time

    - `organization_id: optional string or null`

      Organization ID this activity is associated with

    - `organization_uuid: optional string or null`

      Organization UUID where the activity occurred. Null when the activity is not tied to an organization (for example, login and logout events or calls to the Compliance API).

  - `ClaudeSecurityAccessTokenRevoked object`

    A user revoked one of their personal access tokens for the Claude Security API. Some revocations are not recorded, such as those made outside Claude Security.

    - `type: optional "claude_security_access_token_revoked"`

      default: claude_security_access_token_revoked

    - `actor: APIActor or UserActor or UnauthenticatedUserActor or 9 more`

      - `APIActor object`

        - `type: optional "api_actor"`

          default: api_actor

        - `api_key_id: string`

        - `ip_address: string`

        - `user_agent: string`

      - `UserActor object`

        - `type: optional "user_actor"`

          default: user_actor

        - `email_address: string`

          format: email

        - `ip_address: string`

        - `user_agent: string`

        - `user_id: string`

      - `UnauthenticatedUserActor object`

        - `type: optional "unauthenticated_user_actor"`

          default: unauthenticated_user_actor

        - `ip_address: string`

        - `user_agent: string`

        - `unauthenticated_email_address: optional string or null`

          format: email

      - `AnthropicActor object`

        - `type: optional "anthropic_actor"`

          default: anthropic_actor

        - `email_address: optional string or null`

          format: email

      - `SystemActor object`

        Automated background processing performed by Anthropic systems, acting
        without a user or customer credential.

        - `type: optional "system_actor"`

          default: system_actor

        - `service: optional string or null`

          Name of the automated process that performed the action, when known.

      - `AgentActor object`

        An agent acting under its own identity rather than a user's.

        - `type: optional "agent_actor"`

          default: agent_actor

        - `agent_id: string`

          The agent's ID, such as "cagt_01HX...".

      - `AdminAPIKeyActor object`

        - `type: optional "admin_api_key_actor"`

          default: admin_api_key_actor

        - `admin_api_key_id: string`

        - `ip_address: string`

        - `user_agent: string`

      - `ServiceAccountActor object`

        - `type: optional "service_account_actor"`

          default: service_account_actor

        - `ip_address: string`

        - `service_account_id: string`

        - `user_agent: string`

      - `ScimDirectorySyncActor object`

        - `type: optional "scim_directory_sync_actor"`

          default: scim_directory_sync_actor

        - `directory_id: string`

        - `workos_event_id: string`

        - `idp_connection_type: optional string or null`

      - `FederatedIdentityActor object`

        A federated external workload authenticated via a verified OIDC token.

        Carries the verified issuer, subject, and audience claims from the
        presented JWT.

        - `type: optional "federated_identity_actor"`

          default: federated_identity_actor

        - `issuer: string`

        - `subject: string`

        - `audience: optional array of string`

        - `ip_address: optional string or null`

        - `user_agent: optional string or null`

      - `FederatedActor object`

        An external identity asserted by a trusted provider — a cloud-provider
        gateway or a customer-registered federation issuer — acting without an
        Anthropic-provisioned account or service account.

        - `type: optional "federated_actor"`

          default: federated_actor

        - `provider: Aws or Azure or Gcp or Oidc`

          - `Aws object`

            Asserting party: the AWS account the organization is bound to.

            - `type: optional "aws"`

              default: aws

            - `account_id: string`

            - `signed_principal: string`

              The AWS-signed ARN of the IAM principal that requested the token.

          - `Azure object`

            Asserting party: the Azure subscription the organization is bound to.

            - `type: optional "azure"`

              default: azure

            - `subscription_id: string`

          - `Gcp object`

            Asserting party: the GCP project the organization is bound to.

            - `type: optional "gcp"`

              default: gcp

            - `project_number: string`

          - `Oidc object`

            Asserting party: a customer-registered OIDC federation issuer.

            - `type: optional "oidc"`

              default: oidc

            - `issuer: optional string or null`

              The federation issuer's URL. Null when the presented credential failed verification.

        - `ip_address: optional string or null`

        - `subject: optional string or null`

          The provider's verified identifier for the caller; its form depends on the provider.

        - `user_agent: optional string or null`

      - `AttestedDeviceActor object`

        An attested mobile device authenticated via Apple App Attest.

        - `type: optional "attested_device_actor"`

          default: attested_device_actor

        - `external_client_id: string`

        - `kid_hash: string`

        - `ip_address: optional string or null`

        - `user_agent: optional string or null`

    - `token_id: string`

      Tagged ID of the revoked token, e.g. "sctk_...".

    - `id: optional string`

      Unique identifier for the activity e.g. 'activity_abcd1234'

    - `created_at: optional string`

      When this activity occurred.

      format: date-time

    - `organization_id: optional string or null`

      Organization ID this activity is associated with

    - `organization_uuid: optional string or null`

      Organization UUID where the activity occurred. Null when the activity is not tied to an organization (for example, login and logout events or calls to the Compliance API).

  - `ClaudeSecurityFindingDeleted object`

    A Claude Security finding was permanently deleted by a user.

    - `type: optional "claude_security_finding_deleted"`

      default: claude_security_finding_deleted

    - `actor: APIActor or UserActor or UnauthenticatedUserActor or 9 more`

      - `APIActor object`

        - `type: optional "api_actor"`

          default: api_actor

        - `api_key_id: string`

        - `ip_address: string`

        - `user_agent: string`

      - `UserActor object`

        - `type: optional "user_actor"`

          default: user_actor

        - `email_address: string`

          format: email

        - `ip_address: string`

        - `user_agent: string`

        - `user_id: string`

      - `UnauthenticatedUserActor object`

        - `type: optional "unauthenticated_user_actor"`

          default: unauthenticated_user_actor

        - `ip_address: string`

        - `user_agent: string`

        - `unauthenticated_email_address: optional string or null`

          format: email

      - `AnthropicActor object`

        - `type: optional "anthropic_actor"`

          default: anthropic_actor

        - `email_address: optional string or null`

          format: email

      - `SystemActor object`

        Automated background processing performed by Anthropic systems, acting
        without a user or customer credential.

        - `type: optional "system_actor"`

          default: system_actor

        - `service: optional string or null`

          Name of the automated process that performed the action, when known.

      - `AgentActor object`

        An agent acting under its own identity rather than a user's.

        - `type: optional "agent_actor"`

          default: agent_actor

        - `agent_id: string`

          The agent's ID, such as "cagt_01HX...".

      - `AdminAPIKeyActor object`

        - `type: optional "admin_api_key_actor"`

          default: admin_api_key_actor

        - `admin_api_key_id: string`

        - `ip_address: string`

        - `user_agent: string`

      - `ServiceAccountActor object`

        - `type: optional "service_account_actor"`

          default: service_account_actor

        - `ip_address: string`

        - `service_account_id: string`

        - `user_agent: string`

      - `ScimDirectorySyncActor object`

        - `type: optional "scim_directory_sync_actor"`

          default: scim_directory_sync_actor

        - `directory_id: string`

        - `workos_event_id: string`

        - `idp_connection_type: optional string or null`

      - `FederatedIdentityActor object`

        A federated external workload authenticated via a verified OIDC token.

        Carries the verified issuer, subject, and audience claims from the
        presented JWT.

        - `type: optional "federated_identity_actor"`

          default: federated_identity_actor

        - `issuer: string`

        - `subject: string`

        - `audience: optional array of string`

        - `ip_address: optional string or null`

        - `user_agent: optional string or null`

      - `FederatedActor object`

        An external identity asserted by a trusted provider — a cloud-provider
        gateway or a customer-registered federation issuer — acting without an
        Anthropic-provisioned account or service account.

        - `type: optional "federated_actor"`

          default: federated_actor

        - `provider: Aws or Azure or Gcp or Oidc`

          - `Aws object`

            Asserting party: the AWS account the organization is bound to.

            - `type: optional "aws"`

              default: aws

            - `account_id: string`

            - `signed_principal: string`

              The AWS-signed ARN of the IAM principal that requested the token.

          - `Azure object`

            Asserting party: the Azure subscription the organization is bound to.

            - `type: optional "azure"`

              default: azure

            - `subscription_id: string`

          - `Gcp object`

            Asserting party: the GCP project the organization is bound to.

            - `type: optional "gcp"`

              default: gcp

            - `project_number: string`

          - `Oidc object`

            Asserting party: a customer-registered OIDC federation issuer.

            - `type: optional "oidc"`

              default: oidc

            - `issuer: optional string or null`

              The federation issuer's URL. Null when the presented credential failed verification.

        - `ip_address: optional string or null`

        - `subject: optional string or null`

          The provider's verified identifier for the caller; its form depends on the provider.

        - `user_agent: optional string or null`

      - `AttestedDeviceActor object`

        An attested mobile device authenticated via Apple App Attest.

        - `type: optional "attested_device_actor"`

          default: attested_device_actor

        - `external_client_id: string`

        - `kid_hash: string`

        - `ip_address: optional string or null`

        - `user_agent: optional string or null`

    - `finding_id: string`

      The finding that was deleted, e.g. "find_...".

    - `scan_project_id: string`

      The scan project the finding belonged to, e.g. "spj_...".

    - `id: optional string`

      Unique identifier for the activity e.g. 'activity_abcd1234'

    - `access_via: optional "member" or "organization_admin" or "organization_capability" or 3 more or null`

      How the actor was authorized to make this change: "owner" (the scan project's owner), "member" (an individually added member), "organization_share" (the project is shared with the actor's organization), "organization_admin" (an administrator of the organization's security scanning), or "organization_capability" (one of the organization's all-projects capabilities, such as "Manage all projects", which apply to every project in their workspace). Absent when no project relationship was involved; events recorded before this field was introduced omit it.

      - `"member"`

      - `"organization_admin"`

      - `"organization_capability"`

      - `"organization_share"`

      - `"owner"`

      - `"unspecified"`

    - `created_at: optional string`

      When this activity occurred.

      format: date-time

    - `organization_id: optional string or null`

      Organization ID this activity is associated with

    - `organization_uuid: optional string or null`

      Organization UUID where the activity occurred. Null when the activity is not tied to an organization (for example, login and logout events or calls to the Compliance API).

  - `ClaudeSecurityFindingUpdated object`

    A Claude Security finding was resolved or reopened by a user, or by an automated Claude Security process (a system actor whose service field names the process).

    - `type: optional "claude_security_finding_updated"`

      default: claude_security_finding_updated

    - `action: "reopened" or "resolved" or "unspecified"`

      The state change applied to the finding.

      - `"reopened"`

      - `"resolved"`

      - `"unspecified"`

    - `actor: APIActor or UserActor or UnauthenticatedUserActor or 9 more`

      - `APIActor object`

        - `type: optional "api_actor"`

          default: api_actor

        - `api_key_id: string`

        - `ip_address: string`

        - `user_agent: string`

      - `UserActor object`

        - `type: optional "user_actor"`

          default: user_actor

        - `email_address: string`

          format: email

        - `ip_address: string`

        - `user_agent: string`

        - `user_id: string`

      - `UnauthenticatedUserActor object`

        - `type: optional "unauthenticated_user_actor"`

          default: unauthenticated_user_actor

        - `ip_address: string`

        - `user_agent: string`

        - `unauthenticated_email_address: optional string or null`

          format: email

      - `AnthropicActor object`

        - `type: optional "anthropic_actor"`

          default: anthropic_actor

        - `email_address: optional string or null`

          format: email

      - `SystemActor object`

        Automated background processing performed by Anthropic systems, acting
        without a user or customer credential.

        - `type: optional "system_actor"`

          default: system_actor

        - `service: optional string or null`

          Name of the automated process that performed the action, when known.

      - `AgentActor object`

        An agent acting under its own identity rather than a user's.

        - `type: optional "agent_actor"`

          default: agent_actor

        - `agent_id: string`

          The agent's ID, such as "cagt_01HX...".

      - `AdminAPIKeyActor object`

        - `type: optional "admin_api_key_actor"`

          default: admin_api_key_actor

        - `admin_api_key_id: string`

        - `ip_address: string`

        - `user_agent: string`

      - `ServiceAccountActor object`

        - `type: optional "service_account_actor"`

          default: service_account_actor

        - `ip_address: string`

        - `service_account_id: string`

        - `user_agent: string`

      - `ScimDirectorySyncActor object`

        - `type: optional "scim_directory_sync_actor"`

          default: scim_directory_sync_actor

        - `directory_id: string`

        - `workos_event_id: string`

        - `idp_connection_type: optional string or null`

      - `FederatedIdentityActor object`

        A federated external workload authenticated via a verified OIDC token.

        Carries the verified issuer, subject, and audience claims from the
        presented JWT.

        - `type: optional "federated_identity_actor"`

          default: federated_identity_actor

        - `issuer: string`

        - `subject: string`

        - `audience: optional array of string`

        - `ip_address: optional string or null`

        - `user_agent: optional string or null`

      - `FederatedActor object`

        An external identity asserted by a trusted provider — a cloud-provider
        gateway or a customer-registered federation issuer — acting without an
        Anthropic-provisioned account or service account.

        - `type: optional "federated_actor"`

          default: federated_actor

        - `provider: Aws or Azure or Gcp or Oidc`

          - `Aws object`

            Asserting party: the AWS account the organization is bound to.

            - `type: optional "aws"`

              default: aws

            - `account_id: string`

            - `signed_principal: string`

              The AWS-signed ARN of the IAM principal that requested the token.

          - `Azure object`

            Asserting party: the Azure subscription the organization is bound to.

            - `type: optional "azure"`

              default: azure

            - `subscription_id: string`

          - `Gcp object`

            Asserting party: the GCP project the organization is bound to.

            - `type: optional "gcp"`

              default: gcp

            - `project_number: string`

          - `Oidc object`

            Asserting party: a customer-registered OIDC federation issuer.

            - `type: optional "oidc"`

              default: oidc

            - `issuer: optional string or null`

              The federation issuer's URL. Null when the presented credential failed verification.

        - `ip_address: optional string or null`

        - `subject: optional string or null`

          The provider's verified identifier for the caller; its form depends on the provider.

        - `user_agent: optional string or null`

      - `AttestedDeviceActor object`

        An attested mobile device authenticated via Apple App Attest.

        - `type: optional "attested_device_actor"`

          default: attested_device_actor

        - `external_client_id: string`

        - `kid_hash: string`

        - `ip_address: optional string or null`

        - `user_agent: optional string or null`

    - `finding_id: string`

      The finding that was acted on, e.g. "find_...".

    - `scan_project_id: string`

      The scan project the finding belongs to, e.g. "spj_...".

    - `id: optional string`

      Unique identifier for the activity e.g. 'activity_abcd1234'

    - `access_via: optional "member" or "organization_admin" or "organization_capability" or 3 more or null`

      How the actor was authorized to make this change: "owner" (the scan project's owner), "member" (an individually added member), "organization_share" (the project is shared with the actor's organization), "organization_admin" (an administrator of the organization's security scanning), or "organization_capability" (one of the organization's all-projects capabilities, such as "Manage all projects", which apply to every project in their workspace). Absent when the change was made by an automated process, or when no project relationship was involved; events recorded before this field was introduced omit it.

      - `"member"`

      - `"organization_admin"`

      - `"organization_capability"`

      - `"organization_share"`

      - `"owner"`

      - `"unspecified"`

    - `created_at: optional string`

      When this activity occurred.

      format: date-time

    - `organization_id: optional string or null`

      Organization ID this activity is associated with

    - `organization_uuid: optional string or null`

      Organization UUID where the activity occurred. Null when the activity is not tied to an organization (for example, login and logout events or calls to the Compliance API).

    - `resolution_reason: optional string or null`

      The categorized reason the finding was resolved: "false_positive", "accepted_risk", "fixed", "duplicate", or "other". Set only when the action is "resolved".

  - `ClaudeSecurityKnowledgeDocumentCreated object`

    A knowledge document was created in a Claude Security scan project.

    - `type: optional "claude_security_knowledge_document_created"`

      default: claude_security_knowledge_document_created

    - `actor: APIActor or UserActor or UnauthenticatedUserActor or 9 more`

      - `APIActor object`

        - `type: optional "api_actor"`

          default: api_actor

        - `api_key_id: string`

        - `ip_address: string`

        - `user_agent: string`

      - `UserActor object`

        - `type: optional "user_actor"`

          default: user_actor

        - `email_address: string`

          format: email

        - `ip_address: string`

        - `user_agent: string`

        - `user_id: string`

      - `UnauthenticatedUserActor object`

        - `type: optional "unauthenticated_user_actor"`

          default: unauthenticated_user_actor

        - `ip_address: string`

        - `user_agent: string`

        - `unauthenticated_email_address: optional string or null`

          format: email

      - `AnthropicActor object`

        - `type: optional "anthropic_actor"`

          default: anthropic_actor

        - `email_address: optional string or null`

          format: email

      - `SystemActor object`

        Automated background processing performed by Anthropic systems, acting
        without a user or customer credential.

        - `type: optional "system_actor"`

          default: system_actor

        - `service: optional string or null`

          Name of the automated process that performed the action, when known.

      - `AgentActor object`

        An agent acting under its own identity rather than a user's.

        - `type: optional "agent_actor"`

          default: agent_actor

        - `agent_id: string`

          The agent's ID, such as "cagt_01HX...".

      - `AdminAPIKeyActor object`

        - `type: optional "admin_api_key_actor"`

          default: admin_api_key_actor

        - `admin_api_key_id: string`

        - `ip_address: string`

        - `user_agent: string`

      - `ServiceAccountActor object`

        - `type: optional "service_account_actor"`

          default: service_account_actor

        - `ip_address: string`

        - `service_account_id: string`

        - `user_agent: string`

      - `ScimDirectorySyncActor object`

        - `type: optional "scim_directory_sync_actor"`

          default: scim_directory_sync_actor

        - `directory_id: string`

        - `workos_event_id: string`

        - `idp_connection_type: optional string or null`

      - `FederatedIdentityActor object`

        A federated external workload authenticated via a verified OIDC token.

        Carries the verified issuer, subject, and audience claims from the
        presented JWT.

        - `type: optional "federated_identity_actor"`

          default: federated_identity_actor

        - `issuer: string`

        - `subject: string`

        - `audience: optional array of string`

        - `ip_address: optional string or null`

        - `user_agent: optional string or null`

      - `FederatedActor object`

        An external identity asserted by a trusted provider — a cloud-provider
        gateway or a customer-registered federation issuer — acting without an
        Anthropic-provisioned account or service account.

        - `type: optional "federated_actor"`

          default: federated_actor

        - `provider: Aws or Azure or Gcp or Oidc`

          - `Aws object`

            Asserting party: the AWS account the organization is bound to.

            - `type: optional "aws"`

              default: aws

            - `account_id: string`

            - `signed_principal: string`

              The AWS-signed ARN of the IAM principal that requested the token.

          - `Azure object`

            Asserting party: the Azure subscription the organization is bound to.

            - `type: optional "azure"`

              default: azure

            - `subscription_id: string`

          - `Gcp object`

            Asserting party: the GCP project the organization is bound to.

            - `type: optional "gcp"`

              default: gcp

            - `project_number: string`

          - `Oidc object`

            Asserting party: a customer-registered OIDC federation issuer.

            - `type: optional "oidc"`

              default: oidc

            - `issuer: optional string or null`

              The federation issuer's URL. Null when the presented credential failed verification.

        - `ip_address: optional string or null`

        - `subject: optional string or null`

          The provider's verified identifier for the caller; its form depends on the provider.

        - `user_agent: optional string or null`

      - `AttestedDeviceActor object`

        An attested mobile device authenticated via Apple App Attest.

        - `type: optional "attested_device_actor"`

          default: attested_device_actor

        - `external_client_id: string`

        - `kid_hash: string`

        - `ip_address: optional string or null`

        - `user_agent: optional string or null`

    - `memory_id: string`

      The memory ID of the knowledge document that was created, e.g. "mem_...".

    - `scan_project_id: string`

      The scan project the document belongs to, e.g. "spj_...".

    - `workspace_id: string`

      The workspace the scan project belongs to, e.g. "wrkspc_...".

    - `id: optional string`

      Unique identifier for the activity e.g. 'activity_abcd1234'

    - `access_via: optional "member" or "organization_admin" or "organization_capability" or 3 more or null`

      How the actor was authorized to make this change: "owner" (the scan project's owner), "member" (an individually added member), "organization_share" (the project is shared with the actor's organization), "organization_admin" (an administrator of the organization's security scanning), or "organization_capability" (one of the organization's all-projects capabilities, such as "Manage all projects", which apply to every project in their workspace). Absent when no project relationship was involved; events recorded before this field was introduced omit it.

      - `"member"`

      - `"organization_admin"`

      - `"organization_capability"`

      - `"organization_share"`

      - `"owner"`

      - `"unspecified"`

    - `created_at: optional string`

      When this activity occurred.

      format: date-time

    - `memory_version_id: optional string or null`

      The version of the document this change produced, e.g. "memver_...", which links this event to the document's version history; absent in the rare case that no version identifier is available for the change.

    - `organization_id: optional string or null`

      Organization ID this activity is associated with

    - `organization_uuid: optional string or null`

      Organization UUID where the activity occurred. Null when the activity is not tied to an organization (for example, login and logout events or calls to the Compliance API).

  - `ClaudeSecurityKnowledgeDocumentDeleted object`

    A knowledge document was deleted from a Claude Security scan project.

    - `type: optional "claude_security_knowledge_document_deleted"`

      default: claude_security_knowledge_document_deleted

    - `actor: APIActor or UserActor or UnauthenticatedUserActor or 9 more`

      - `APIActor object`

        - `type: optional "api_actor"`

          default: api_actor

        - `api_key_id: string`

        - `ip_address: string`

        - `user_agent: string`

      - `UserActor object`

        - `type: optional "user_actor"`

          default: user_actor

        - `email_address: string`

          format: email

        - `ip_address: string`

        - `user_agent: string`

        - `user_id: string`

      - `UnauthenticatedUserActor object`

        - `type: optional "unauthenticated_user_actor"`

          default: unauthenticated_user_actor

        - `ip_address: string`

        - `user_agent: string`

        - `unauthenticated_email_address: optional string or null`

          format: email

      - `AnthropicActor object`

        - `type: optional "anthropic_actor"`

          default: anthropic_actor

        - `email_address: optional string or null`

          format: email

      - `SystemActor object`

        Automated background processing performed by Anthropic systems, acting
        without a user or customer credential.

        - `type: optional "system_actor"`

          default: system_actor

        - `service: optional string or null`

          Name of the automated process that performed the action, when known.

      - `AgentActor object`

        An agent acting under its own identity rather than a user's.

        - `type: optional "agent_actor"`

          default: agent_actor

        - `agent_id: string`

          The agent's ID, such as "cagt_01HX...".

      - `AdminAPIKeyActor object`

        - `type: optional "admin_api_key_actor"`

          default: admin_api_key_actor

        - `admin_api_key_id: string`

        - `ip_address: string`

        - `user_agent: string`

      - `ServiceAccountActor object`

        - `type: optional "service_account_actor"`

          default: service_account_actor

        - `ip_address: string`

        - `service_account_id: string`

        - `user_agent: string`

      - `ScimDirectorySyncActor object`

        - `type: optional "scim_directory_sync_actor"`

          default: scim_directory_sync_actor

        - `directory_id: string`

        - `workos_event_id: string`

        - `idp_connection_type: optional string or null`

      - `FederatedIdentityActor object`

        A federated external workload authenticated via a verified OIDC token.

        Carries the verified issuer, subject, and audience claims from the
        presented JWT.

        - `type: optional "federated_identity_actor"`

          default: federated_identity_actor

        - `issuer: string`

        - `subject: string`

        - `audience: optional array of string`

        - `ip_address: optional string or null`

        - `user_agent: optional string or null`

      - `FederatedActor object`

        An external identity asserted by a trusted provider — a cloud-provider
        gateway or a customer-registered federation issuer — acting without an
        Anthropic-provisioned account or service account.

        - `type: optional "federated_actor"`

          default: federated_actor

        - `provider: Aws or Azure or Gcp or Oidc`

          - `Aws object`

            Asserting party: the AWS account the organization is bound to.

            - `type: optional "aws"`

              default: aws

            - `account_id: string`

            - `signed_principal: string`

              The AWS-signed ARN of the IAM principal that requested the token.

          - `Azure object`

            Asserting party: the Azure subscription the organization is bound to.

            - `type: optional "azure"`

              default: azure

            - `subscription_id: string`

          - `Gcp object`

            Asserting party: the GCP project the organization is bound to.

            - `type: optional "gcp"`

              default: gcp

            - `project_number: string`

          - `Oidc object`

            Asserting party: a customer-registered OIDC federation issuer.

            - `type: optional "oidc"`

              default: oidc

            - `issuer: optional string or null`

              The federation issuer's URL. Null when the presented credential failed verification.

        - `ip_address: optional string or null`

        - `subject: optional string or null`

          The provider's verified identifier for the caller; its form depends on the provider.

        - `user_agent: optional string or null`

      - `AttestedDeviceActor object`

        An attested mobile device authenticated via Apple App Attest.

        - `type: optional "attested_device_actor"`

          default: attested_device_actor

        - `external_client_id: string`

        - `kid_hash: string`

        - `ip_address: optional string or null`

        - `user_agent: optional string or null`

    - `memory_id: string`

      The memory ID of the knowledge document that was deleted, e.g. "mem_..."; empty when the deletion did not return the document's ID.

    - `scan_project_id: string`

      The scan project the document belonged to, e.g. "spj_...".

    - `workspace_id: string`

      The workspace the scan project belongs to, e.g. "wrkspc_...".

    - `id: optional string`

      Unique identifier for the activity e.g. 'activity_abcd1234'

    - `access_via: optional "member" or "organization_admin" or "organization_capability" or 3 more or null`

      How the actor was authorized to make this change: "owner" (the scan project's owner), "member" (an individually added member), "organization_share" (the project is shared with the actor's organization), "organization_admin" (an administrator of the organization's security scanning), or "organization_capability" (one of the organization's all-projects capabilities, such as "Manage all projects", which apply to every project in their workspace). Absent when no project relationship was involved.

      - `"member"`

      - `"organization_admin"`

      - `"organization_capability"`

      - `"organization_share"`

      - `"owner"`

      - `"unspecified"`

    - `created_at: optional string`

      When this activity occurred.

      format: date-time

    - `organization_id: optional string or null`

      Organization ID this activity is associated with

    - `organization_uuid: optional string or null`

      Organization UUID where the activity occurred. Null when the activity is not tied to an organization (for example, login and logout events or calls to the Compliance API).

    - `previous_memory_version_id: optional string or null`

      The document's current version when it was deleted, e.g. "memver_...", which links this event to the document's version history; absent when it could not be confirmed which version was deleted.

  - `ClaudeSecurityKnowledgeDocumentUpdated object`

    A Claude Security scan project's knowledge document, such as its threat model, was changed.

    - `type: optional "claude_security_knowledge_document_updated"`

      default: claude_security_knowledge_document_updated

    - `actor: APIActor or UserActor or UnauthenticatedUserActor or 9 more`

      - `APIActor object`

        - `type: optional "api_actor"`

          default: api_actor

        - `api_key_id: string`

        - `ip_address: string`

        - `user_agent: string`

      - `UserActor object`

        - `type: optional "user_actor"`

          default: user_actor

        - `email_address: string`

          format: email

        - `ip_address: string`

        - `user_agent: string`

        - `user_id: string`

      - `UnauthenticatedUserActor object`

        - `type: optional "unauthenticated_user_actor"`

          default: unauthenticated_user_actor

        - `ip_address: string`

        - `user_agent: string`

        - `unauthenticated_email_address: optional string or null`

          format: email

      - `AnthropicActor object`

        - `type: optional "anthropic_actor"`

          default: anthropic_actor

        - `email_address: optional string or null`

          format: email

      - `SystemActor object`

        Automated background processing performed by Anthropic systems, acting
        without a user or customer credential.

        - `type: optional "system_actor"`

          default: system_actor

        - `service: optional string or null`

          Name of the automated process that performed the action, when known.

      - `AgentActor object`

        An agent acting under its own identity rather than a user's.

        - `type: optional "agent_actor"`

          default: agent_actor

        - `agent_id: string`

          The agent's ID, such as "cagt_01HX...".

      - `AdminAPIKeyActor object`

        - `type: optional "admin_api_key_actor"`

          default: admin_api_key_actor

        - `admin_api_key_id: string`

        - `ip_address: string`

        - `user_agent: string`

      - `ServiceAccountActor object`

        - `type: optional "service_account_actor"`

          default: service_account_actor

        - `ip_address: string`

        - `service_account_id: string`

        - `user_agent: string`

      - `ScimDirectorySyncActor object`

        - `type: optional "scim_directory_sync_actor"`

          default: scim_directory_sync_actor

        - `directory_id: string`

        - `workos_event_id: string`

        - `idp_connection_type: optional string or null`

      - `FederatedIdentityActor object`

        A federated external workload authenticated via a verified OIDC token.

        Carries the verified issuer, subject, and audience claims from the
        presented JWT.

        - `type: optional "federated_identity_actor"`

          default: federated_identity_actor

        - `issuer: string`

        - `subject: string`

        - `audience: optional array of string`

        - `ip_address: optional string or null`

        - `user_agent: optional string or null`

      - `FederatedActor object`

        An external identity asserted by a trusted provider — a cloud-provider
        gateway or a customer-registered federation issuer — acting without an
        Anthropic-provisioned account or service account.

        - `type: optional "federated_actor"`

          default: federated_actor

        - `provider: Aws or Azure or Gcp or Oidc`

          - `Aws object`

            Asserting party: the AWS account the organization is bound to.

            - `type: optional "aws"`

              default: aws

            - `account_id: string`

            - `signed_principal: string`

              The AWS-signed ARN of the IAM principal that requested the token.

          - `Azure object`

            Asserting party: the Azure subscription the organization is bound to.

            - `type: optional "azure"`

              default: azure

            - `subscription_id: string`

          - `Gcp object`

            Asserting party: the GCP project the organization is bound to.

            - `type: optional "gcp"`

              default: gcp

            - `project_number: string`

          - `Oidc object`

            Asserting party: a customer-registered OIDC federation issuer.

            - `type: optional "oidc"`

              default: oidc

            - `issuer: optional string or null`

              The federation issuer's URL. Null when the presented credential failed verification.

        - `ip_address: optional string or null`

        - `subject: optional string or null`

          The provider's verified identifier for the caller; its form depends on the provider.

        - `user_agent: optional string or null`

      - `AttestedDeviceActor object`

        An attested mobile device authenticated via Apple App Attest.

        - `type: optional "attested_device_actor"`

          default: attested_device_actor

        - `external_client_id: string`

        - `kid_hash: string`

        - `ip_address: optional string or null`

        - `user_agent: optional string or null`

    - `memory_id: string`

      The memory ID of the knowledge document that was changed, e.g. "mem_...".

    - `scan_project_id: string`

      The scan project the document belongs to, e.g. "spj_...".

    - `workspace_id: string`

      The workspace the scan project belongs to, e.g. "wrkspc_...".

    - `id: optional string`

      Unique identifier for the activity e.g. 'activity_abcd1234'

    - `access_via: optional "member" or "organization_admin" or "organization_capability" or 3 more or null`

      How the actor was authorized to make this change: "owner" (the scan project's owner), "member" (an individually added member), "organization_share" (the project is shared with the actor's organization), "organization_admin" (an administrator of the organization's security scanning), or "organization_capability" (one of the organization's all-projects capabilities, such as "Manage all projects", which apply to every project in their workspace). Absent when no project relationship was involved; events recorded before this field was introduced omit it.

      - `"member"`

      - `"organization_admin"`

      - `"organization_capability"`

      - `"organization_share"`

      - `"owner"`

      - `"unspecified"`

    - `created_at: optional string`

      When this activity occurred.

      format: date-time

    - `memory_version_id: optional string or null`

      The version of the document this change produced, e.g. "memver_...", which links this event to the document's version history; absent in the rare case that no version identifier is available for the change.

    - `organization_id: optional string or null`

      Organization ID this activity is associated with

    - `organization_uuid: optional string or null`

      Organization UUID where the activity occurred. Null when the activity is not tied to an organization (for example, login and logout events or calls to the Compliance API).

    - `updated_fields: optional array of string`

      The parts of the document that were changed: "content" (its text), "name". Absent or empty on events that did not record which parts were changed.

  - `ClaudeSecurityKnowledgeDocumentVersionRestored object`

    An earlier version of a Claude Security scan project's knowledge document, such as its threat model, was written back as the document's newest version.

    - `type: optional "claude_security_knowledge_document_version_restored"`

      default: claude_security_knowledge_document_version_restored

    - `actor: APIActor or UserActor or UnauthenticatedUserActor or 9 more`

      - `APIActor object`

        - `type: optional "api_actor"`

          default: api_actor

        - `api_key_id: string`

        - `ip_address: string`

        - `user_agent: string`

      - `UserActor object`

        - `type: optional "user_actor"`

          default: user_actor

        - `email_address: string`

          format: email

        - `ip_address: string`

        - `user_agent: string`

        - `user_id: string`

      - `UnauthenticatedUserActor object`

        - `type: optional "unauthenticated_user_actor"`

          default: unauthenticated_user_actor

        - `ip_address: string`

        - `user_agent: string`

        - `unauthenticated_email_address: optional string or null`

          format: email

      - `AnthropicActor object`

        - `type: optional "anthropic_actor"`

          default: anthropic_actor

        - `email_address: optional string or null`

          format: email

      - `SystemActor object`

        Automated background processing performed by Anthropic systems, acting
        without a user or customer credential.

        - `type: optional "system_actor"`

          default: system_actor

        - `service: optional string or null`

          Name of the automated process that performed the action, when known.

      - `AgentActor object`

        An agent acting under its own identity rather than a user's.

        - `type: optional "agent_actor"`

          default: agent_actor

        - `agent_id: string`

          The agent's ID, such as "cagt_01HX...".

      - `AdminAPIKeyActor object`

        - `type: optional "admin_api_key_actor"`

          default: admin_api_key_actor

        - `admin_api_key_id: string`

        - `ip_address: string`

        - `user_agent: string`

      - `ServiceAccountActor object`

        - `type: optional "service_account_actor"`

          default: service_account_actor

        - `ip_address: string`

        - `service_account_id: string`

        - `user_agent: string`

      - `ScimDirectorySyncActor object`

        - `type: optional "scim_directory_sync_actor"`

          default: scim_directory_sync_actor

        - `directory_id: string`

        - `workos_event_id: string`

        - `idp_connection_type: optional string or null`

      - `FederatedIdentityActor object`

        A federated external workload authenticated via a verified OIDC token.

        Carries the verified issuer, subject, and audience claims from the
        presented JWT.

        - `type: optional "federated_identity_actor"`

          default: federated_identity_actor

        - `issuer: string`

        - `subject: string`

        - `audience: optional array of string`

        - `ip_address: optional string or null`

        - `user_agent: optional string or null`

      - `FederatedActor object`

        An external identity asserted by a trusted provider — a cloud-provider
        gateway or a customer-registered federation issuer — acting without an
        Anthropic-provisioned account or service account.

        - `type: optional "federated_actor"`

          default: federated_actor

        - `provider: Aws or Azure or Gcp or Oidc`

          - `Aws object`

            Asserting party: the AWS account the organization is bound to.

            - `type: optional "aws"`

              default: aws

            - `account_id: string`

            - `signed_principal: string`

              The AWS-signed ARN of the IAM principal that requested the token.

          - `Azure object`

            Asserting party: the Azure subscription the organization is bound to.

            - `type: optional "azure"`

              default: azure

            - `subscription_id: string`

          - `Gcp object`

            Asserting party: the GCP project the organization is bound to.

            - `type: optional "gcp"`

              default: gcp

            - `project_number: string`

          - `Oidc object`

            Asserting party: a customer-registered OIDC federation issuer.

            - `type: optional "oidc"`

              default: oidc

            - `issuer: optional string or null`

              The federation issuer's URL. Null when the presented credential failed verification.

        - `ip_address: optional string or null`

        - `subject: optional string or null`

          The provider's verified identifier for the caller; its form depends on the provider.

        - `user_agent: optional string or null`

      - `AttestedDeviceActor object`

        An attested mobile device authenticated via Apple App Attest.

        - `type: optional "attested_device_actor"`

          default: attested_device_actor

        - `external_client_id: string`

        - `kid_hash: string`

        - `ip_address: optional string or null`

        - `user_agent: optional string or null`

    - `memory_id: string`

      The memory ID of the knowledge document that was restored, e.g. "mem_...".

    - `restored_from_memory_version_id: string`

      The earlier version whose text was written back, e.g. "memver_...".

    - `scan_project_id: string`

      The scan project the document belongs to, e.g. "spj_...".

    - `workspace_id: string`

      The workspace the scan project belongs to, e.g. "wrkspc_...".

    - `id: optional string`

      Unique identifier for the activity e.g. 'activity_abcd1234'

    - `access_via: optional "member" or "organization_admin" or "organization_capability" or 3 more or null`

      How the actor was authorized to make this change: "owner" (the scan project's owner), "member" (an individually added member), "organization_share" (the project is shared with the actor's organization), "organization_admin" (an administrator of the organization's security scanning), or "organization_capability" (one of the organization's all-projects capabilities, such as "Manage all projects", which apply to every project in their workspace). Absent when no project relationship was involved; events recorded before this field was introduced omit it.

      - `"member"`

      - `"organization_admin"`

      - `"organization_capability"`

      - `"organization_share"`

      - `"owner"`

      - `"unspecified"`

    - `created_at: optional string`

      When this activity occurred.

      format: date-time

    - `memory_version_id: optional string or null`

      The new version this restore produced, e.g. "memver_...", which links this event to the document's version history; absent in the rare case that no version identifier is available for the change.

    - `organization_id: optional string or null`

      Organization ID this activity is associated with

    - `organization_uuid: optional string or null`

      Organization UUID where the activity occurred. Null when the activity is not tied to an organization (for example, login and logout events or calls to the Compliance API).

  - `ClaudeSecurityScanProjectAssetAdded object`

    A repository was added to a Claude Security scan project.

    - `type: optional "claude_security_scan_project_asset_added"`

      default: claude_security_scan_project_asset_added

    - `actor: APIActor or UserActor or UnauthenticatedUserActor or 9 more`

      - `APIActor object`

        - `type: optional "api_actor"`

          default: api_actor

        - `api_key_id: string`

        - `ip_address: string`

        - `user_agent: string`

      - `UserActor object`

        - `type: optional "user_actor"`

          default: user_actor

        - `email_address: string`

          format: email

        - `ip_address: string`

        - `user_agent: string`

        - `user_id: string`

      - `UnauthenticatedUserActor object`

        - `type: optional "unauthenticated_user_actor"`

          default: unauthenticated_user_actor

        - `ip_address: string`

        - `user_agent: string`

        - `unauthenticated_email_address: optional string or null`

          format: email

      - `AnthropicActor object`

        - `type: optional "anthropic_actor"`

          default: anthropic_actor

        - `email_address: optional string or null`

          format: email

      - `SystemActor object`

        Automated background processing performed by Anthropic systems, acting
        without a user or customer credential.

        - `type: optional "system_actor"`

          default: system_actor

        - `service: optional string or null`

          Name of the automated process that performed the action, when known.

      - `AgentActor object`

        An agent acting under its own identity rather than a user's.

        - `type: optional "agent_actor"`

          default: agent_actor

        - `agent_id: string`

          The agent's ID, such as "cagt_01HX...".

      - `AdminAPIKeyActor object`

        - `type: optional "admin_api_key_actor"`

          default: admin_api_key_actor

        - `admin_api_key_id: string`

        - `ip_address: string`

        - `user_agent: string`

      - `ServiceAccountActor object`

        - `type: optional "service_account_actor"`

          default: service_account_actor

        - `ip_address: string`

        - `service_account_id: string`

        - `user_agent: string`

      - `ScimDirectorySyncActor object`

        - `type: optional "scim_directory_sync_actor"`

          default: scim_directory_sync_actor

        - `directory_id: string`

        - `workos_event_id: string`

        - `idp_connection_type: optional string or null`

      - `FederatedIdentityActor object`

        A federated external workload authenticated via a verified OIDC token.

        Carries the verified issuer, subject, and audience claims from the
        presented JWT.

        - `type: optional "federated_identity_actor"`

          default: federated_identity_actor

        - `issuer: string`

        - `subject: string`

        - `audience: optional array of string`

        - `ip_address: optional string or null`

        - `user_agent: optional string or null`

      - `FederatedActor object`

        An external identity asserted by a trusted provider — a cloud-provider
        gateway or a customer-registered federation issuer — acting without an
        Anthropic-provisioned account or service account.

        - `type: optional "federated_actor"`

          default: federated_actor

        - `provider: Aws or Azure or Gcp or Oidc`

          - `Aws object`

            Asserting party: the AWS account the organization is bound to.

            - `type: optional "aws"`

              default: aws

            - `account_id: string`

            - `signed_principal: string`

              The AWS-signed ARN of the IAM principal that requested the token.

          - `Azure object`

            Asserting party: the Azure subscription the organization is bound to.

            - `type: optional "azure"`

              default: azure

            - `subscription_id: string`

          - `Gcp object`

            Asserting party: the GCP project the organization is bound to.

            - `type: optional "gcp"`

              default: gcp

            - `project_number: string`

          - `Oidc object`

            Asserting party: a customer-registered OIDC federation issuer.

            - `type: optional "oidc"`

              default: oidc

            - `issuer: optional string or null`

              The federation issuer's URL. Null when the presented credential failed verification.

        - `ip_address: optional string or null`

        - `subject: optional string or null`

          The provider's verified identifier for the caller; its form depends on the provider.

        - `user_agent: optional string or null`

      - `AttestedDeviceActor object`

        An attested mobile device authenticated via Apple App Attest.

        - `type: optional "attested_device_actor"`

          default: attested_device_actor

        - `external_client_id: string`

        - `kid_hash: string`

        - `ip_address: optional string or null`

        - `user_agent: optional string or null`

    - `asset_id: string`

      The asset ID of the repository, e.g. "asst_...".

    - `scan_project_id: string`

      The scan project the repository was added to, e.g. "spj_...".

    - `workspace_id: string`

      The workspace the scan project belongs to, e.g. "wrkspc_...".

    - `id: optional string`

      Unique identifier for the activity e.g. 'activity_abcd1234'

    - `access_via: optional "member" or "organization_admin" or "organization_capability" or 3 more or null`

      How the actor was authorized to make this change: "owner" (the scan project's owner), "member" (an individually added member), "organization_share" (the project is shared with the actor's organization), "organization_admin" (an administrator of the organization's security scanning), or "organization_capability" (one of the organization's all-projects capabilities, such as "Manage all projects", which apply to every project in their workspace). Absent when no project relationship was involved.

      - `"member"`

      - `"organization_admin"`

      - `"organization_capability"`

      - `"organization_share"`

      - `"owner"`

      - `"unspecified"`

    - `created_at: optional string`

      When this activity occurred.

      format: date-time

    - `organization_id: optional string or null`

      Organization ID this activity is associated with

    - `organization_uuid: optional string or null`

      Organization UUID where the activity occurred. Null when the activity is not tied to an organization (for example, login and logout events or calls to the Compliance API).

  - `ClaudeSecurityScanProjectAssetRemoved object`

    A repository was removed from a Claude Security scan project.

    - `type: optional "claude_security_scan_project_asset_removed"`

      default: claude_security_scan_project_asset_removed

    - `actor: APIActor or UserActor or UnauthenticatedUserActor or 9 more`

      - `APIActor object`

        - `type: optional "api_actor"`

          default: api_actor

        - `api_key_id: string`

        - `ip_address: string`

        - `user_agent: string`

      - `UserActor object`

        - `type: optional "user_actor"`

          default: user_actor

        - `email_address: string`

          format: email

        - `ip_address: string`

        - `user_agent: string`

        - `user_id: string`

      - `UnauthenticatedUserActor object`

        - `type: optional "unauthenticated_user_actor"`

          default: unauthenticated_user_actor

        - `ip_address: string`

        - `user_agent: string`

        - `unauthenticated_email_address: optional string or null`

          format: email

      - `AnthropicActor object`

        - `type: optional "anthropic_actor"`

          default: anthropic_actor

        - `email_address: optional string or null`

          format: email

      - `SystemActor object`

        Automated background processing performed by Anthropic systems, acting
        without a user or customer credential.

        - `type: optional "system_actor"`

          default: system_actor

        - `service: optional string or null`

          Name of the automated process that performed the action, when known.

      - `AgentActor object`

        An agent acting under its own identity rather than a user's.

        - `type: optional "agent_actor"`

          default: agent_actor

        - `agent_id: string`

          The agent's ID, such as "cagt_01HX...".

      - `AdminAPIKeyActor object`

        - `type: optional "admin_api_key_actor"`

          default: admin_api_key_actor

        - `admin_api_key_id: string`

        - `ip_address: string`

        - `user_agent: string`

      - `ServiceAccountActor object`

        - `type: optional "service_account_actor"`

          default: service_account_actor

        - `ip_address: string`

        - `service_account_id: string`

        - `user_agent: string`

      - `ScimDirectorySyncActor object`

        - `type: optional "scim_directory_sync_actor"`

          default: scim_directory_sync_actor

        - `directory_id: string`

        - `workos_event_id: string`

        - `idp_connection_type: optional string or null`

      - `FederatedIdentityActor object`

        A federated external workload authenticated via a verified OIDC token.

        Carries the verified issuer, subject, and audience claims from the
        presented JWT.

        - `type: optional "federated_identity_actor"`

          default: federated_identity_actor

        - `issuer: string`

        - `subject: string`

        - `audience: optional array of string`

        - `ip_address: optional string or null`

        - `user_agent: optional string or null`

      - `FederatedActor object`

        An external identity asserted by a trusted provider — a cloud-provider
        gateway or a customer-registered federation issuer — acting without an
        Anthropic-provisioned account or service account.

        - `type: optional "federated_actor"`

          default: federated_actor

        - `provider: Aws or Azure or Gcp or Oidc`

          - `Aws object`

            Asserting party: the AWS account the organization is bound to.

            - `type: optional "aws"`

              default: aws

            - `account_id: string`

            - `signed_principal: string`

              The AWS-signed ARN of the IAM principal that requested the token.

          - `Azure object`

            Asserting party: the Azure subscription the organization is bound to.

            - `type: optional "azure"`

              default: azure

            - `subscription_id: string`

          - `Gcp object`

            Asserting party: the GCP project the organization is bound to.

            - `type: optional "gcp"`

              default: gcp

            - `project_number: string`

          - `Oidc object`

            Asserting party: a customer-registered OIDC federation issuer.

            - `type: optional "oidc"`

              default: oidc

            - `issuer: optional string or null`

              The federation issuer's URL. Null when the presented credential failed verification.

        - `ip_address: optional string or null`

        - `subject: optional string or null`

          The provider's verified identifier for the caller; its form depends on the provider.

        - `user_agent: optional string or null`

      - `AttestedDeviceActor object`

        An attested mobile device authenticated via Apple App Attest.

        - `type: optional "attested_device_actor"`

          default: attested_device_actor

        - `external_client_id: string`

        - `kid_hash: string`

        - `ip_address: optional string or null`

        - `user_agent: optional string or null`

    - `asset_id: string`

      The asset ID of the repository, e.g. "asst_...".

    - `scan_project_id: string`

      The scan project the repository was removed from, e.g. "spj_...".

    - `workspace_id: string`

      The workspace the scan project belongs to, e.g. "wrkspc_...".

    - `id: optional string`

      Unique identifier for the activity e.g. 'activity_abcd1234'

    - `access_via: optional "member" or "organization_admin" or "organization_capability" or 3 more or null`

      How the actor was authorized to make this change: "owner" (the scan project's owner), "member" (an individually added member), "organization_share" (the project is shared with the actor's organization), "organization_admin" (an administrator of the organization's security scanning), or "organization_capability" (one of the organization's all-projects capabilities, such as "Manage all projects", which apply to every project in their workspace). Absent when no project relationship was involved.

      - `"member"`

      - `"organization_admin"`

      - `"organization_capability"`

      - `"organization_share"`

      - `"owner"`

      - `"unspecified"`

    - `created_at: optional string`

      When this activity occurred.

      format: date-time

    - `organization_id: optional string or null`

      Organization ID this activity is associated with

    - `organization_uuid: optional string or null`

      Organization UUID where the activity occurred. Null when the activity is not tied to an organization (for example, login and logout events or calls to the Compliance API).

  - `ClaudeSecurityScanProjectAssetUpdated object`

    A repository's scan settings, such as its branch or directories, were changed in a Claude Security scan project.

    - `type: optional "claude_security_scan_project_asset_updated"`

      default: claude_security_scan_project_asset_updated

    - `actor: APIActor or UserActor or UnauthenticatedUserActor or 9 more`

      - `APIActor object`

        - `type: optional "api_actor"`

          default: api_actor

        - `api_key_id: string`

        - `ip_address: string`

        - `user_agent: string`

      - `UserActor object`

        - `type: optional "user_actor"`

          default: user_actor

        - `email_address: string`

          format: email

        - `ip_address: string`

        - `user_agent: string`

        - `user_id: string`

      - `UnauthenticatedUserActor object`

        - `type: optional "unauthenticated_user_actor"`

          default: unauthenticated_user_actor

        - `ip_address: string`

        - `user_agent: string`

        - `unauthenticated_email_address: optional string or null`

          format: email

      - `AnthropicActor object`

        - `type: optional "anthropic_actor"`

          default: anthropic_actor

        - `email_address: optional string or null`

          format: email

      - `SystemActor object`

        Automated background processing performed by Anthropic systems, acting
        without a user or customer credential.

        - `type: optional "system_actor"`

          default: system_actor

        - `service: optional string or null`

          Name of the automated process that performed the action, when known.

      - `AgentActor object`

        An agent acting under its own identity rather than a user's.

        - `type: optional "agent_actor"`

          default: agent_actor

        - `agent_id: string`

          The agent's ID, such as "cagt_01HX...".

      - `AdminAPIKeyActor object`

        - `type: optional "admin_api_key_actor"`

          default: admin_api_key_actor

        - `admin_api_key_id: string`

        - `ip_address: string`

        - `user_agent: string`

      - `ServiceAccountActor object`

        - `type: optional "service_account_actor"`

          default: service_account_actor

        - `ip_address: string`

        - `service_account_id: string`

        - `user_agent: string`

      - `ScimDirectorySyncActor object`

        - `type: optional "scim_directory_sync_actor"`

          default: scim_directory_sync_actor

        - `directory_id: string`

        - `workos_event_id: string`

        - `idp_connection_type: optional string or null`

      - `FederatedIdentityActor object`

        A federated external workload authenticated via a verified OIDC token.

        Carries the verified issuer, subject, and audience claims from the
        presented JWT.

        - `type: optional "federated_identity_actor"`

          default: federated_identity_actor

        - `issuer: string`

        - `subject: string`

        - `audience: optional array of string`

        - `ip_address: optional string or null`

        - `user_agent: optional string or null`

      - `FederatedActor object`

        An external identity asserted by a trusted provider — a cloud-provider
        gateway or a customer-registered federation issuer — acting without an
        Anthropic-provisioned account or service account.

        - `type: optional "federated_actor"`

          default: federated_actor

        - `provider: Aws or Azure or Gcp or Oidc`

          - `Aws object`

            Asserting party: the AWS account the organization is bound to.

            - `type: optional "aws"`

              default: aws

            - `account_id: string`

            - `signed_principal: string`

              The AWS-signed ARN of the IAM principal that requested the token.

          - `Azure object`

            Asserting party: the Azure subscription the organization is bound to.

            - `type: optional "azure"`

              default: azure

            - `subscription_id: string`

          - `Gcp object`

            Asserting party: the GCP project the organization is bound to.

            - `type: optional "gcp"`

              default: gcp

            - `project_number: string`

          - `Oidc object`

            Asserting party: a customer-registered OIDC federation issuer.

            - `type: optional "oidc"`

              default: oidc

            - `issuer: optional string or null`

              The federation issuer's URL. Null when the presented credential failed verification.

        - `ip_address: optional string or null`

        - `subject: optional string or null`

          The provider's verified identifier for the caller; its form depends on the provider.

        - `user_agent: optional string or null`

      - `AttestedDeviceActor object`

        An attested mobile device authenticated via Apple App Attest.

        - `type: optional "attested_device_actor"`

          default: attested_device_actor

        - `external_client_id: string`

        - `kid_hash: string`

        - `ip_address: optional string or null`

        - `user_agent: optional string or null`

    - `asset_id: string`

      The asset ID of the repository, e.g. "asst_...".

    - `scan_project_id: string`

      The scan project the repository belongs to, e.g. "spj_...".

    - `workspace_id: string`

      The workspace the scan project belongs to, e.g. "wrkspc_...".

    - `id: optional string`

      Unique identifier for the activity e.g. 'activity_abcd1234'

    - `access_via: optional "member" or "organization_admin" or "organization_capability" or 3 more or null`

      How the actor was authorized to make this change: "owner" (the scan project's owner), "member" (an individually added member), "organization_share" (the project is shared with the actor's organization), "organization_admin" (an administrator of the organization's security scanning), or "organization_capability" (one of the organization's all-projects capabilities, such as "Manage all projects", which apply to every project in their workspace). Absent when no project relationship was involved.

      - `"member"`

      - `"organization_admin"`

      - `"organization_capability"`

      - `"organization_share"`

      - `"owner"`

      - `"unspecified"`

    - `created_at: optional string`

      When this activity occurred.

      format: date-time

    - `organization_id: optional string or null`

      Organization ID this activity is associated with

    - `organization_uuid: optional string or null`

      Organization UUID where the activity occurred. Null when the activity is not tied to an organization (for example, login and logout events or calls to the Compliance API).

    - `updated_fields: optional array of string`

      The settings whose value changed, e.g. "branch", "base_paths" (directories that are scanned) or "exclude_paths" (directories left out). The list can be empty.

  - `ClaudeSecurityScanProjectOwnershipTransferred object`

    Ownership of a Claude Security scan project was transferred to a member of the organization.

    - `type: optional "claude_security_scan_project_ownership_transferred"`

      default: claude_security_scan_project_ownership_transferred

    - `actor: APIActor or UserActor or UnauthenticatedUserActor or 9 more`

      - `APIActor object`

        - `type: optional "api_actor"`

          default: api_actor

        - `api_key_id: string`

        - `ip_address: string`

        - `user_agent: string`

      - `UserActor object`

        - `type: optional "user_actor"`

          default: user_actor

        - `email_address: string`

          format: email

        - `ip_address: string`

        - `user_agent: string`

        - `user_id: string`

      - `UnauthenticatedUserActor object`

        - `type: optional "unauthenticated_user_actor"`

          default: unauthenticated_user_actor

        - `ip_address: string`

        - `user_agent: string`

        - `unauthenticated_email_address: optional string or null`

          format: email

      - `AnthropicActor object`

        - `type: optional "anthropic_actor"`

          default: anthropic_actor

        - `email_address: optional string or null`

          format: email

      - `SystemActor object`

        Automated background processing performed by Anthropic systems, acting
        without a user or customer credential.

        - `type: optional "system_actor"`

          default: system_actor

        - `service: optional string or null`

          Name of the automated process that performed the action, when known.

      - `AgentActor object`

        An agent acting under its own identity rather than a user's.

        - `type: optional "agent_actor"`

          default: agent_actor

        - `agent_id: string`

          The agent's ID, such as "cagt_01HX...".

      - `AdminAPIKeyActor object`

        - `type: optional "admin_api_key_actor"`

          default: admin_api_key_actor

        - `admin_api_key_id: string`

        - `ip_address: string`

        - `user_agent: string`

      - `ServiceAccountActor object`

        - `type: optional "service_account_actor"`

          default: service_account_actor

        - `ip_address: string`

        - `service_account_id: string`

        - `user_agent: string`

      - `ScimDirectorySyncActor object`

        - `type: optional "scim_directory_sync_actor"`

          default: scim_directory_sync_actor

        - `directory_id: string`

        - `workos_event_id: string`

        - `idp_connection_type: optional string or null`

      - `FederatedIdentityActor object`

        A federated external workload authenticated via a verified OIDC token.

        Carries the verified issuer, subject, and audience claims from the
        presented JWT.

        - `type: optional "federated_identity_actor"`

          default: federated_identity_actor

        - `issuer: string`

        - `subject: string`

        - `audience: optional array of string`

        - `ip_address: optional string or null`

        - `user_agent: optional string or null`

      - `FederatedActor object`

        An external identity asserted by a trusted provider — a cloud-provider
        gateway or a customer-registered federation issuer — acting without an
        Anthropic-provisioned account or service account.

        - `type: optional "federated_actor"`

          default: federated_actor

        - `provider: Aws or Azure or Gcp or Oidc`

          - `Aws object`

            Asserting party: the AWS account the organization is bound to.

            - `type: optional "aws"`

              default: aws

            - `account_id: string`

            - `signed_principal: string`

              The AWS-signed ARN of the IAM principal that requested the token.

          - `Azure object`

            Asserting party: the Azure subscription the organization is bound to.

            - `type: optional "azure"`

              default: azure

            - `subscription_id: string`

          - `Gcp object`

            Asserting party: the GCP project the organization is bound to.

            - `type: optional "gcp"`

              default: gcp

            - `project_number: string`

          - `Oidc object`

            Asserting party: a customer-registered OIDC federation issuer.

            - `type: optional "oidc"`

              default: oidc

            - `issuer: optional string or null`

              The federation issuer's URL. Null when the presented credential failed verification.

        - `ip_address: optional string or null`

        - `subject: optional string or null`

          The provider's verified identifier for the caller; its form depends on the provider.

        - `user_agent: optional string or null`

      - `AttestedDeviceActor object`

        An attested mobile device authenticated via Apple App Attest.

        - `type: optional "attested_device_actor"`

          default: attested_device_actor

        - `external_client_id: string`

        - `kid_hash: string`

        - `ip_address: optional string or null`

        - `user_agent: optional string or null`

    - `new_owner_id: string`

      The person who became the scan project's owner, e.g. "user_...".

    - `scan_project_id: string`

      The scan project whose ownership was transferred, e.g. "spj_...".

    - `workspace_id: string`

      The workspace the scan project belongs to, e.g. "wrkspc_...".

    - `id: optional string`

      Unique identifier for the activity e.g. 'activity_abcd1234'

    - `access_via: optional "organization_admin" or "organization_capability" or "owner" or "unspecified" or null`

      How the actor was authorized to make this change: "owner" (the scan project's owner before the transfer), "organization_admin" (an administrator of the organization's security scanning), or "organization_capability" (one of the organization's all-projects capabilities, such as "Manage all projects", which apply to every project in their workspace); absent when no project relationship was involved.

      - `"organization_admin"`

      - `"organization_capability"`

      - `"owner"`

      - `"unspecified"`

    - `created_at: optional string`

      When this activity occurred.

      format: date-time

    - `organization_id: optional string or null`

      Organization ID this activity is associated with

    - `organization_uuid: optional string or null`

      Organization UUID where the activity occurred. Null when the activity is not tied to an organization (for example, login and logout events or calls to the Compliance API).

    - `previous_owner_id: optional string or null`

      The person who owned the scan project before the transfer, e.g. "user_..."; absent when the scan project had no owner before the transfer.

  - `ClaudeSkillAutoDisabled object`

    A skill that had been turned on for a member automatically was turned off for them automatically, not by the member; reason says why.

    - `type: optional "claude_skill_auto_disabled"`

      default: claude_skill_auto_disabled

    - `actor: APIActor or UserActor or UnauthenticatedUserActor or 9 more`

      - `APIActor object`

        - `type: optional "api_actor"`

          default: api_actor

        - `api_key_id: string`

        - `ip_address: string`

        - `user_agent: string`

      - `UserActor object`

        - `type: optional "user_actor"`

          default: user_actor

        - `email_address: string`

          format: email

        - `ip_address: string`

        - `user_agent: string`

        - `user_id: string`

      - `UnauthenticatedUserActor object`

        - `type: optional "unauthenticated_user_actor"`

          default: unauthenticated_user_actor

        - `ip_address: string`

        - `user_agent: string`

        - `unauthenticated_email_address: optional string or null`

          format: email

      - `AnthropicActor object`

        - `type: optional "anthropic_actor"`

          default: anthropic_actor

        - `email_address: optional string or null`

          format: email

      - `SystemActor object`

        Automated background processing performed by Anthropic systems, acting
        without a user or customer credential.

        - `type: optional "system_actor"`

          default: system_actor

        - `service: optional string or null`

          Name of the automated process that performed the action, when known.

      - `AgentActor object`

        An agent acting under its own identity rather than a user's.

        - `type: optional "agent_actor"`

          default: agent_actor

        - `agent_id: string`

          The agent's ID, such as "cagt_01HX...".

      - `AdminAPIKeyActor object`

        - `type: optional "admin_api_key_actor"`

          default: admin_api_key_actor

        - `admin_api_key_id: string`

        - `ip_address: string`

        - `user_agent: string`

      - `ServiceAccountActor object`

        - `type: optional "service_account_actor"`

          default: service_account_actor

        - `ip_address: string`

        - `service_account_id: string`

        - `user_agent: string`

      - `ScimDirectorySyncActor object`

        - `type: optional "scim_directory_sync_actor"`

          default: scim_directory_sync_actor

        - `directory_id: string`

        - `workos_event_id: string`

        - `idp_connection_type: optional string or null`

      - `FederatedIdentityActor object`

        A federated external workload authenticated via a verified OIDC token.

        Carries the verified issuer, subject, and audience claims from the
        presented JWT.

        - `type: optional "federated_identity_actor"`

          default: federated_identity_actor

        - `issuer: string`

        - `subject: string`

        - `audience: optional array of string`

        - `ip_address: optional string or null`

        - `user_agent: optional string or null`

      - `FederatedActor object`

        An external identity asserted by a trusted provider — a cloud-provider
        gateway or a customer-registered federation issuer — acting without an
        Anthropic-provisioned account or service account.

        - `type: optional "federated_actor"`

          default: federated_actor

        - `provider: Aws or Azure or Gcp or Oidc`

          - `Aws object`

            Asserting party: the AWS account the organization is bound to.

            - `type: optional "aws"`

              default: aws

            - `account_id: string`

            - `signed_principal: string`

              The AWS-signed ARN of the IAM principal that requested the token.

          - `Azure object`

            Asserting party: the Azure subscription the organization is bound to.

            - `type: optional "azure"`

              default: azure

            - `subscription_id: string`

          - `Gcp object`

            Asserting party: the GCP project the organization is bound to.

            - `type: optional "gcp"`

              default: gcp

            - `project_number: string`

          - `Oidc object`

            Asserting party: a customer-registered OIDC federation issuer.

            - `type: optional "oidc"`

              default: oidc

            - `issuer: optional string or null`

              The federation issuer's URL. Null when the presented credential failed verification.

        - `ip_address: optional string or null`

        - `subject: optional string or null`

          The provider's verified identifier for the caller; its form depends on the provider.

        - `user_agent: optional string or null`

      - `AttestedDeviceActor object`

        An attested mobile device authenticated via Apple App Attest.

        - `type: optional "attested_device_actor"`

          default: attested_device_actor

        - `external_client_id: string`

        - `kid_hash: string`

        - `ip_address: optional string or null`

        - `user_agent: optional string or null`

    - `reason: "auto_enable_reverted" or "content_changed" or "unspecified"`

      Why the skill was turned off automatically: "content_changed" (a change to the skill was saved or attempted, or the skill was scanned again, and it could not be confirmed as still eligible to be on automatically) or "auto_enable_reverted" (Anthropic turned off skills that had been turned on automatically; not in response to a change to this skill).

      - `"auto_enable_reverted"`

      - `"content_changed"`

      - `"unspecified"`

    - `user_id: string`

      The member the skill was turned off for.

    - `id: optional string`

      Unique identifier for the activity e.g. 'activity_abcd1234'

    - `created_at: optional string`

      When this activity occurred.

      format: date-time

    - `organization_id: optional string or null`

      Organization ID this activity is associated with

    - `organization_uuid: optional string or null`

      Organization UUID where the activity occurred. Null when the activity is not tied to an organization (for example, login and logout events or calls to the Compliance API).

    - `shared_by_user_id: optional string or null`

      For a skill that had been turned on because it was shared: the member who shared it.

    - `skill_id: optional string or null`

      The skill that was turned off.

    - `skill_name: optional string or null`

      The name of the skill that was turned off.

    - `skill_version: optional string or null`

      The version of the skill the member had just before it was turned off. Absent when not known.

  - `ClaudeSkillAutoEnabled object`

    A skill was turned on for a member automatically, not by the member; trigger gives the cause, such as another member sharing an eligible skill with them.

    - `type: optional "claude_skill_auto_enabled"`

      default: claude_skill_auto_enabled

    - `actor: APIActor or UserActor or UnauthenticatedUserActor or 9 more`

      - `APIActor object`

        - `type: optional "api_actor"`

          default: api_actor

        - `api_key_id: string`

        - `ip_address: string`

        - `user_agent: string`

      - `UserActor object`

        - `type: optional "user_actor"`

          default: user_actor

        - `email_address: string`

          format: email

        - `ip_address: string`

        - `user_agent: string`

        - `user_id: string`

      - `UnauthenticatedUserActor object`

        - `type: optional "unauthenticated_user_actor"`

          default: unauthenticated_user_actor

        - `ip_address: string`

        - `user_agent: string`

        - `unauthenticated_email_address: optional string or null`

          format: email

      - `AnthropicActor object`

        - `type: optional "anthropic_actor"`

          default: anthropic_actor

        - `email_address: optional string or null`

          format: email

      - `SystemActor object`

        Automated background processing performed by Anthropic systems, acting
        without a user or customer credential.

        - `type: optional "system_actor"`

          default: system_actor

        - `service: optional string or null`

          Name of the automated process that performed the action, when known.

      - `AgentActor object`

        An agent acting under its own identity rather than a user's.

        - `type: optional "agent_actor"`

          default: agent_actor

        - `agent_id: string`

          The agent's ID, such as "cagt_01HX...".

      - `AdminAPIKeyActor object`

        - `type: optional "admin_api_key_actor"`

          default: admin_api_key_actor

        - `admin_api_key_id: string`

        - `ip_address: string`

        - `user_agent: string`

      - `ServiceAccountActor object`

        - `type: optional "service_account_actor"`

          default: service_account_actor

        - `ip_address: string`

        - `service_account_id: string`

        - `user_agent: string`

      - `ScimDirectorySyncActor object`

        - `type: optional "scim_directory_sync_actor"`

          default: scim_directory_sync_actor

        - `directory_id: string`

        - `workos_event_id: string`

        - `idp_connection_type: optional string or null`

      - `FederatedIdentityActor object`

        A federated external workload authenticated via a verified OIDC token.

        Carries the verified issuer, subject, and audience claims from the
        presented JWT.

        - `type: optional "federated_identity_actor"`

          default: federated_identity_actor

        - `issuer: string`

        - `subject: string`

        - `audience: optional array of string`

        - `ip_address: optional string or null`

        - `user_agent: optional string or null`

      - `FederatedActor object`

        An external identity asserted by a trusted provider — a cloud-provider
        gateway or a customer-registered federation issuer — acting without an
        Anthropic-provisioned account or service account.

        - `type: optional "federated_actor"`

          default: federated_actor

        - `provider: Aws or Azure or Gcp or Oidc`

          - `Aws object`

            Asserting party: the AWS account the organization is bound to.

            - `type: optional "aws"`

              default: aws

            - `account_id: string`

            - `signed_principal: string`

              The AWS-signed ARN of the IAM principal that requested the token.

          - `Azure object`

            Asserting party: the Azure subscription the organization is bound to.

            - `type: optional "azure"`

              default: azure

            - `subscription_id: string`

          - `Gcp object`

            Asserting party: the GCP project the organization is bound to.

            - `type: optional "gcp"`

              default: gcp

            - `project_number: string`

          - `Oidc object`

            Asserting party: a customer-registered OIDC federation issuer.

            - `type: optional "oidc"`

              default: oidc

            - `issuer: optional string or null`

              The federation issuer's URL. Null when the presented credential failed verification.

        - `ip_address: optional string or null`

        - `subject: optional string or null`

          The provider's verified identifier for the caller; its form depends on the provider.

        - `user_agent: optional string or null`

      - `AttestedDeviceActor object`

        An attested mobile device authenticated via Apple App Attest.

        - `type: optional "attested_device_actor"`

          default: attested_device_actor

        - `external_client_id: string`

        - `kid_hash: string`

        - `ip_address: optional string or null`

        - `user_agent: optional string or null`

    - `trigger: "share" or "unspecified"`

      What caused the skill to be turned on automatically: "share" (another member shared it with the member, directly or through a group).

      - `"share"`

      - `"unspecified"`

    - `user_id: string`

      The member the skill was turned on for.

    - `id: optional string`

      Unique identifier for the activity e.g. 'activity_abcd1234'

    - `created_at: optional string`

      When this activity occurred.

      format: date-time

    - `organization_id: optional string or null`

      Organization ID this activity is associated with

    - `organization_uuid: optional string or null`

      Organization UUID where the activity occurred. Null when the activity is not tied to an organization (for example, login and logout events or calls to the Compliance API).

    - `shared_at: optional string or null`

      For a skill turned on because it was shared: when it was shared with the member or with their group.

      format: date-time

    - `shared_by_user_id: optional string or null`

      For a skill turned on because it was shared: the member who shared it.

    - `shared_via: optional "direct" or "group" or "unspecified" or null`

      For a skill turned on because it was shared: "direct" if shared with the member themselves, "group" if shared with a group they belong to.

      - `"direct"`

      - `"group"`

      - `"unspecified"`

    - `skill_id: optional string or null`

      The skill that was turned on.

    - `skill_name: optional string or null`

      The name of the skill that was turned on.

    - `skill_version: optional string or null`

      The version of the skill that was turned on.

  - `ClaudeSkillDownloaded object`

    A member explicitly downloaded a skill's files to their device: the Download action in Claude, a single file saved from the skill viewer, or an install they asked one of their Claude apps for. Background syncs to the Claude apps, viewing a skill in the app and services reading a skill on the member's behalf are not recorded.

    - `type: optional "claude_skill_downloaded"`

      default: claude_skill_downloaded

    - `actor: APIActor or UserActor or UnauthenticatedUserActor or 9 more`

      - `APIActor object`

        - `type: optional "api_actor"`

          default: api_actor

        - `api_key_id: string`

        - `ip_address: string`

        - `user_agent: string`

      - `UserActor object`

        - `type: optional "user_actor"`

          default: user_actor

        - `email_address: string`

          format: email

        - `ip_address: string`

        - `user_agent: string`

        - `user_id: string`

      - `UnauthenticatedUserActor object`

        - `type: optional "unauthenticated_user_actor"`

          default: unauthenticated_user_actor

        - `ip_address: string`

        - `user_agent: string`

        - `unauthenticated_email_address: optional string or null`

          format: email

      - `AnthropicActor object`

        - `type: optional "anthropic_actor"`

          default: anthropic_actor

        - `email_address: optional string or null`

          format: email

      - `SystemActor object`

        Automated background processing performed by Anthropic systems, acting
        without a user or customer credential.

        - `type: optional "system_actor"`

          default: system_actor

        - `service: optional string or null`

          Name of the automated process that performed the action, when known.

      - `AgentActor object`

        An agent acting under its own identity rather than a user's.

        - `type: optional "agent_actor"`

          default: agent_actor

        - `agent_id: string`

          The agent's ID, such as "cagt_01HX...".

      - `AdminAPIKeyActor object`

        - `type: optional "admin_api_key_actor"`

          default: admin_api_key_actor

        - `admin_api_key_id: string`

        - `ip_address: string`

        - `user_agent: string`

      - `ServiceAccountActor object`

        - `type: optional "service_account_actor"`

          default: service_account_actor

        - `ip_address: string`

        - `service_account_id: string`

        - `user_agent: string`

      - `ScimDirectorySyncActor object`

        - `type: optional "scim_directory_sync_actor"`

          default: scim_directory_sync_actor

        - `directory_id: string`

        - `workos_event_id: string`

        - `idp_connection_type: optional string or null`

      - `FederatedIdentityActor object`

        A federated external workload authenticated via a verified OIDC token.

        Carries the verified issuer, subject, and audience claims from the
        presented JWT.

        - `type: optional "federated_identity_actor"`

          default: federated_identity_actor

        - `issuer: string`

        - `subject: string`

        - `audience: optional array of string`

        - `ip_address: optional string or null`

        - `user_agent: optional string or null`

      - `FederatedActor object`

        An external identity asserted by a trusted provider — a cloud-provider
        gateway or a customer-registered federation issuer — acting without an
        Anthropic-provisioned account or service account.

        - `type: optional "federated_actor"`

          default: federated_actor

        - `provider: Aws or Azure or Gcp or Oidc`

          - `Aws object`

            Asserting party: the AWS account the organization is bound to.

            - `type: optional "aws"`

              default: aws

            - `account_id: string`

            - `signed_principal: string`

              The AWS-signed ARN of the IAM principal that requested the token.

          - `Azure object`

            Asserting party: the Azure subscription the organization is bound to.

            - `type: optional "azure"`

              default: azure

            - `subscription_id: string`

          - `Gcp object`

            Asserting party: the GCP project the organization is bound to.

            - `type: optional "gcp"`

              default: gcp

            - `project_number: string`

          - `Oidc object`

            Asserting party: a customer-registered OIDC federation issuer.

            - `type: optional "oidc"`

              default: oidc

            - `issuer: optional string or null`

              The federation issuer's URL. Null when the presented credential failed verification.

        - `ip_address: optional string or null`

        - `subject: optional string or null`

          The provider's verified identifier for the caller; its form depends on the provider.

        - `user_agent: optional string or null`

      - `AttestedDeviceActor object`

        An attested mobile device authenticated via Apple App Attest.

        - `type: optional "attested_device_actor"`

          default: attested_device_actor

        - `external_client_id: string`

        - `kid_hash: string`

        - `ip_address: optional string or null`

        - `user_agent: optional string or null`

    - `download_kind: "bundle" or "file" or "instructions" or "unspecified"`

      Whether the whole bundle, one file, or only the instructions were downloaded.

      - `"bundle"`

      - `"file"`

      - `"instructions"`

      - `"unspecified"`

    - `skill_id: string`

      The skill that was downloaded.

    - `id: optional string`

      Unique identifier for the activity e.g. 'activity_abcd1234'

    - `created_at: optional string`

      When this activity occurred.

      format: date-time

    - `marketplace_id: optional string or null`

      The marketplace of the plugin that carries the skill, if any.

    - `organization_id: optional string or null`

      Organization ID this activity is associated with

    - `organization_uuid: optional string or null`

      Organization UUID where the activity occurred. Null when the activity is not tied to an organization (for example, login and logout events or calls to the Compliance API).

    - `owner_user_id: optional string or null`

      The member who owns the skill; unset for an organization-owned skill.

    - `plugin_id: optional string or null`

      The plugin that carries the skill, if any.

    - `scope: optional "organization" or "personal" or "unspecified" or null`

      Whether the skill is a member's own or the organization's.

      - `"organization"`

      - `"personal"`

      - `"unspecified"`

    - `skill_name: optional string or null`

      The name of the skill that was downloaded.

    - `skill_version: optional string or null`

      The version that was downloaded; unset for an unversioned skill.

  - `ClaudeSkillSecurityScanOverrideUpdated object`

    An administrator allowed a skill version despite its security scan's verdict, or that allowance was revoked.

    For a skill that works as a plugin,
    claude_plugin_security_scan_override_updated is recorded instead.

    - `type: optional "claude_skill_security_scan_override_updated"`

      default: claude_skill_security_scan_override_updated

    - `action: "allowed" or "revoked" or "unspecified"`

      Whether the allowance was recorded or revoked.

      - `"allowed"`

      - `"revoked"`

      - `"unspecified"`

    - `actor: APIActor or UserActor or UnauthenticatedUserActor or 9 more`

      - `APIActor object`

        - `type: optional "api_actor"`

          default: api_actor

        - `api_key_id: string`

        - `ip_address: string`

        - `user_agent: string`

      - `UserActor object`

        - `type: optional "user_actor"`

          default: user_actor

        - `email_address: string`

          format: email

        - `ip_address: string`

        - `user_agent: string`

        - `user_id: string`

      - `UnauthenticatedUserActor object`

        - `type: optional "unauthenticated_user_actor"`

          default: unauthenticated_user_actor

        - `ip_address: string`

        - `user_agent: string`

        - `unauthenticated_email_address: optional string or null`

          format: email

      - `AnthropicActor object`

        - `type: optional "anthropic_actor"`

          default: anthropic_actor

        - `email_address: optional string or null`

          format: email

      - `SystemActor object`

        Automated background processing performed by Anthropic systems, acting
        without a user or customer credential.

        - `type: optional "system_actor"`

          default: system_actor

        - `service: optional string or null`

          Name of the automated process that performed the action, when known.

      - `AgentActor object`

        An agent acting under its own identity rather than a user's.

        - `type: optional "agent_actor"`

          default: agent_actor

        - `agent_id: string`

          The agent's ID, such as "cagt_01HX...".

      - `AdminAPIKeyActor object`

        - `type: optional "admin_api_key_actor"`

          default: admin_api_key_actor

        - `admin_api_key_id: string`

        - `ip_address: string`

        - `user_agent: string`

      - `ServiceAccountActor object`

        - `type: optional "service_account_actor"`

          default: service_account_actor

        - `ip_address: string`

        - `service_account_id: string`

        - `user_agent: string`

      - `ScimDirectorySyncActor object`

        - `type: optional "scim_directory_sync_actor"`

          default: scim_directory_sync_actor

        - `directory_id: string`

        - `workos_event_id: string`

        - `idp_connection_type: optional string or null`

      - `FederatedIdentityActor object`

        A federated external workload authenticated via a verified OIDC token.

        Carries the verified issuer, subject, and audience claims from the
        presented JWT.

        - `type: optional "federated_identity_actor"`

          default: federated_identity_actor

        - `issuer: string`

        - `subject: string`

        - `audience: optional array of string`

        - `ip_address: optional string or null`

        - `user_agent: optional string or null`

      - `FederatedActor object`

        An external identity asserted by a trusted provider — a cloud-provider
        gateway or a customer-registered federation issuer — acting without an
        Anthropic-provisioned account or service account.

        - `type: optional "federated_actor"`

          default: federated_actor

        - `provider: Aws or Azure or Gcp or Oidc`

          - `Aws object`

            Asserting party: the AWS account the organization is bound to.

            - `type: optional "aws"`

              default: aws

            - `account_id: string`

            - `signed_principal: string`

              The AWS-signed ARN of the IAM principal that requested the token.

          - `Azure object`

            Asserting party: the Azure subscription the organization is bound to.

            - `type: optional "azure"`

              default: azure

            - `subscription_id: string`

          - `Gcp object`

            Asserting party: the GCP project the organization is bound to.

            - `type: optional "gcp"`

              default: gcp

            - `project_number: string`

          - `Oidc object`

            Asserting party: a customer-registered OIDC federation issuer.

            - `type: optional "oidc"`

              default: oidc

            - `issuer: optional string or null`

              The federation issuer's URL. Null when the presented credential failed verification.

        - `ip_address: optional string or null`

        - `subject: optional string or null`

          The provider's verified identifier for the caller; its form depends on the provider.

        - `user_agent: optional string or null`

      - `AttestedDeviceActor object`

        An attested mobile device authenticated via Apple App Attest.

        - `type: optional "attested_device_actor"`

          default: attested_device_actor

        - `external_client_id: string`

        - `kid_hash: string`

        - `ip_address: optional string or null`

        - `user_agent: optional string or null`

    - `revocation_reason: "admin" or "superseded" or "unspecified"`

      Why the allowance was revoked: admin when an administrator revoked it; superseded when the system revoked it because a newer completed scan replaced the allowed one or the allowed scan was no longer on record; unspecified when the allowance was recorded. The system records a superseded revocation only when an administrator next allows or revokes on the version, so the event can come long after the allowance stopped applying, or not at all.

      - `"admin"`

      - `"superseded"`

      - `"unspecified"`

    - `scan_id: string`

      Identifier of the security scan whose verdict the decision applies to.

    - `skill_version: string`

      Version of the skill the decision applies to, as the security scan reported it.

    - `id: optional string`

      Unique identifier for the activity e.g. 'activity_abcd1234'

    - `allowed_at: optional string or null`

      When the allowance was recorded (on a revocation, when the revoked allowance had been recorded).

      format: date-time

    - `allowed_by_user_id: optional string or null`

      On a revocation, the administrator who had recorded the allowance; null on an allow, where the event's actor is the administrator who allowed it.

    - `created_at: optional string`

      When this activity occurred.

      format: date-time

    - `organization_id: optional string or null`

      Organization ID this activity is associated with

    - `organization_uuid: optional string or null`

      Organization UUID where the activity occurred. Null when the activity is not tied to an organization (for example, login and logout events or calls to the Compliance API).

    - `scan: optional object or null`

      A snapshot of the security scan in effect for the version at that moment; null when the version had no scan or the scan's result could not be read.

      - `assessment: "fail" or "pass" or "unknown" or 2 more`

        The Anthropic security scan's own verdict.

        - `"fail"`

        - `"pass"`

        - `"unknown"`

        - `"unspecified"`

        - `"warn"`

      - `combined_assessment: "fail" or "pass" or "unknown" or 2 more`

        The scan's overall verdict; never less strict than assessment. From least to most strict: pass, warn, unknown, fail.

        - `"fail"`

        - `"pass"`

        - `"unknown"`

        - `"unspecified"`

        - `"warn"`

      - `scan_id: string`

        Identifier of the scan described here. It differs from the event's scan_id when a newer completed scan had replaced the allowed one, or the allowed scan was no longer on record.

      - `content_hash: optional string or null`

        A fingerprint of the scanned files: scans with the same value scanned the same content. Null when the scan had not completed, or was recorded before fingerprints were kept.

      - `reason: optional string or null`

        The main reason code behind the scan's own warn or fail verdict, for example "covert-record-tampering".

      - `secondary_reasons: optional array of string`

        Further reason codes the scan reported.

    - `skill_id: optional string or null`

      Identifier of the skill; null when it could not be looked up.

    - `skill_name: optional string or null`

      Name of the skill (its SKILL.md name, as on the other skill activities).

  - `ClaudeSkillServedVersionUpdated object`

    A skill's served version, the version that members get, was updated: an administrator or the owner chose a version, a saved version became the served version, or an accepted library submission was published into the skill. A new version that is served as soon as it is saved may appear only as claude_skill_version_created.

    For a skill that works as a plugin, claude_plugin_served_version_updated is
    recorded instead.

    - `type: optional "claude_skill_served_version_updated"`

      default: claude_skill_served_version_updated

    - `actor: APIActor or UserActor or UnauthenticatedUserActor or 9 more`

      - `APIActor object`

        - `type: optional "api_actor"`

          default: api_actor

        - `api_key_id: string`

        - `ip_address: string`

        - `user_agent: string`

      - `UserActor object`

        - `type: optional "user_actor"`

          default: user_actor

        - `email_address: string`

          format: email

        - `ip_address: string`

        - `user_agent: string`

        - `user_id: string`

      - `UnauthenticatedUserActor object`

        - `type: optional "unauthenticated_user_actor"`

          default: unauthenticated_user_actor

        - `ip_address: string`

        - `user_agent: string`

        - `unauthenticated_email_address: optional string or null`

          format: email

      - `AnthropicActor object`

        - `type: optional "anthropic_actor"`

          default: anthropic_actor

        - `email_address: optional string or null`

          format: email

      - `SystemActor object`

        Automated background processing performed by Anthropic systems, acting
        without a user or customer credential.

        - `type: optional "system_actor"`

          default: system_actor

        - `service: optional string or null`

          Name of the automated process that performed the action, when known.

      - `AgentActor object`

        An agent acting under its own identity rather than a user's.

        - `type: optional "agent_actor"`

          default: agent_actor

        - `agent_id: string`

          The agent's ID, such as "cagt_01HX...".

      - `AdminAPIKeyActor object`

        - `type: optional "admin_api_key_actor"`

          default: admin_api_key_actor

        - `admin_api_key_id: string`

        - `ip_address: string`

        - `user_agent: string`

      - `ServiceAccountActor object`

        - `type: optional "service_account_actor"`

          default: service_account_actor

        - `ip_address: string`

        - `service_account_id: string`

        - `user_agent: string`

      - `ScimDirectorySyncActor object`

        - `type: optional "scim_directory_sync_actor"`

          default: scim_directory_sync_actor

        - `directory_id: string`

        - `workos_event_id: string`

        - `idp_connection_type: optional string or null`

      - `FederatedIdentityActor object`

        A federated external workload authenticated via a verified OIDC token.

        Carries the verified issuer, subject, and audience claims from the
        presented JWT.

        - `type: optional "federated_identity_actor"`

          default: federated_identity_actor

        - `issuer: string`

        - `subject: string`

        - `audience: optional array of string`

        - `ip_address: optional string or null`

        - `user_agent: optional string or null`

      - `FederatedActor object`

        An external identity asserted by a trusted provider — a cloud-provider
        gateway or a customer-registered federation issuer — acting without an
        Anthropic-provisioned account or service account.

        - `type: optional "federated_actor"`

          default: federated_actor

        - `provider: Aws or Azure or Gcp or Oidc`

          - `Aws object`

            Asserting party: the AWS account the organization is bound to.

            - `type: optional "aws"`

              default: aws

            - `account_id: string`

            - `signed_principal: string`

              The AWS-signed ARN of the IAM principal that requested the token.

          - `Azure object`

            Asserting party: the Azure subscription the organization is bound to.

            - `type: optional "azure"`

              default: azure

            - `subscription_id: string`

          - `Gcp object`

            Asserting party: the GCP project the organization is bound to.

            - `type: optional "gcp"`

              default: gcp

            - `project_number: string`

          - `Oidc object`

            Asserting party: a customer-registered OIDC federation issuer.

            - `type: optional "oidc"`

              default: oidc

            - `issuer: optional string or null`

              The federation issuer's URL. Null when the presented credential failed verification.

        - `ip_address: optional string or null`

        - `subject: optional string or null`

          The provider's verified identifier for the caller; its form depends on the provider.

        - `user_agent: optional string or null`

      - `AttestedDeviceActor object`

        An attested mobile device authenticated via Apple App Attest.

        - `type: optional "attested_device_actor"`

          default: attested_device_actor

        - `external_client_id: string`

        - `kid_hash: string`

        - `ip_address: optional string or null`

        - `user_agent: optional string or null`

    - `scope: "organization" or "personal" or "unspecified"`

      Whether the skill is the member's own or the organization's.

      - `"organization"`

      - `"personal"`

      - `"unspecified"`

    - `to_skill_version: string`

      The number of the served version after the update.

    - `trigger: "library_publish" or "manual" or "save" or "unspecified"`

      What caused the update.

      - `"library_publish"`

      - `"manual"`

      - `"save"`

      - `"unspecified"`

    - `id: optional string`

      Unique identifier for the activity e.g. 'activity_abcd1234'

    - `created_at: optional string`

      When this activity occurred.

      format: date-time

    - `from_skill_version: optional string or null`

      The number of the served version before the update; the same as to_skill_version when that version was already being served. Unset when the skill had no served version or the number could not be read.

    - `organization_id: optional string or null`

      Organization ID this activity is associated with

    - `organization_uuid: optional string or null`

      Organization UUID where the activity occurred. Null when the activity is not tied to an organization (for example, login and logout events or calls to the Compliance API).

    - `owner_user_id: optional string or null`

      The member who owns the skill; unset for an organization-owned skill.

    - `skill_id: optional string or null`

      The skill whose served version was updated.

    - `skill_name: optional string or null`

      The name of the skill whose served version was updated.

  - `ClaudeSkillVersionCreated object`

    A new version of a skill was created.

    For a skill that works as a plugin, claude_plugin_version_created is
    recorded instead.

    - `type: optional "claude_skill_version_created"`

      default: claude_skill_version_created

    - `actor: APIActor or UserActor or UnauthenticatedUserActor or 9 more`

      - `APIActor object`

        - `type: optional "api_actor"`

          default: api_actor

        - `api_key_id: string`

        - `ip_address: string`

        - `user_agent: string`

      - `UserActor object`

        - `type: optional "user_actor"`

          default: user_actor

        - `email_address: string`

          format: email

        - `ip_address: string`

        - `user_agent: string`

        - `user_id: string`

      - `UnauthenticatedUserActor object`

        - `type: optional "unauthenticated_user_actor"`

          default: unauthenticated_user_actor

        - `ip_address: string`

        - `user_agent: string`

        - `unauthenticated_email_address: optional string or null`

          format: email

      - `AnthropicActor object`

        - `type: optional "anthropic_actor"`

          default: anthropic_actor

        - `email_address: optional string or null`

          format: email

      - `SystemActor object`

        Automated background processing performed by Anthropic systems, acting
        without a user or customer credential.

        - `type: optional "system_actor"`

          default: system_actor

        - `service: optional string or null`

          Name of the automated process that performed the action, when known.

      - `AgentActor object`

        An agent acting under its own identity rather than a user's.

        - `type: optional "agent_actor"`

          default: agent_actor

        - `agent_id: string`

          The agent's ID, such as "cagt_01HX...".

      - `AdminAPIKeyActor object`

        - `type: optional "admin_api_key_actor"`

          default: admin_api_key_actor

        - `admin_api_key_id: string`

        - `ip_address: string`

        - `user_agent: string`

      - `ServiceAccountActor object`

        - `type: optional "service_account_actor"`

          default: service_account_actor

        - `ip_address: string`

        - `service_account_id: string`

        - `user_agent: string`

      - `ScimDirectorySyncActor object`

        - `type: optional "scim_directory_sync_actor"`

          default: scim_directory_sync_actor

        - `directory_id: string`

        - `workos_event_id: string`

        - `idp_connection_type: optional string or null`

      - `FederatedIdentityActor object`

        A federated external workload authenticated via a verified OIDC token.

        Carries the verified issuer, subject, and audience claims from the
        presented JWT.

        - `type: optional "federated_identity_actor"`

          default: federated_identity_actor

        - `issuer: string`

        - `subject: string`

        - `audience: optional array of string`

        - `ip_address: optional string or null`

        - `user_agent: optional string or null`

      - `FederatedActor object`

        An external identity asserted by a trusted provider — a cloud-provider
        gateway or a customer-registered federation issuer — acting without an
        Anthropic-provisioned account or service account.

        - `type: optional "federated_actor"`

          default: federated_actor

        - `provider: Aws or Azure or Gcp or Oidc`

          - `Aws object`

            Asserting party: the AWS account the organization is bound to.

            - `type: optional "aws"`

              default: aws

            - `account_id: string`

            - `signed_principal: string`

              The AWS-signed ARN of the IAM principal that requested the token.

          - `Azure object`

            Asserting party: the Azure subscription the organization is bound to.

            - `type: optional "azure"`

              default: azure

            - `subscription_id: string`

          - `Gcp object`

            Asserting party: the GCP project the organization is bound to.

            - `type: optional "gcp"`

              default: gcp

            - `project_number: string`

          - `Oidc object`

            Asserting party: a customer-registered OIDC federation issuer.

            - `type: optional "oidc"`

              default: oidc

            - `issuer: optional string or null`

              The federation issuer's URL. Null when the presented credential failed verification.

        - `ip_address: optional string or null`

        - `subject: optional string or null`

          The provider's verified identifier for the caller; its form depends on the provider.

        - `user_agent: optional string or null`

      - `AttestedDeviceActor object`

        An attested mobile device authenticated via Apple App Attest.

        - `type: optional "attested_device_actor"`

          default: attested_device_actor

        - `external_client_id: string`

        - `kid_hash: string`

        - `ip_address: optional string or null`

        - `user_agent: optional string or null`

    - `scope: "organization" or "personal" or "unspecified"`

      Whether the skill is the member's own or the organization's.

      - `"organization"`

      - `"personal"`

      - `"unspecified"`

    - `skill_version: string`

      The number of the new version.

    - `id: optional string`

      Unique identifier for the activity e.g. 'activity_abcd1234'

    - `created_at: optional string`

      When this activity occurred.

      format: date-time

    - `organization_id: optional string or null`

      Organization ID this activity is associated with

    - `organization_uuid: optional string or null`

      Organization UUID where the activity occurred. Null when the activity is not tied to an organization (for example, login and logout events or calls to the Compliance API).

    - `owner_user_id: optional string or null`

      The member who owns the skill; unset for an organization-owned skill.

    - `skill_id: optional string or null`

      The skill that gained a version.

    - `skill_name: optional string or null`

      The name of the skill that gained a version.

  - `ClaudeSurveyClosed object`

    An organization admin closed an in-app survey before its end date, ending the collection of responses; a survey that reaches its end date records no event.

    - `type: optional "claude_survey_closed"`

      default: claude_survey_closed

    - `actor: APIActor or UserActor or UnauthenticatedUserActor or 9 more`

      - `APIActor object`

        - `type: optional "api_actor"`

          default: api_actor

        - `api_key_id: string`

        - `ip_address: string`

        - `user_agent: string`

      - `UserActor object`

        - `type: optional "user_actor"`

          default: user_actor

        - `email_address: string`

          format: email

        - `ip_address: string`

        - `user_agent: string`

        - `user_id: string`

      - `UnauthenticatedUserActor object`

        - `type: optional "unauthenticated_user_actor"`

          default: unauthenticated_user_actor

        - `ip_address: string`

        - `user_agent: string`

        - `unauthenticated_email_address: optional string or null`

          format: email

      - `AnthropicActor object`

        - `type: optional "anthropic_actor"`

          default: anthropic_actor

        - `email_address: optional string or null`

          format: email

      - `SystemActor object`

        Automated background processing performed by Anthropic systems, acting
        without a user or customer credential.

        - `type: optional "system_actor"`

          default: system_actor

        - `service: optional string or null`

          Name of the automated process that performed the action, when known.

      - `AgentActor object`

        An agent acting under its own identity rather than a user's.

        - `type: optional "agent_actor"`

          default: agent_actor

        - `agent_id: string`

          The agent's ID, such as "cagt_01HX...".

      - `AdminAPIKeyActor object`

        - `type: optional "admin_api_key_actor"`

          default: admin_api_key_actor

        - `admin_api_key_id: string`

        - `ip_address: string`

        - `user_agent: string`

      - `ServiceAccountActor object`

        - `type: optional "service_account_actor"`

          default: service_account_actor

        - `ip_address: string`

        - `service_account_id: string`

        - `user_agent: string`

      - `ScimDirectorySyncActor object`

        - `type: optional "scim_directory_sync_actor"`

          default: scim_directory_sync_actor

        - `directory_id: string`

        - `workos_event_id: string`

        - `idp_connection_type: optional string or null`

      - `FederatedIdentityActor object`

        A federated external workload authenticated via a verified OIDC token.

        Carries the verified issuer, subject, and audience claims from the
        presented JWT.

        - `type: optional "federated_identity_actor"`

          default: federated_identity_actor

        - `issuer: string`

        - `subject: string`

        - `audience: optional array of string`

        - `ip_address: optional string or null`

        - `user_agent: optional string or null`

      - `FederatedActor object`

        An external identity asserted by a trusted provider — a cloud-provider
        gateway or a customer-registered federation issuer — acting without an
        Anthropic-provisioned account or service account.

        - `type: optional "federated_actor"`

          default: federated_actor

        - `provider: Aws or Azure or Gcp or Oidc`

          - `Aws object`

            Asserting party: the AWS account the organization is bound to.

            - `type: optional "aws"`

              default: aws

            - `account_id: string`

            - `signed_principal: string`

              The AWS-signed ARN of the IAM principal that requested the token.

          - `Azure object`

            Asserting party: the Azure subscription the organization is bound to.

            - `type: optional "azure"`

              default: azure

            - `subscription_id: string`

          - `Gcp object`

            Asserting party: the GCP project the organization is bound to.

            - `type: optional "gcp"`

              default: gcp

            - `project_number: string`

          - `Oidc object`

            Asserting party: a customer-registered OIDC federation issuer.

            - `type: optional "oidc"`

              default: oidc

            - `issuer: optional string or null`

              The federation issuer's URL. Null when the presented credential failed verification.

        - `ip_address: optional string or null`

        - `subject: optional string or null`

          The provider's verified identifier for the caller; its form depends on the provider.

        - `user_agent: optional string or null`

      - `AttestedDeviceActor object`

        An attested mobile device authenticated via Apple App Attest.

        - `type: optional "attested_device_actor"`

          default: attested_device_actor

        - `external_client_id: string`

        - `kid_hash: string`

        - `ip_address: optional string or null`

        - `user_agent: optional string or null`

    - `survey_id: string`

      Tagged ID of the closed survey, e.g. "srvy_01HX...".

    - `id: optional string`

      Unique identifier for the activity e.g. 'activity_abcd1234'

    - `created_at: optional string`

      When this activity occurred.

      format: date-time

    - `organization_id: optional string or null`

      Organization ID this activity is associated with

    - `organization_uuid: optional string or null`

      Organization UUID where the activity occurred. Null when the activity is not tied to an organization (for example, login and logout events or calls to the Compliance API).

  - `ClaudeSurveyCreated object`

    An organization admin launched an in-app survey to its chosen audience, opening it immediately or at a scheduled start time.

    - `type: optional "claude_survey_created"`

      default: claude_survey_created

    - `actor: APIActor or UserActor or UnauthenticatedUserActor or 9 more`

      - `APIActor object`

        - `type: optional "api_actor"`

          default: api_actor

        - `api_key_id: string`

        - `ip_address: string`

        - `user_agent: string`

      - `UserActor object`

        - `type: optional "user_actor"`

          default: user_actor

        - `email_address: string`

          format: email

        - `ip_address: string`

        - `user_agent: string`

        - `user_id: string`

      - `UnauthenticatedUserActor object`

        - `type: optional "unauthenticated_user_actor"`

          default: unauthenticated_user_actor

        - `ip_address: string`

        - `user_agent: string`

        - `unauthenticated_email_address: optional string or null`

          format: email

      - `AnthropicActor object`

        - `type: optional "anthropic_actor"`

          default: anthropic_actor

        - `email_address: optional string or null`

          format: email

      - `SystemActor object`

        Automated background processing performed by Anthropic systems, acting
        without a user or customer credential.

        - `type: optional "system_actor"`

          default: system_actor

        - `service: optional string or null`

          Name of the automated process that performed the action, when known.

      - `AgentActor object`

        An agent acting under its own identity rather than a user's.

        - `type: optional "agent_actor"`

          default: agent_actor

        - `agent_id: string`

          The agent's ID, such as "cagt_01HX...".

      - `AdminAPIKeyActor object`

        - `type: optional "admin_api_key_actor"`

          default: admin_api_key_actor

        - `admin_api_key_id: string`

        - `ip_address: string`

        - `user_agent: string`

      - `ServiceAccountActor object`

        - `type: optional "service_account_actor"`

          default: service_account_actor

        - `ip_address: string`

        - `service_account_id: string`

        - `user_agent: string`

      - `ScimDirectorySyncActor object`

        - `type: optional "scim_directory_sync_actor"`

          default: scim_directory_sync_actor

        - `directory_id: string`

        - `workos_event_id: string`

        - `idp_connection_type: optional string or null`

      - `FederatedIdentityActor object`

        A federated external workload authenticated via a verified OIDC token.

        Carries the verified issuer, subject, and audience claims from the
        presented JWT.

        - `type: optional "federated_identity_actor"`

          default: federated_identity_actor

        - `issuer: string`

        - `subject: string`

        - `audience: optional array of string`

        - `ip_address: optional string or null`

        - `user_agent: optional string or null`

      - `FederatedActor object`

        An external identity asserted by a trusted provider — a cloud-provider
        gateway or a customer-registered federation issuer — acting without an
        Anthropic-provisioned account or service account.

        - `type: optional "federated_actor"`

          default: federated_actor

        - `provider: Aws or Azure or Gcp or Oidc`

          - `Aws object`

            Asserting party: the AWS account the organization is bound to.

            - `type: optional "aws"`

              default: aws

            - `account_id: string`

            - `signed_principal: string`

              The AWS-signed ARN of the IAM principal that requested the token.

          - `Azure object`

            Asserting party: the Azure subscription the organization is bound to.

            - `type: optional "azure"`

              default: azure

            - `subscription_id: string`

          - `Gcp object`

            Asserting party: the GCP project the organization is bound to.

            - `type: optional "gcp"`

              default: gcp

            - `project_number: string`

          - `Oidc object`

            Asserting party: a customer-registered OIDC federation issuer.

            - `type: optional "oidc"`

              default: oidc

            - `issuer: optional string or null`

              The federation issuer's URL. Null when the presented credential failed verification.

        - `ip_address: optional string or null`

        - `subject: optional string or null`

          The provider's verified identifier for the caller; its form depends on the provider.

        - `user_agent: optional string or null`

      - `AttestedDeviceActor object`

        An attested mobile device authenticated via Apple App Attest.

        - `type: optional "attested_device_actor"`

          default: attested_device_actor

        - `external_client_id: string`

        - `kid_hash: string`

        - `ip_address: optional string or null`

        - `user_agent: optional string or null`

    - `all_members: boolean`

      Whether the survey was opened to every member of the organization. When false, it was opened to members who, at launch, were in any of the selected groups, departments, or cost centers.

    - `survey_id: string`

      Tagged ID of the created survey, e.g. "srvy_01HX...".

    - `id: optional string`

      Unique identifier for the activity e.g. 'activity_abcd1234'

    - `audience_cost_centers: optional array of string`

      Cost center values the admin selected, exactly as the organization's identity provider sends them through SCIM. Empty when the survey did not target by cost center.

    - `audience_departments: optional array of string`

      Department values the admin selected, exactly as the organization's identity provider sends them through SCIM. Empty when the survey did not target by department.

    - `audience_group_ids: optional array of string`

      Tagged IDs of the groups the survey was opened to, e.g. "rbac_group_01HX...".

    - `created_at: optional string`

      When this activity occurred.

      format: date-time

    - `organization_id: optional string or null`

      Organization ID this activity is associated with

    - `organization_uuid: optional string or null`

      Organization UUID where the activity occurred. Null when the activity is not tied to an organization (for example, login and logout events or calls to the Compliance API).

    - `survey_name: string`

      **Deprecated**

      Always empty: the survey's name is no longer recorded. Use `survey_id` to identify the survey.

  - `ClaudeSurveyDeleted object`

    An organization admin permanently deleted a closed in-app survey together with every response collected for it.

    - `type: optional "claude_survey_deleted"`

      default: claude_survey_deleted

    - `actor: APIActor or UserActor or UnauthenticatedUserActor or 9 more`

      - `APIActor object`

        - `type: optional "api_actor"`

          default: api_actor

        - `api_key_id: string`

        - `ip_address: string`

        - `user_agent: string`

      - `UserActor object`

        - `type: optional "user_actor"`

          default: user_actor

        - `email_address: string`

          format: email

        - `ip_address: string`

        - `user_agent: string`

        - `user_id: string`

      - `UnauthenticatedUserActor object`

        - `type: optional "unauthenticated_user_actor"`

          default: unauthenticated_user_actor

        - `ip_address: string`

        - `user_agent: string`

        - `unauthenticated_email_address: optional string or null`

          format: email

      - `AnthropicActor object`

        - `type: optional "anthropic_actor"`

          default: anthropic_actor

        - `email_address: optional string or null`

          format: email

      - `SystemActor object`

        Automated background processing performed by Anthropic systems, acting
        without a user or customer credential.

        - `type: optional "system_actor"`

          default: system_actor

        - `service: optional string or null`

          Name of the automated process that performed the action, when known.

      - `AgentActor object`

        An agent acting under its own identity rather than a user's.

        - `type: optional "agent_actor"`

          default: agent_actor

        - `agent_id: string`

          The agent's ID, such as "cagt_01HX...".

      - `AdminAPIKeyActor object`

        - `type: optional "admin_api_key_actor"`

          default: admin_api_key_actor

        - `admin_api_key_id: string`

        - `ip_address: string`

        - `user_agent: string`

      - `ServiceAccountActor object`

        - `type: optional "service_account_actor"`

          default: service_account_actor

        - `ip_address: string`

        - `service_account_id: string`

        - `user_agent: string`

      - `ScimDirectorySyncActor object`

        - `type: optional "scim_directory_sync_actor"`

          default: scim_directory_sync_actor

        - `directory_id: string`

        - `workos_event_id: string`

        - `idp_connection_type: optional string or null`

      - `FederatedIdentityActor object`

        A federated external workload authenticated via a verified OIDC token.

        Carries the verified issuer, subject, and audience claims from the
        presented JWT.

        - `type: optional "federated_identity_actor"`

          default: federated_identity_actor

        - `issuer: string`

        - `subject: string`

        - `audience: optional array of string`

        - `ip_address: optional string or null`

        - `user_agent: optional string or null`

      - `FederatedActor object`

        An external identity asserted by a trusted provider — a cloud-provider
        gateway or a customer-registered federation issuer — acting without an
        Anthropic-provisioned account or service account.

        - `type: optional "federated_actor"`

          default: federated_actor

        - `provider: Aws or Azure or Gcp or Oidc`

          - `Aws object`

            Asserting party: the AWS account the organization is bound to.

            - `type: optional "aws"`

              default: aws

            - `account_id: string`

            - `signed_principal: string`

              The AWS-signed ARN of the IAM principal that requested the token.

          - `Azure object`

            Asserting party: the Azure subscription the organization is bound to.

            - `type: optional "azure"`

              default: azure

            - `subscription_id: string`

          - `Gcp object`

            Asserting party: the GCP project the organization is bound to.

            - `type: optional "gcp"`

              default: gcp

            - `project_number: string`

          - `Oidc object`

            Asserting party: a customer-registered OIDC federation issuer.

            - `type: optional "oidc"`

              default: oidc

            - `issuer: optional string or null`

              The federation issuer's URL. Null when the presented credential failed verification.

        - `ip_address: optional string or null`

        - `subject: optional string or null`

          The provider's verified identifier for the caller; its form depends on the provider.

        - `user_agent: optional string or null`

      - `AttestedDeviceActor object`

        An attested mobile device authenticated via Apple App Attest.

        - `type: optional "attested_device_actor"`

          default: attested_device_actor

        - `external_client_id: string`

        - `kid_hash: string`

        - `ip_address: optional string or null`

        - `user_agent: optional string or null`

    - `response_count: number`

      The number of submitted responses that were deleted with the survey.

    - `survey_id: string`

      Tagged ID of the deleted survey, e.g. "srvy_01HX...".

    - `id: optional string`

      Unique identifier for the activity e.g. 'activity_abcd1234'

    - `created_at: optional string`

      When this activity occurred.

      format: date-time

    - `organization_id: optional string or null`

      Organization ID this activity is associated with

    - `organization_uuid: optional string or null`

      Organization UUID where the activity occurred. Null when the activity is not tied to an organization (for example, login and logout events or calls to the Compliance API).

  - `ClaudeSurveyResponseSubmitted object`

    A member submitted their response to an in-app survey run by their organization; the record omits the response content, and a retried submission can produce more than one record for the same response.

    - `type: optional "claude_survey_response_submitted"`

      default: claude_survey_response_submitted

    - `actor: APIActor or UserActor or UnauthenticatedUserActor or 9 more`

      - `APIActor object`

        - `type: optional "api_actor"`

          default: api_actor

        - `api_key_id: string`

        - `ip_address: string`

        - `user_agent: string`

      - `UserActor object`

        - `type: optional "user_actor"`

          default: user_actor

        - `email_address: string`

          format: email

        - `ip_address: string`

        - `user_agent: string`

        - `user_id: string`

      - `UnauthenticatedUserActor object`

        - `type: optional "unauthenticated_user_actor"`

          default: unauthenticated_user_actor

        - `ip_address: string`

        - `user_agent: string`

        - `unauthenticated_email_address: optional string or null`

          format: email

      - `AnthropicActor object`

        - `type: optional "anthropic_actor"`

          default: anthropic_actor

        - `email_address: optional string or null`

          format: email

      - `SystemActor object`

        Automated background processing performed by Anthropic systems, acting
        without a user or customer credential.

        - `type: optional "system_actor"`

          default: system_actor

        - `service: optional string or null`

          Name of the automated process that performed the action, when known.

      - `AgentActor object`

        An agent acting under its own identity rather than a user's.

        - `type: optional "agent_actor"`

          default: agent_actor

        - `agent_id: string`

          The agent's ID, such as "cagt_01HX...".

      - `AdminAPIKeyActor object`

        - `type: optional "admin_api_key_actor"`

          default: admin_api_key_actor

        - `admin_api_key_id: string`

        - `ip_address: string`

        - `user_agent: string`

      - `ServiceAccountActor object`

        - `type: optional "service_account_actor"`

          default: service_account_actor

        - `ip_address: string`

        - `service_account_id: string`

        - `user_agent: string`

      - `ScimDirectorySyncActor object`

        - `type: optional "scim_directory_sync_actor"`

          default: scim_directory_sync_actor

        - `directory_id: string`

        - `workos_event_id: string`

        - `idp_connection_type: optional string or null`

      - `FederatedIdentityActor object`

        A federated external workload authenticated via a verified OIDC token.

        Carries the verified issuer, subject, and audience claims from the
        presented JWT.

        - `type: optional "federated_identity_actor"`

          default: federated_identity_actor

        - `issuer: string`

        - `subject: string`

        - `audience: optional array of string`

        - `ip_address: optional string or null`

        - `user_agent: optional string or null`

      - `FederatedActor object`

        An external identity asserted by a trusted provider — a cloud-provider
        gateway or a customer-registered federation issuer — acting without an
        Anthropic-provisioned account or service account.

        - `type: optional "federated_actor"`

          default: federated_actor

        - `provider: Aws or Azure or Gcp or Oidc`

          - `Aws object`

            Asserting party: the AWS account the organization is bound to.

            - `type: optional "aws"`

              default: aws

            - `account_id: string`

            - `signed_principal: string`

              The AWS-signed ARN of the IAM principal that requested the token.

          - `Azure object`

            Asserting party: the Azure subscription the organization is bound to.

            - `type: optional "azure"`

              default: azure

            - `subscription_id: string`

          - `Gcp object`

            Asserting party: the GCP project the organization is bound to.

            - `type: optional "gcp"`

              default: gcp

            - `project_number: string`

          - `Oidc object`

            Asserting party: a customer-registered OIDC federation issuer.

            - `type: optional "oidc"`

              default: oidc

            - `issuer: optional string or null`

              The federation issuer's URL. Null when the presented credential failed verification.

        - `ip_address: optional string or null`

        - `subject: optional string or null`

          The provider's verified identifier for the caller; its form depends on the provider.

        - `user_agent: optional string or null`

      - `AttestedDeviceActor object`

        An attested mobile device authenticated via Apple App Attest.

        - `type: optional "attested_device_actor"`

          default: attested_device_actor

        - `external_client_id: string`

        - `kid_hash: string`

        - `ip_address: optional string or null`

        - `user_agent: optional string or null`

    - `survey_id: string`

      Tagged ID of the survey that was answered, e.g. "srvy_01HX...".

    - `id: optional string`

      Unique identifier for the activity e.g. 'activity_abcd1234'

    - `created_at: optional string`

      When this activity occurred.

      format: date-time

    - `organization_id: optional string or null`

      Organization ID this activity is associated with

    - `organization_uuid: optional string or null`

      Organization UUID where the activity occurred. Null when the activity is not tied to an organization (for example, login and logout events or calls to the Compliance API).

  - `ClaudeSurveyResponsesExported object`

    An organization admin downloaded a survey's responses as a CSV file, one row per response with the member's email address (blank if it is no longer available, for example because they left the organization), the groups, department and cost center they were invited through, the product they answered in, the submission time, and their answers.

    - `type: optional "claude_survey_responses_exported"`

      default: claude_survey_responses_exported

    - `actor: APIActor or UserActor or UnauthenticatedUserActor or 9 more`

      - `APIActor object`

        - `type: optional "api_actor"`

          default: api_actor

        - `api_key_id: string`

        - `ip_address: string`

        - `user_agent: string`

      - `UserActor object`

        - `type: optional "user_actor"`

          default: user_actor

        - `email_address: string`

          format: email

        - `ip_address: string`

        - `user_agent: string`

        - `user_id: string`

      - `UnauthenticatedUserActor object`

        - `type: optional "unauthenticated_user_actor"`

          default: unauthenticated_user_actor

        - `ip_address: string`

        - `user_agent: string`

        - `unauthenticated_email_address: optional string or null`

          format: email

      - `AnthropicActor object`

        - `type: optional "anthropic_actor"`

          default: anthropic_actor

        - `email_address: optional string or null`

          format: email

      - `SystemActor object`

        Automated background processing performed by Anthropic systems, acting
        without a user or customer credential.

        - `type: optional "system_actor"`

          default: system_actor

        - `service: optional string or null`

          Name of the automated process that performed the action, when known.

      - `AgentActor object`

        An agent acting under its own identity rather than a user's.

        - `type: optional "agent_actor"`

          default: agent_actor

        - `agent_id: string`

          The agent's ID, such as "cagt_01HX...".

      - `AdminAPIKeyActor object`

        - `type: optional "admin_api_key_actor"`

          default: admin_api_key_actor

        - `admin_api_key_id: string`

        - `ip_address: string`

        - `user_agent: string`

      - `ServiceAccountActor object`

        - `type: optional "service_account_actor"`

          default: service_account_actor

        - `ip_address: string`

        - `service_account_id: string`

        - `user_agent: string`

      - `ScimDirectorySyncActor object`

        - `type: optional "scim_directory_sync_actor"`

          default: scim_directory_sync_actor

        - `directory_id: string`

        - `workos_event_id: string`

        - `idp_connection_type: optional string or null`

      - `FederatedIdentityActor object`

        A federated external workload authenticated via a verified OIDC token.

        Carries the verified issuer, subject, and audience claims from the
        presented JWT.

        - `type: optional "federated_identity_actor"`

          default: federated_identity_actor

        - `issuer: string`

        - `subject: string`

        - `audience: optional array of string`

        - `ip_address: optional string or null`

        - `user_agent: optional string or null`

      - `FederatedActor object`

        An external identity asserted by a trusted provider — a cloud-provider
        gateway or a customer-registered federation issuer — acting without an
        Anthropic-provisioned account or service account.

        - `type: optional "federated_actor"`

          default: federated_actor

        - `provider: Aws or Azure or Gcp or Oidc`

          - `Aws object`

            Asserting party: the AWS account the organization is bound to.

            - `type: optional "aws"`

              default: aws

            - `account_id: string`

            - `signed_principal: string`

              The AWS-signed ARN of the IAM principal that requested the token.

          - `Azure object`

            Asserting party: the Azure subscription the organization is bound to.

            - `type: optional "azure"`

              default: azure

            - `subscription_id: string`

          - `Gcp object`

            Asserting party: the GCP project the organization is bound to.

            - `type: optional "gcp"`

              default: gcp

            - `project_number: string`

          - `Oidc object`

            Asserting party: a customer-registered OIDC federation issuer.

            - `type: optional "oidc"`

              default: oidc

            - `issuer: optional string or null`

              The federation issuer's URL. Null when the presented credential failed verification.

        - `ip_address: optional string or null`

        - `subject: optional string or null`

          The provider's verified identifier for the caller; its form depends on the provider.

        - `user_agent: optional string or null`

      - `AttestedDeviceActor object`

        An attested mobile device authenticated via Apple App Attest.

        - `type: optional "attested_device_actor"`

          default: attested_device_actor

        - `external_client_id: string`

        - `kid_hash: string`

        - `ip_address: optional string or null`

        - `user_agent: optional string or null`

    - `response_count: number`

      The number of submitted responses included in the export.

    - `survey_id: string`

      Tagged ID of the exported survey, e.g. "srvy_01HX...".

    - `id: optional string`

      Unique identifier for the activity e.g. 'activity_abcd1234'

    - `created_at: optional string`

      When this activity occurred.

      format: date-time

    - `organization_id: optional string or null`

      Organization ID this activity is associated with

    - `organization_uuid: optional string or null`

      Organization UUID where the activity occurred. Null when the activity is not tied to an organization (for example, login and logout events or calls to the Compliance API).

  - `ClaudeUserSeatTierUpdated object`

    An organization member's seat tier was changed. A null `previous_seat_tier` means the member previously had no seat assigned; a null `current_seat_tier` means the seat was removed.

    - `type: optional "claude_user_seat_tier_updated"`

      default: claude_user_seat_tier_updated

    - `actor: APIActor or UserActor or UnauthenticatedUserActor or 9 more`

      - `APIActor object`

        - `type: optional "api_actor"`

          default: api_actor

        - `api_key_id: string`

        - `ip_address: string`

        - `user_agent: string`

      - `UserActor object`

        - `type: optional "user_actor"`

          default: user_actor

        - `email_address: string`

          format: email

        - `ip_address: string`

        - `user_agent: string`

        - `user_id: string`

      - `UnauthenticatedUserActor object`

        - `type: optional "unauthenticated_user_actor"`

          default: unauthenticated_user_actor

        - `ip_address: string`

        - `user_agent: string`

        - `unauthenticated_email_address: optional string or null`

          format: email

      - `AnthropicActor object`

        - `type: optional "anthropic_actor"`

          default: anthropic_actor

        - `email_address: optional string or null`

          format: email

      - `SystemActor object`

        Automated background processing performed by Anthropic systems, acting
        without a user or customer credential.

        - `type: optional "system_actor"`

          default: system_actor

        - `service: optional string or null`

          Name of the automated process that performed the action, when known.

      - `AgentActor object`

        An agent acting under its own identity rather than a user's.

        - `type: optional "agent_actor"`

          default: agent_actor

        - `agent_id: string`

          The agent's ID, such as "cagt_01HX...".

      - `AdminAPIKeyActor object`

        - `type: optional "admin_api_key_actor"`

          default: admin_api_key_actor

        - `admin_api_key_id: string`

        - `ip_address: string`

        - `user_agent: string`

      - `ServiceAccountActor object`

        - `type: optional "service_account_actor"`

          default: service_account_actor

        - `ip_address: string`

        - `service_account_id: string`

        - `user_agent: string`

      - `ScimDirectorySyncActor object`

        - `type: optional "scim_directory_sync_actor"`

          default: scim_directory_sync_actor

        - `directory_id: string`

        - `workos_event_id: string`

        - `idp_connection_type: optional string or null`

      - `FederatedIdentityActor object`

        A federated external workload authenticated via a verified OIDC token.

        Carries the verified issuer, subject, and audience claims from the
        presented JWT.

        - `type: optional "federated_identity_actor"`

          default: federated_identity_actor

        - `issuer: string`

        - `subject: string`

        - `audience: optional array of string`

        - `ip_address: optional string or null`

        - `user_agent: optional string or null`

      - `FederatedActor object`

        An external identity asserted by a trusted provider — a cloud-provider
        gateway or a customer-registered federation issuer — acting without an
        Anthropic-provisioned account or service account.

        - `type: optional "federated_actor"`

          default: federated_actor

        - `provider: Aws or Azure or Gcp or Oidc`

          - `Aws object`

            Asserting party: the AWS account the organization is bound to.

            - `type: optional "aws"`

              default: aws

            - `account_id: string`

            - `signed_principal: string`

              The AWS-signed ARN of the IAM principal that requested the token.

          - `Azure object`

            Asserting party: the Azure subscription the organization is bound to.

            - `type: optional "azure"`

              default: azure

            - `subscription_id: string`

          - `Gcp object`

            Asserting party: the GCP project the organization is bound to.

            - `type: optional "gcp"`

              default: gcp

            - `project_number: string`

          - `Oidc object`

            Asserting party: a customer-registered OIDC federation issuer.

            - `type: optional "oidc"`

              default: oidc

            - `issuer: optional string or null`

              The federation issuer's URL. Null when the presented credential failed verification.

        - `ip_address: optional string or null`

        - `subject: optional string or null`

          The provider's verified identifier for the caller; its form depends on the provider.

        - `user_agent: optional string or null`

      - `AttestedDeviceActor object`

        An attested mobile device authenticated via Apple App Attest.

        - `type: optional "attested_device_actor"`

          default: attested_device_actor

        - `external_client_id: string`

        - `kid_hash: string`

        - `ip_address: optional string or null`

        - `user_agent: optional string or null`

    - `user_email: string`

      Email address of the member at the time of the change.

    - `user_id: string`

      Tagged ID of the member whose seat tier changed.

    - `id: optional string`

      Unique identifier for the activity e.g. 'activity_abcd1234'

    - `created_at: optional string`

      When this activity occurred.

      format: date-time

    - `current_seat_tier: optional string or null`

      The member's seat tier after this change, or null if the seat was removed.

    - `organization_id: optional string or null`

      Organization ID this activity is associated with

    - `organization_uuid: optional string or null`

      Organization UUID where the activity occurred. Null when the activity is not tied to an organization (for example, login and logout events or calls to the Compliance API).

    - `previous_seat_tier: optional string or null`

      The member's seat tier before this change, or null if no seat was assigned.

  - `CliPluginExecPolicyUpdated object`

    Admin set or cleared the per-op permission ceiling for a plugin CLI.

    - `type: optional "cli_plugin_exec_policy_updated"`

      default: cli_plugin_exec_policy_updated

    - `actor: APIActor or UserActor or UnauthenticatedUserActor or 9 more`

      - `APIActor object`

        - `type: optional "api_actor"`

          default: api_actor

        - `api_key_id: string`

        - `ip_address: string`

        - `user_agent: string`

      - `UserActor object`

        - `type: optional "user_actor"`

          default: user_actor

        - `email_address: string`

          format: email

        - `ip_address: string`

        - `user_agent: string`

        - `user_id: string`

      - `UnauthenticatedUserActor object`

        - `type: optional "unauthenticated_user_actor"`

          default: unauthenticated_user_actor

        - `ip_address: string`

        - `user_agent: string`

        - `unauthenticated_email_address: optional string or null`

          format: email

      - `AnthropicActor object`

        - `type: optional "anthropic_actor"`

          default: anthropic_actor

        - `email_address: optional string or null`

          format: email

      - `SystemActor object`

        Automated background processing performed by Anthropic systems, acting
        without a user or customer credential.

        - `type: optional "system_actor"`

          default: system_actor

        - `service: optional string or null`

          Name of the automated process that performed the action, when known.

      - `AgentActor object`

        An agent acting under its own identity rather than a user's.

        - `type: optional "agent_actor"`

          default: agent_actor

        - `agent_id: string`

          The agent's ID, such as "cagt_01HX...".

      - `AdminAPIKeyActor object`

        - `type: optional "admin_api_key_actor"`

          default: admin_api_key_actor

        - `admin_api_key_id: string`

        - `ip_address: string`

        - `user_agent: string`

      - `ServiceAccountActor object`

        - `type: optional "service_account_actor"`

          default: service_account_actor

        - `ip_address: string`

        - `service_account_id: string`

        - `user_agent: string`

      - `ScimDirectorySyncActor object`

        - `type: optional "scim_directory_sync_actor"`

          default: scim_directory_sync_actor

        - `directory_id: string`

        - `workos_event_id: string`

        - `idp_connection_type: optional string or null`

      - `FederatedIdentityActor object`

        A federated external workload authenticated via a verified OIDC token.

        Carries the verified issuer, subject, and audience claims from the
        presented JWT.

        - `type: optional "federated_identity_actor"`

          default: federated_identity_actor

        - `issuer: string`

        - `subject: string`

        - `audience: optional array of string`

        - `ip_address: optional string or null`

        - `user_agent: optional string or null`

      - `FederatedActor object`

        An external identity asserted by a trusted provider — a cloud-provider
        gateway or a customer-registered federation issuer — acting without an
        Anthropic-provisioned account or service account.

        - `type: optional "federated_actor"`

          default: federated_actor

        - `provider: Aws or Azure or Gcp or Oidc`

          - `Aws object`

            Asserting party: the AWS account the organization is bound to.

            - `type: optional "aws"`

              default: aws

            - `account_id: string`

            - `signed_principal: string`

              The AWS-signed ARN of the IAM principal that requested the token.

          - `Azure object`

            Asserting party: the Azure subscription the organization is bound to.

            - `type: optional "azure"`

              default: azure

            - `subscription_id: string`

          - `Gcp object`

            Asserting party: the GCP project the organization is bound to.

            - `type: optional "gcp"`

              default: gcp

            - `project_number: string`

          - `Oidc object`

            Asserting party: a customer-registered OIDC federation issuer.

            - `type: optional "oidc"`

              default: oidc

            - `issuer: optional string or null`

              The federation issuer's URL. Null when the presented credential failed verification.

        - `ip_address: optional string or null`

        - `subject: optional string or null`

          The provider's verified identifier for the caller; its form depends on the provider.

        - `user_agent: optional string or null`

      - `AttestedDeviceActor object`

        An attested mobile device authenticated via Apple App Attest.

        - `type: optional "attested_device_actor"`

          default: attested_device_actor

        - `external_client_id: string`

        - `kid_hash: string`

        - `ip_address: optional string or null`

        - `user_agent: optional string or null`

    - `cli_name: string`

      CLI name as declared by the plugin manifest

    - `marketplace_id: string`

      Marketplace ID owning the plugin

    - `op_name: string`

      Op name (or '*' for the per-CLI default)

    - `plugin_id: string`

      Plugin ID resolved from the URL

    - `plugin_name: string`

      Plugin name within its marketplace

    - `id: optional string`

      Unique identifier for the activity e.g. 'activity_abcd1234'

    - `created_at: optional string`

      When this activity occurred.

      format: date-time

    - `max_permission: optional string or null`

      New max_permission value ('allow' | 'ask' | 'blocked'), or null when cleared

    - `organization_id: optional string or null`

      Organization ID this activity is associated with

    - `organization_uuid: optional string or null`

      Organization UUID where the activity occurred. Null when the activity is not tied to an organization (for example, login and logout events or calls to the Compliance API).

    - `previous_max_permission: optional string or null`

      Max permission the op had before this change ('allow' | 'ask' | 'blocked'), or null when no policy existed for the op

  - `ClaudeCommandCreated object`

    Command was created.

    - `type: optional "claude_command_created"`

      default: claude_command_created

    - `actor: APIActor or UserActor or UnauthenticatedUserActor or 9 more`

      - `APIActor object`

        - `type: optional "api_actor"`

          default: api_actor

        - `api_key_id: string`

        - `ip_address: string`

        - `user_agent: string`

      - `UserActor object`

        - `type: optional "user_actor"`

          default: user_actor

        - `email_address: string`

          format: email

        - `ip_address: string`

        - `user_agent: string`

        - `user_id: string`

      - `UnauthenticatedUserActor object`

        - `type: optional "unauthenticated_user_actor"`

          default: unauthenticated_user_actor

        - `ip_address: string`

        - `user_agent: string`

        - `unauthenticated_email_address: optional string or null`

          format: email

      - `AnthropicActor object`

        - `type: optional "anthropic_actor"`

          default: anthropic_actor

        - `email_address: optional string or null`

          format: email

      - `SystemActor object`

        Automated background processing performed by Anthropic systems, acting
        without a user or customer credential.

        - `type: optional "system_actor"`

          default: system_actor

        - `service: optional string or null`

          Name of the automated process that performed the action, when known.

      - `AgentActor object`

        An agent acting under its own identity rather than a user's.

        - `type: optional "agent_actor"`

          default: agent_actor

        - `agent_id: string`

          The agent's ID, such as "cagt_01HX...".

      - `AdminAPIKeyActor object`

        - `type: optional "admin_api_key_actor"`

          default: admin_api_key_actor

        - `admin_api_key_id: string`

        - `ip_address: string`

        - `user_agent: string`

      - `ServiceAccountActor object`

        - `type: optional "service_account_actor"`

          default: service_account_actor

        - `ip_address: string`

        - `service_account_id: string`

        - `user_agent: string`

      - `ScimDirectorySyncActor object`

        - `type: optional "scim_directory_sync_actor"`

          default: scim_directory_sync_actor

        - `directory_id: string`

        - `workos_event_id: string`

        - `idp_connection_type: optional string or null`

      - `FederatedIdentityActor object`

        A federated external workload authenticated via a verified OIDC token.

        Carries the verified issuer, subject, and audience claims from the
        presented JWT.

        - `type: optional "federated_identity_actor"`

          default: federated_identity_actor

        - `issuer: string`

        - `subject: string`

        - `audience: optional array of string`

        - `ip_address: optional string or null`

        - `user_agent: optional string or null`

      - `FederatedActor object`

        An external identity asserted by a trusted provider — a cloud-provider
        gateway or a customer-registered federation issuer — acting without an
        Anthropic-provisioned account or service account.

        - `type: optional "federated_actor"`

          default: federated_actor

        - `provider: Aws or Azure or Gcp or Oidc`

          - `Aws object`

            Asserting party: the AWS account the organization is bound to.

            - `type: optional "aws"`

              default: aws

            - `account_id: string`

            - `signed_principal: string`

              The AWS-signed ARN of the IAM principal that requested the token.

          - `Azure object`

            Asserting party: the Azure subscription the organization is bound to.

            - `type: optional "azure"`

              default: azure

            - `subscription_id: string`

          - `Gcp object`

            Asserting party: the GCP project the organization is bound to.

            - `type: optional "gcp"`

              default: gcp

            - `project_number: string`

          - `Oidc object`

            Asserting party: a customer-registered OIDC federation issuer.

            - `type: optional "oidc"`

              default: oidc

            - `issuer: optional string or null`

              The federation issuer's URL. Null when the presented credential failed verification.

        - `ip_address: optional string or null`

        - `subject: optional string or null`

          The provider's verified identifier for the caller; its form depends on the provider.

        - `user_agent: optional string or null`

      - `AttestedDeviceActor object`

        An attested mobile device authenticated via Apple App Attest.

        - `type: optional "attested_device_actor"`

          default: attested_device_actor

        - `external_client_id: string`

        - `kid_hash: string`

        - `ip_address: optional string or null`

        - `user_agent: optional string or null`

    - `id: optional string`

      Unique identifier for the activity e.g. 'activity_abcd1234'

    - `command_id: optional string or null`

    - `command_name: optional string or null`

    - `created_at: optional string`

      When this activity occurred.

      format: date-time

    - `organization_id: optional string or null`

      Organization ID this activity is associated with

    - `organization_uuid: optional string or null`

      Organization UUID where the activity occurred. Null when the activity is not tied to an organization (for example, login and logout events or calls to the Compliance API).

  - `ClaudeCommandDeleted object`

    Command was deleted.

    - `type: optional "claude_command_deleted"`

      default: claude_command_deleted

    - `actor: APIActor or UserActor or UnauthenticatedUserActor or 9 more`

      - `APIActor object`

        - `type: optional "api_actor"`

          default: api_actor

        - `api_key_id: string`

        - `ip_address: string`

        - `user_agent: string`

      - `UserActor object`

        - `type: optional "user_actor"`

          default: user_actor

        - `email_address: string`

          format: email

        - `ip_address: string`

        - `user_agent: string`

        - `user_id: string`

      - `UnauthenticatedUserActor object`

        - `type: optional "unauthenticated_user_actor"`

          default: unauthenticated_user_actor

        - `ip_address: string`

        - `user_agent: string`

        - `unauthenticated_email_address: optional string or null`

          format: email

      - `AnthropicActor object`

        - `type: optional "anthropic_actor"`

          default: anthropic_actor

        - `email_address: optional string or null`

          format: email

      - `SystemActor object`

        Automated background processing performed by Anthropic systems, acting
        without a user or customer credential.

        - `type: optional "system_actor"`

          default: system_actor

        - `service: optional string or null`

          Name of the automated process that performed the action, when known.

      - `AgentActor object`

        An agent acting under its own identity rather than a user's.

        - `type: optional "agent_actor"`

          default: agent_actor

        - `agent_id: string`

          The agent's ID, such as "cagt_01HX...".

      - `AdminAPIKeyActor object`

        - `type: optional "admin_api_key_actor"`

          default: admin_api_key_actor

        - `admin_api_key_id: string`

        - `ip_address: string`

        - `user_agent: string`

      - `ServiceAccountActor object`

        - `type: optional "service_account_actor"`

          default: service_account_actor

        - `ip_address: string`

        - `service_account_id: string`

        - `user_agent: string`

      - `ScimDirectorySyncActor object`

        - `type: optional "scim_directory_sync_actor"`

          default: scim_directory_sync_actor

        - `directory_id: string`

        - `workos_event_id: string`

        - `idp_connection_type: optional string or null`

      - `FederatedIdentityActor object`

        A federated external workload authenticated via a verified OIDC token.

        Carries the verified issuer, subject, and audience claims from the
        presented JWT.

        - `type: optional "federated_identity_actor"`

          default: federated_identity_actor

        - `issuer: string`

        - `subject: string`

        - `audience: optional array of string`

        - `ip_address: optional string or null`

        - `user_agent: optional string or null`

      - `FederatedActor object`

        An external identity asserted by a trusted provider — a cloud-provider
        gateway or a customer-registered federation issuer — acting without an
        Anthropic-provisioned account or service account.

        - `type: optional "federated_actor"`

          default: federated_actor

        - `provider: Aws or Azure or Gcp or Oidc`

          - `Aws object`

            Asserting party: the AWS account the organization is bound to.

            - `type: optional "aws"`

              default: aws

            - `account_id: string`

            - `signed_principal: string`

              The AWS-signed ARN of the IAM principal that requested the token.

          - `Azure object`

            Asserting party: the Azure subscription the organization is bound to.

            - `type: optional "azure"`

              default: azure

            - `subscription_id: string`

          - `Gcp object`

            Asserting party: the GCP project the organization is bound to.

            - `type: optional "gcp"`

              default: gcp

            - `project_number: string`

          - `Oidc object`

            Asserting party: a customer-registered OIDC federation issuer.

            - `type: optional "oidc"`

              default: oidc

            - `issuer: optional string or null`

              The federation issuer's URL. Null when the presented credential failed verification.

        - `ip_address: optional string or null`

        - `subject: optional string or null`

          The provider's verified identifier for the caller; its form depends on the provider.

        - `user_agent: optional string or null`

      - `AttestedDeviceActor object`

        An attested mobile device authenticated via Apple App Attest.

        - `type: optional "attested_device_actor"`

          default: attested_device_actor

        - `external_client_id: string`

        - `kid_hash: string`

        - `ip_address: optional string or null`

        - `user_agent: optional string or null`

    - `id: optional string`

      Unique identifier for the activity e.g. 'activity_abcd1234'

    - `command_id: optional string or null`

    - `command_name: optional string or null`

    - `created_at: optional string`

      When this activity occurred.

      format: date-time

    - `organization_id: optional string or null`

      Organization ID this activity is associated with

    - `organization_uuid: optional string or null`

      Organization UUID where the activity occurred. Null when the activity is not tied to an organization (for example, login and logout events or calls to the Compliance API).

  - `ClaudeCommandReplaced object`

    Command was replaced.

    - `type: optional "claude_command_replaced"`

      default: claude_command_replaced

    - `actor: APIActor or UserActor or UnauthenticatedUserActor or 9 more`

      - `APIActor object`

        - `type: optional "api_actor"`

          default: api_actor

        - `api_key_id: string`

        - `ip_address: string`

        - `user_agent: string`

      - `UserActor object`

        - `type: optional "user_actor"`

          default: user_actor

        - `email_address: string`

          format: email

        - `ip_address: string`

        - `user_agent: string`

        - `user_id: string`

      - `UnauthenticatedUserActor object`

        - `type: optional "unauthenticated_user_actor"`

          default: unauthenticated_user_actor

        - `ip_address: string`

        - `user_agent: string`

        - `unauthenticated_email_address: optional string or null`

          format: email

      - `AnthropicActor object`

        - `type: optional "anthropic_actor"`

          default: anthropic_actor

        - `email_address: optional string or null`

          format: email

      - `SystemActor object`

        Automated background processing performed by Anthropic systems, acting
        without a user or customer credential.

        - `type: optional "system_actor"`

          default: system_actor

        - `service: optional string or null`

          Name of the automated process that performed the action, when known.

      - `AgentActor object`

        An agent acting under its own identity rather than a user's.

        - `type: optional "agent_actor"`

          default: agent_actor

        - `agent_id: string`

          The agent's ID, such as "cagt_01HX...".

      - `AdminAPIKeyActor object`

        - `type: optional "admin_api_key_actor"`

          default: admin_api_key_actor

        - `admin_api_key_id: string`

        - `ip_address: string`

        - `user_agent: string`

      - `ServiceAccountActor object`

        - `type: optional "service_account_actor"`

          default: service_account_actor

        - `ip_address: string`

        - `service_account_id: string`

        - `user_agent: string`

      - `ScimDirectorySyncActor object`

        - `type: optional "scim_directory_sync_actor"`

          default: scim_directory_sync_actor

        - `directory_id: string`

        - `workos_event_id: string`

        - `idp_connection_type: optional string or null`

      - `FederatedIdentityActor object`

        A federated external workload authenticated via a verified OIDC token.

        Carries the verified issuer, subject, and audience claims from the
        presented JWT.

        - `type: optional "federated_identity_actor"`

          default: federated_identity_actor

        - `issuer: string`

        - `subject: string`

        - `audience: optional array of string`

        - `ip_address: optional string or null`

        - `user_agent: optional string or null`

      - `FederatedActor object`

        An external identity asserted by a trusted provider — a cloud-provider
        gateway or a customer-registered federation issuer — acting without an
        Anthropic-provisioned account or service account.

        - `type: optional "federated_actor"`

          default: federated_actor

        - `provider: Aws or Azure or Gcp or Oidc`

          - `Aws object`

            Asserting party: the AWS account the organization is bound to.

            - `type: optional "aws"`

              default: aws

            - `account_id: string`

            - `signed_principal: string`

              The AWS-signed ARN of the IAM principal that requested the token.

          - `Azure object`

            Asserting party: the Azure subscription the organization is bound to.

            - `type: optional "azure"`

              default: azure

            - `subscription_id: string`

          - `Gcp object`

            Asserting party: the GCP project the organization is bound to.

            - `type: optional "gcp"`

              default: gcp

            - `project_number: string`

          - `Oidc object`

            Asserting party: a customer-registered OIDC federation issuer.

            - `type: optional "oidc"`

              default: oidc

            - `issuer: optional string or null`

              The federation issuer's URL. Null when the presented credential failed verification.

        - `ip_address: optional string or null`

        - `subject: optional string or null`

          The provider's verified identifier for the caller; its form depends on the provider.

        - `user_agent: optional string or null`

      - `AttestedDeviceActor object`

        An attested mobile device authenticated via Apple App Attest.

        - `type: optional "attested_device_actor"`

          default: attested_device_actor

        - `external_client_id: string`

        - `kid_hash: string`

        - `ip_address: optional string or null`

        - `user_agent: optional string or null`

    - `id: optional string`

      Unique identifier for the activity e.g. 'activity_abcd1234'

    - `command_id: optional string or null`

    - `command_name: optional string or null`

    - `created_at: optional string`

      When this activity occurred.

      format: date-time

    - `organization_id: optional string or null`

      Organization ID this activity is associated with

    - `organization_uuid: optional string or null`

      Organization UUID where the activity occurred. Null when the activity is not tied to an organization (for example, login and logout events or calls to the Compliance API).

  - `ComplianceAPIAccessed object`

    Logging event auto-generated for each compliance API request.

    - `type: optional "compliance_api_accessed"`

      default: compliance_api_accessed

    - `actor: APIActor or UserActor or UnauthenticatedUserActor or 9 more`

      - `APIActor object`

        - `type: optional "api_actor"`

          default: api_actor

        - `api_key_id: string`

        - `ip_address: string`

        - `user_agent: string`

      - `UserActor object`

        - `type: optional "user_actor"`

          default: user_actor

        - `email_address: string`

          format: email

        - `ip_address: string`

        - `user_agent: string`

        - `user_id: string`

      - `UnauthenticatedUserActor object`

        - `type: optional "unauthenticated_user_actor"`

          default: unauthenticated_user_actor

        - `ip_address: string`

        - `user_agent: string`

        - `unauthenticated_email_address: optional string or null`

          format: email

      - `AnthropicActor object`

        - `type: optional "anthropic_actor"`

          default: anthropic_actor

        - `email_address: optional string or null`

          format: email

      - `SystemActor object`

        Automated background processing performed by Anthropic systems, acting
        without a user or customer credential.

        - `type: optional "system_actor"`

          default: system_actor

        - `service: optional string or null`

          Name of the automated process that performed the action, when known.

      - `AgentActor object`

        An agent acting under its own identity rather than a user's.

        - `type: optional "agent_actor"`

          default: agent_actor

        - `agent_id: string`

          The agent's ID, such as "cagt_01HX...".

      - `AdminAPIKeyActor object`

        - `type: optional "admin_api_key_actor"`

          default: admin_api_key_actor

        - `admin_api_key_id: string`

        - `ip_address: string`

        - `user_agent: string`

      - `ServiceAccountActor object`

        - `type: optional "service_account_actor"`

          default: service_account_actor

        - `ip_address: string`

        - `service_account_id: string`

        - `user_agent: string`

      - `ScimDirectorySyncActor object`

        - `type: optional "scim_directory_sync_actor"`

          default: scim_directory_sync_actor

        - `directory_id: string`

        - `workos_event_id: string`

        - `idp_connection_type: optional string or null`

      - `FederatedIdentityActor object`

        A federated external workload authenticated via a verified OIDC token.

        Carries the verified issuer, subject, and audience claims from the
        presented JWT.

        - `type: optional "federated_identity_actor"`

          default: federated_identity_actor

        - `issuer: string`

        - `subject: string`

        - `audience: optional array of string`

        - `ip_address: optional string or null`

        - `user_agent: optional string or null`

      - `FederatedActor object`

        An external identity asserted by a trusted provider — a cloud-provider
        gateway or a customer-registered federation issuer — acting without an
        Anthropic-provisioned account or service account.

        - `type: optional "federated_actor"`

          default: federated_actor

        - `provider: Aws or Azure or Gcp or Oidc`

          - `Aws object`

            Asserting party: the AWS account the organization is bound to.

            - `type: optional "aws"`

              default: aws

            - `account_id: string`

            - `signed_principal: string`

              The AWS-signed ARN of the IAM principal that requested the token.

          - `Azure object`

            Asserting party: the Azure subscription the organization is bound to.

            - `type: optional "azure"`

              default: azure

            - `subscription_id: string`

          - `Gcp object`

            Asserting party: the GCP project the organization is bound to.

            - `type: optional "gcp"`

              default: gcp

            - `project_number: string`

          - `Oidc object`

            Asserting party: a customer-registered OIDC federation issuer.

            - `type: optional "oidc"`

              default: oidc

            - `issuer: optional string or null`

              The federation issuer's URL. Null when the presented credential failed verification.

        - `ip_address: optional string or null`

        - `subject: optional string or null`

          The provider's verified identifier for the caller; its form depends on the provider.

        - `user_agent: optional string or null`

      - `AttestedDeviceActor object`

        An attested mobile device authenticated via Apple App Attest.

        - `type: optional "attested_device_actor"`

          default: attested_device_actor

        - `external_client_id: string`

        - `kid_hash: string`

        - `ip_address: optional string or null`

        - `user_agent: optional string or null`

    - `request_id: string`

      Identifier of the request, as returned in the response's request-id header

    - `request_method: "DELETE" or "GET" or "POST" or 2 more`

      HTTP method of the request

      - `"DELETE"`

      - `"GET"`

      - `"POST"`

      - `"PUT"`

      - `"unspecified"`

    - `status_code: number`

      HTTP status code

    - `url: string`

      Full URL that was requested, including any query string. A generated file's ID is replaced with `claude_gen_file_redacted.{chat ID}.{hash}`, where the hash is the hex SHA-256 of the whole `claude_gen_file_` ID. The hash, or both parts, are left out when they cannot be read from the ID that was sent.

    - `id: optional string`

      Unique identifier for the activity e.g. 'activity_abcd1234'

    - `created_at: optional string`

      When this activity occurred.

      format: date-time

    - `organization_id: optional string or null`

      Organization ID this activity is associated with

    - `organization_uuid: optional string or null`

      Organization UUID where the activity occurred. Null when the activity is not tied to an organization (for example, login and logout events or calls to the Compliance API).

    - `request_body: optional string or null`

      Serialized JSON request body

  - `ComplianceReviewCaseResponded object`

    A customer's response closed a review case through the Compliance API.

    - `type: optional "compliance_review_case_responded"`

      default: compliance_review_case_responded

    - `actor: APIActor or UserActor or UnauthenticatedUserActor or 9 more`

      - `APIActor object`

        - `type: optional "api_actor"`

          default: api_actor

        - `api_key_id: string`

        - `ip_address: string`

        - `user_agent: string`

      - `UserActor object`

        - `type: optional "user_actor"`

          default: user_actor

        - `email_address: string`

          format: email

        - `ip_address: string`

        - `user_agent: string`

        - `user_id: string`

      - `UnauthenticatedUserActor object`

        - `type: optional "unauthenticated_user_actor"`

          default: unauthenticated_user_actor

        - `ip_address: string`

        - `user_agent: string`

        - `unauthenticated_email_address: optional string or null`

          format: email

      - `AnthropicActor object`

        - `type: optional "anthropic_actor"`

          default: anthropic_actor

        - `email_address: optional string or null`

          format: email

      - `SystemActor object`

        Automated background processing performed by Anthropic systems, acting
        without a user or customer credential.

        - `type: optional "system_actor"`

          default: system_actor

        - `service: optional string or null`

          Name of the automated process that performed the action, when known.

      - `AgentActor object`

        An agent acting under its own identity rather than a user's.

        - `type: optional "agent_actor"`

          default: agent_actor

        - `agent_id: string`

          The agent's ID, such as "cagt_01HX...".

      - `AdminAPIKeyActor object`

        - `type: optional "admin_api_key_actor"`

          default: admin_api_key_actor

        - `admin_api_key_id: string`

        - `ip_address: string`

        - `user_agent: string`

      - `ServiceAccountActor object`

        - `type: optional "service_account_actor"`

          default: service_account_actor

        - `ip_address: string`

        - `service_account_id: string`

        - `user_agent: string`

      - `ScimDirectorySyncActor object`

        - `type: optional "scim_directory_sync_actor"`

          default: scim_directory_sync_actor

        - `directory_id: string`

        - `workos_event_id: string`

        - `idp_connection_type: optional string or null`

      - `FederatedIdentityActor object`

        A federated external workload authenticated via a verified OIDC token.

        Carries the verified issuer, subject, and audience claims from the
        presented JWT.

        - `type: optional "federated_identity_actor"`

          default: federated_identity_actor

        - `issuer: string`

        - `subject: string`

        - `audience: optional array of string`

        - `ip_address: optional string or null`

        - `user_agent: optional string or null`

      - `FederatedActor object`

        An external identity asserted by a trusted provider — a cloud-provider
        gateway or a customer-registered federation issuer — acting without an
        Anthropic-provisioned account or service account.

        - `type: optional "federated_actor"`

          default: federated_actor

        - `provider: Aws or Azure or Gcp or Oidc`

          - `Aws object`

            Asserting party: the AWS account the organization is bound to.

            - `type: optional "aws"`

              default: aws

            - `account_id: string`

            - `signed_principal: string`

              The AWS-signed ARN of the IAM principal that requested the token.

          - `Azure object`

            Asserting party: the Azure subscription the organization is bound to.

            - `type: optional "azure"`

              default: azure

            - `subscription_id: string`

          - `Gcp object`

            Asserting party: the GCP project the organization is bound to.

            - `type: optional "gcp"`

              default: gcp

            - `project_number: string`

          - `Oidc object`

            Asserting party: a customer-registered OIDC federation issuer.

            - `type: optional "oidc"`

              default: oidc

            - `issuer: optional string or null`

              The federation issuer's URL. Null when the presented credential failed verification.

        - `ip_address: optional string or null`

        - `subject: optional string or null`

          The provider's verified identifier for the caller; its form depends on the provider.

        - `user_agent: optional string or null`

      - `AttestedDeviceActor object`

        An attested mobile device authenticated via Apple App Attest.

        - `type: optional "attested_device_actor"`

          default: attested_device_actor

        - `external_client_id: string`

        - `kid_hash: string`

        - `ip_address: optional string or null`

        - `user_agent: optional string or null`

    - `case_id: string`

      ID of the review case that the response closed, prefixed `rvc_`.

    - `id: optional string`

      Unique identifier for the activity e.g. 'activity_abcd1234'

    - `created_at: optional string`

      When this activity occurred.

      format: date-time

    - `determination: optional "no_violation" or "unspecified" or "violation" or null`

      The customer's conclusion on the case as a whole, or null when the response has none.

      - `"no_violation"`

      - `"unspecified"`

      - `"violation"`

    - `organization_id: optional string or null`

      Organization ID this activity is associated with

    - `organization_uuid: optional string or null`

      Organization UUID where the activity occurred. Null when the activity is not tied to an organization (for example, login and logout events or calls to the Compliance API).

  - `CoworkSessionUpdated object`

    A Cowork session was updated.

    - `type: optional "cowork_session_updated"`

      default: cowork_session_updated

    - `actor: APIActor or UserActor or UnauthenticatedUserActor or 9 more`

      - `APIActor object`

        - `type: optional "api_actor"`

          default: api_actor

        - `api_key_id: string`

        - `ip_address: string`

        - `user_agent: string`

      - `UserActor object`

        - `type: optional "user_actor"`

          default: user_actor

        - `email_address: string`

          format: email

        - `ip_address: string`

        - `user_agent: string`

        - `user_id: string`

      - `UnauthenticatedUserActor object`

        - `type: optional "unauthenticated_user_actor"`

          default: unauthenticated_user_actor

        - `ip_address: string`

        - `user_agent: string`

        - `unauthenticated_email_address: optional string or null`

          format: email

      - `AnthropicActor object`

        - `type: optional "anthropic_actor"`

          default: anthropic_actor

        - `email_address: optional string or null`

          format: email

      - `SystemActor object`

        Automated background processing performed by Anthropic systems, acting
        without a user or customer credential.

        - `type: optional "system_actor"`

          default: system_actor

        - `service: optional string or null`

          Name of the automated process that performed the action, when known.

      - `AgentActor object`

        An agent acting under its own identity rather than a user's.

        - `type: optional "agent_actor"`

          default: agent_actor

        - `agent_id: string`

          The agent's ID, such as "cagt_01HX...".

      - `AdminAPIKeyActor object`

        - `type: optional "admin_api_key_actor"`

          default: admin_api_key_actor

        - `admin_api_key_id: string`

        - `ip_address: string`

        - `user_agent: string`

      - `ServiceAccountActor object`

        - `type: optional "service_account_actor"`

          default: service_account_actor

        - `ip_address: string`

        - `service_account_id: string`

        - `user_agent: string`

      - `ScimDirectorySyncActor object`

        - `type: optional "scim_directory_sync_actor"`

          default: scim_directory_sync_actor

        - `directory_id: string`

        - `workos_event_id: string`

        - `idp_connection_type: optional string or null`

      - `FederatedIdentityActor object`

        A federated external workload authenticated via a verified OIDC token.

        Carries the verified issuer, subject, and audience claims from the
        presented JWT.

        - `type: optional "federated_identity_actor"`

          default: federated_identity_actor

        - `issuer: string`

        - `subject: string`

        - `audience: optional array of string`

        - `ip_address: optional string or null`

        - `user_agent: optional string or null`

      - `FederatedActor object`

        An external identity asserted by a trusted provider — a cloud-provider
        gateway or a customer-registered federation issuer — acting without an
        Anthropic-provisioned account or service account.

        - `type: optional "federated_actor"`

          default: federated_actor

        - `provider: Aws or Azure or Gcp or Oidc`

          - `Aws object`

            Asserting party: the AWS account the organization is bound to.

            - `type: optional "aws"`

              default: aws

            - `account_id: string`

            - `signed_principal: string`

              The AWS-signed ARN of the IAM principal that requested the token.

          - `Azure object`

            Asserting party: the Azure subscription the organization is bound to.

            - `type: optional "azure"`

              default: azure

            - `subscription_id: string`

          - `Gcp object`

            Asserting party: the GCP project the organization is bound to.

            - `type: optional "gcp"`

              default: gcp

            - `project_number: string`

          - `Oidc object`

            Asserting party: a customer-registered OIDC federation issuer.

            - `type: optional "oidc"`

              default: oidc

            - `issuer: optional string or null`

              The federation issuer's URL. Null when the presented credential failed verification.

        - `ip_address: optional string or null`

        - `subject: optional string or null`

          The provider's verified identifier for the caller; its form depends on the provider.

        - `user_agent: optional string or null`

      - `AttestedDeviceActor object`

        An attested mobile device authenticated via Apple App Attest.

        - `type: optional "attested_device_actor"`

          default: attested_device_actor

        - `external_client_id: string`

        - `kid_hash: string`

        - `ip_address: optional string or null`

        - `user_agent: optional string or null`

    - `cowork_session_id: string`

      Tagged ID of the updated session, e.g. "sess_01HX...".

    - `id: optional string`

      Unique identifier for the activity e.g. 'activity_abcd1234'

    - `claude_project_id: optional string or null`

      Tagged ID of the project the session was moved to, if any, e.g. "claude_proj_01HX...". Absent when the session was removed from its project.

    - `created_at: optional string`

      When this activity occurred.

      format: date-time

    - `organization_id: optional string or null`

      Organization ID this activity is associated with

    - `organization_uuid: optional string or null`

      Organization UUID where the activity occurred. Null when the activity is not tied to an organization (for example, login and logout events or calls to the Compliance API).

  - `DesignProjectArtifactPublished object`

    A Claude Design project's content was published as a claude.ai artifact, making a snapshot of one of its files viewable outside the project's sharing settings.

    - `type: optional "design_project_artifact_published"`

      default: design_project_artifact_published

    - `actor: APIActor or UserActor or UnauthenticatedUserActor or 9 more`

      - `APIActor object`

        - `type: optional "api_actor"`

          default: api_actor

        - `api_key_id: string`

        - `ip_address: string`

        - `user_agent: string`

      - `UserActor object`

        - `type: optional "user_actor"`

          default: user_actor

        - `email_address: string`

          format: email

        - `ip_address: string`

        - `user_agent: string`

        - `user_id: string`

      - `UnauthenticatedUserActor object`

        - `type: optional "unauthenticated_user_actor"`

          default: unauthenticated_user_actor

        - `ip_address: string`

        - `user_agent: string`

        - `unauthenticated_email_address: optional string or null`

          format: email

      - `AnthropicActor object`

        - `type: optional "anthropic_actor"`

          default: anthropic_actor

        - `email_address: optional string or null`

          format: email

      - `SystemActor object`

        Automated background processing performed by Anthropic systems, acting
        without a user or customer credential.

        - `type: optional "system_actor"`

          default: system_actor

        - `service: optional string or null`

          Name of the automated process that performed the action, when known.

      - `AgentActor object`

        An agent acting under its own identity rather than a user's.

        - `type: optional "agent_actor"`

          default: agent_actor

        - `agent_id: string`

          The agent's ID, such as "cagt_01HX...".

      - `AdminAPIKeyActor object`

        - `type: optional "admin_api_key_actor"`

          default: admin_api_key_actor

        - `admin_api_key_id: string`

        - `ip_address: string`

        - `user_agent: string`

      - `ServiceAccountActor object`

        - `type: optional "service_account_actor"`

          default: service_account_actor

        - `ip_address: string`

        - `service_account_id: string`

        - `user_agent: string`

      - `ScimDirectorySyncActor object`

        - `type: optional "scim_directory_sync_actor"`

          default: scim_directory_sync_actor

        - `directory_id: string`

        - `workos_event_id: string`

        - `idp_connection_type: optional string or null`

      - `FederatedIdentityActor object`

        A federated external workload authenticated via a verified OIDC token.

        Carries the verified issuer, subject, and audience claims from the
        presented JWT.

        - `type: optional "federated_identity_actor"`

          default: federated_identity_actor

        - `issuer: string`

        - `subject: string`

        - `audience: optional array of string`

        - `ip_address: optional string or null`

        - `user_agent: optional string or null`

      - `FederatedActor object`

        An external identity asserted by a trusted provider — a cloud-provider
        gateway or a customer-registered federation issuer — acting without an
        Anthropic-provisioned account or service account.

        - `type: optional "federated_actor"`

          default: federated_actor

        - `provider: Aws or Azure or Gcp or Oidc`

          - `Aws object`

            Asserting party: the AWS account the organization is bound to.

            - `type: optional "aws"`

              default: aws

            - `account_id: string`

            - `signed_principal: string`

              The AWS-signed ARN of the IAM principal that requested the token.

          - `Azure object`

            Asserting party: the Azure subscription the organization is bound to.

            - `type: optional "azure"`

              default: azure

            - `subscription_id: string`

          - `Gcp object`

            Asserting party: the GCP project the organization is bound to.

            - `type: optional "gcp"`

              default: gcp

            - `project_number: string`

          - `Oidc object`

            Asserting party: a customer-registered OIDC federation issuer.

            - `type: optional "oidc"`

              default: oidc

            - `issuer: optional string or null`

              The federation issuer's URL. Null when the presented credential failed verification.

        - `ip_address: optional string or null`

        - `subject: optional string or null`

          The provider's verified identifier for the caller; its form depends on the provider.

        - `user_agent: optional string or null`

      - `AttestedDeviceActor object`

        An attested mobile device authenticated via Apple App Attest.

        - `type: optional "attested_device_actor"`

          default: attested_device_actor

        - `external_client_id: string`

        - `kid_hash: string`

        - `ip_address: optional string or null`

        - `user_agent: optional string or null`

    - `design_project_id: string`

      The Design project whose content was published, e.g. "design_proj_01HX...".

    - `id: optional string`

      Unique identifier for the activity e.g. 'activity_abcd1234'

    - `created_at: optional string`

      When this activity occurred.

      format: date-time

    - `design_systems_migration_id: optional string or null`

      The migration run that published the artifact, e.g. "dsmg_01HX...". The actor is then the member who started the run, who need not be the project's owner. Omitted when no migration run published the artifact.

    - `is_public: optional boolean or null`

      True when the published artifact is publicly viewable after this call (anyone with the link). False when it is not — by default, a newly published artifact is visible only to the person who published it.

    - `organization_id: optional string or null`

      Organization ID this activity is associated with

    - `organization_uuid: optional string or null`

      Organization UUID where the activity occurred. Null when the activity is not tied to an organization (for example, login and logout events or calls to the Compliance API).

    - `project_type: optional string or null`

      The project's type: "project", "template", or "design_system".

  - `DesignProjectCreated object`

    A Claude Design project was created.

    - `type: optional "design_project_created"`

      default: design_project_created

    - `actor: APIActor or UserActor or UnauthenticatedUserActor or 9 more`

      - `APIActor object`

        - `type: optional "api_actor"`

          default: api_actor

        - `api_key_id: string`

        - `ip_address: string`

        - `user_agent: string`

      - `UserActor object`

        - `type: optional "user_actor"`

          default: user_actor

        - `email_address: string`

          format: email

        - `ip_address: string`

        - `user_agent: string`

        - `user_id: string`

      - `UnauthenticatedUserActor object`

        - `type: optional "unauthenticated_user_actor"`

          default: unauthenticated_user_actor

        - `ip_address: string`

        - `user_agent: string`

        - `unauthenticated_email_address: optional string or null`

          format: email

      - `AnthropicActor object`

        - `type: optional "anthropic_actor"`

          default: anthropic_actor

        - `email_address: optional string or null`

          format: email

      - `SystemActor object`

        Automated background processing performed by Anthropic systems, acting
        without a user or customer credential.

        - `type: optional "system_actor"`

          default: system_actor

        - `service: optional string or null`

          Name of the automated process that performed the action, when known.

      - `AgentActor object`

        An agent acting under its own identity rather than a user's.

        - `type: optional "agent_actor"`

          default: agent_actor

        - `agent_id: string`

          The agent's ID, such as "cagt_01HX...".

      - `AdminAPIKeyActor object`

        - `type: optional "admin_api_key_actor"`

          default: admin_api_key_actor

        - `admin_api_key_id: string`

        - `ip_address: string`

        - `user_agent: string`

      - `ServiceAccountActor object`

        - `type: optional "service_account_actor"`

          default: service_account_actor

        - `ip_address: string`

        - `service_account_id: string`

        - `user_agent: string`

      - `ScimDirectorySyncActor object`

        - `type: optional "scim_directory_sync_actor"`

          default: scim_directory_sync_actor

        - `directory_id: string`

        - `workos_event_id: string`

        - `idp_connection_type: optional string or null`

      - `FederatedIdentityActor object`

        A federated external workload authenticated via a verified OIDC token.

        Carries the verified issuer, subject, and audience claims from the
        presented JWT.

        - `type: optional "federated_identity_actor"`

          default: federated_identity_actor

        - `issuer: string`

        - `subject: string`

        - `audience: optional array of string`

        - `ip_address: optional string or null`

        - `user_agent: optional string or null`

      - `FederatedActor object`

        An external identity asserted by a trusted provider — a cloud-provider
        gateway or a customer-registered federation issuer — acting without an
        Anthropic-provisioned account or service account.

        - `type: optional "federated_actor"`

          default: federated_actor

        - `provider: Aws or Azure or Gcp or Oidc`

          - `Aws object`

            Asserting party: the AWS account the organization is bound to.

            - `type: optional "aws"`

              default: aws

            - `account_id: string`

            - `signed_principal: string`

              The AWS-signed ARN of the IAM principal that requested the token.

          - `Azure object`

            Asserting party: the Azure subscription the organization is bound to.

            - `type: optional "azure"`

              default: azure

            - `subscription_id: string`

          - `Gcp object`

            Asserting party: the GCP project the organization is bound to.

            - `type: optional "gcp"`

              default: gcp

            - `project_number: string`

          - `Oidc object`

            Asserting party: a customer-registered OIDC federation issuer.

            - `type: optional "oidc"`

              default: oidc

            - `issuer: optional string or null`

              The federation issuer's URL. Null when the presented credential failed verification.

        - `ip_address: optional string or null`

        - `subject: optional string or null`

          The provider's verified identifier for the caller; its form depends on the provider.

        - `user_agent: optional string or null`

      - `AttestedDeviceActor object`

        An attested mobile device authenticated via Apple App Attest.

        - `type: optional "attested_device_actor"`

          default: attested_device_actor

        - `external_client_id: string`

        - `kid_hash: string`

        - `ip_address: optional string or null`

        - `user_agent: optional string or null`

    - `creation_method: string`

      How the project was created: "direct", "duplicate", "remix", or "template_from_project".

    - `design_project_id: string`

      The Design project that was created, e.g. "design_proj_01HX...".

    - `id: optional string`

      Unique identifier for the activity e.g. 'activity_abcd1234'

    - `created_at: optional string`

      When this activity occurred.

      format: date-time

    - `organization_id: optional string or null`

      Organization ID this activity is associated with

    - `organization_uuid: optional string or null`

      Organization UUID where the activity occurred. Null when the activity is not tied to an organization (for example, login and logout events or calls to the Compliance API).

    - `project_type: optional string or null`

      The project type: "project", "template", or "design_system".

    - `source_project_id: optional string or null`

      The source project this was created from, when created via duplicate, remix, or template-from-project. Unset for direct creation.

  - `DesignProjectDeleted object`

    A Claude Design project was deleted.

    - `type: optional "design_project_deleted"`

      default: design_project_deleted

    - `actor: APIActor or UserActor or UnauthenticatedUserActor or 9 more`

      - `APIActor object`

        - `type: optional "api_actor"`

          default: api_actor

        - `api_key_id: string`

        - `ip_address: string`

        - `user_agent: string`

      - `UserActor object`

        - `type: optional "user_actor"`

          default: user_actor

        - `email_address: string`

          format: email

        - `ip_address: string`

        - `user_agent: string`

        - `user_id: string`

      - `UnauthenticatedUserActor object`

        - `type: optional "unauthenticated_user_actor"`

          default: unauthenticated_user_actor

        - `ip_address: string`

        - `user_agent: string`

        - `unauthenticated_email_address: optional string or null`

          format: email

      - `AnthropicActor object`

        - `type: optional "anthropic_actor"`

          default: anthropic_actor

        - `email_address: optional string or null`

          format: email

      - `SystemActor object`

        Automated background processing performed by Anthropic systems, acting
        without a user or customer credential.

        - `type: optional "system_actor"`

          default: system_actor

        - `service: optional string or null`

          Name of the automated process that performed the action, when known.

      - `AgentActor object`

        An agent acting under its own identity rather than a user's.

        - `type: optional "agent_actor"`

          default: agent_actor

        - `agent_id: string`

          The agent's ID, such as "cagt_01HX...".

      - `AdminAPIKeyActor object`

        - `type: optional "admin_api_key_actor"`

          default: admin_api_key_actor

        - `admin_api_key_id: string`

        - `ip_address: string`

        - `user_agent: string`

      - `ServiceAccountActor object`

        - `type: optional "service_account_actor"`

          default: service_account_actor

        - `ip_address: string`

        - `service_account_id: string`

        - `user_agent: string`

      - `ScimDirectorySyncActor object`

        - `type: optional "scim_directory_sync_actor"`

          default: scim_directory_sync_actor

        - `directory_id: string`

        - `workos_event_id: string`

        - `idp_connection_type: optional string or null`

      - `FederatedIdentityActor object`

        A federated external workload authenticated via a verified OIDC token.

        Carries the verified issuer, subject, and audience claims from the
        presented JWT.

        - `type: optional "federated_identity_actor"`

          default: federated_identity_actor

        - `issuer: string`

        - `subject: string`

        - `audience: optional array of string`

        - `ip_address: optional string or null`

        - `user_agent: optional string or null`

      - `FederatedActor object`

        An external identity asserted by a trusted provider — a cloud-provider
        gateway or a customer-registered federation issuer — acting without an
        Anthropic-provisioned account or service account.

        - `type: optional "federated_actor"`

          default: federated_actor

        - `provider: Aws or Azure or Gcp or Oidc`

          - `Aws object`

            Asserting party: the AWS account the organization is bound to.

            - `type: optional "aws"`

              default: aws

            - `account_id: string`

            - `signed_principal: string`

              The AWS-signed ARN of the IAM principal that requested the token.

          - `Azure object`

            Asserting party: the Azure subscription the organization is bound to.

            - `type: optional "azure"`

              default: azure

            - `subscription_id: string`

          - `Gcp object`

            Asserting party: the GCP project the organization is bound to.

            - `type: optional "gcp"`

              default: gcp

            - `project_number: string`

          - `Oidc object`

            Asserting party: a customer-registered OIDC federation issuer.

            - `type: optional "oidc"`

              default: oidc

            - `issuer: optional string or null`

              The federation issuer's URL. Null when the presented credential failed verification.

        - `ip_address: optional string or null`

        - `subject: optional string or null`

          The provider's verified identifier for the caller; its form depends on the provider.

        - `user_agent: optional string or null`

      - `AttestedDeviceActor object`

        An attested mobile device authenticated via Apple App Attest.

        - `type: optional "attested_device_actor"`

          default: attested_device_actor

        - `external_client_id: string`

        - `kid_hash: string`

        - `ip_address: optional string or null`

        - `user_agent: optional string or null`

    - `design_project_id: string`

      The Design project that was deleted, e.g. "design_proj_01HX...".

    - `id: optional string`

      Unique identifier for the activity e.g. 'activity_abcd1234'

    - `created_at: optional string`

      When this activity occurred.

      format: date-time

    - `organization_id: optional string or null`

      Organization ID this activity is associated with

    - `organization_uuid: optional string or null`

      Organization UUID where the activity occurred. Null when the activity is not tied to an organization (for example, login and logout events or calls to the Compliance API).

  - `DesignProjectMemberAdded object`

    A member was granted access to a Claude Design project.

    - `type: optional "design_project_member_added"`

      default: design_project_member_added

    - `actor: APIActor or UserActor or UnauthenticatedUserActor or 9 more`

      - `APIActor object`

        - `type: optional "api_actor"`

          default: api_actor

        - `api_key_id: string`

        - `ip_address: string`

        - `user_agent: string`

      - `UserActor object`

        - `type: optional "user_actor"`

          default: user_actor

        - `email_address: string`

          format: email

        - `ip_address: string`

        - `user_agent: string`

        - `user_id: string`

      - `UnauthenticatedUserActor object`

        - `type: optional "unauthenticated_user_actor"`

          default: unauthenticated_user_actor

        - `ip_address: string`

        - `user_agent: string`

        - `unauthenticated_email_address: optional string or null`

          format: email

      - `AnthropicActor object`

        - `type: optional "anthropic_actor"`

          default: anthropic_actor

        - `email_address: optional string or null`

          format: email

      - `SystemActor object`

        Automated background processing performed by Anthropic systems, acting
        without a user or customer credential.

        - `type: optional "system_actor"`

          default: system_actor

        - `service: optional string or null`

          Name of the automated process that performed the action, when known.

      - `AgentActor object`

        An agent acting under its own identity rather than a user's.

        - `type: optional "agent_actor"`

          default: agent_actor

        - `agent_id: string`

          The agent's ID, such as "cagt_01HX...".

      - `AdminAPIKeyActor object`

        - `type: optional "admin_api_key_actor"`

          default: admin_api_key_actor

        - `admin_api_key_id: string`

        - `ip_address: string`

        - `user_agent: string`

      - `ServiceAccountActor object`

        - `type: optional "service_account_actor"`

          default: service_account_actor

        - `ip_address: string`

        - `service_account_id: string`

        - `user_agent: string`

      - `ScimDirectorySyncActor object`

        - `type: optional "scim_directory_sync_actor"`

          default: scim_directory_sync_actor

        - `directory_id: string`

        - `workos_event_id: string`

        - `idp_connection_type: optional string or null`

      - `FederatedIdentityActor object`

        A federated external workload authenticated via a verified OIDC token.

        Carries the verified issuer, subject, and audience claims from the
        presented JWT.

        - `type: optional "federated_identity_actor"`

          default: federated_identity_actor

        - `issuer: string`

        - `subject: string`

        - `audience: optional array of string`

        - `ip_address: optional string or null`

        - `user_agent: optional string or null`

      - `FederatedActor object`

        An external identity asserted by a trusted provider — a cloud-provider
        gateway or a customer-registered federation issuer — acting without an
        Anthropic-provisioned account or service account.

        - `type: optional "federated_actor"`

          default: federated_actor

        - `provider: Aws or Azure or Gcp or Oidc`

          - `Aws object`

            Asserting party: the AWS account the organization is bound to.

            - `type: optional "aws"`

              default: aws

            - `account_id: string`

            - `signed_principal: string`

              The AWS-signed ARN of the IAM principal that requested the token.

          - `Azure object`

            Asserting party: the Azure subscription the organization is bound to.

            - `type: optional "azure"`

              default: azure

            - `subscription_id: string`

          - `Gcp object`

            Asserting party: the GCP project the organization is bound to.

            - `type: optional "gcp"`

              default: gcp

            - `project_number: string`

          - `Oidc object`

            Asserting party: a customer-registered OIDC federation issuer.

            - `type: optional "oidc"`

              default: oidc

            - `issuer: optional string or null`

              The federation issuer's URL. Null when the presented credential failed verification.

        - `ip_address: optional string or null`

        - `subject: optional string or null`

          The provider's verified identifier for the caller; its form depends on the provider.

        - `user_agent: optional string or null`

      - `AttestedDeviceActor object`

        An attested mobile device authenticated via Apple App Attest.

        - `type: optional "attested_device_actor"`

          default: attested_device_actor

        - `external_client_id: string`

        - `kid_hash: string`

        - `ip_address: optional string or null`

        - `user_agent: optional string or null`

    - `design_project_id: string`

      The Design project the member was added to, e.g. "design_proj_01HX...".

    - `principal_id: string`

      The member's identifier: a tagged user ID (e.g. "user_01HX...") for "account", the group's identifier for "compartment", or the service's identifier for "trusted_service".

    - `principal_type: string`

      The kind of member that was added: "account" (a user), "compartment" (a named access group), or "trusted_service" (an authorized agent).

    - `role: string`

      The role the member was granted: "viewer", "commenter", or "editor". Access-group ("compartment") members are always view-only.

    - `id: optional string`

      Unique identifier for the activity e.g. 'activity_abcd1234'

    - `created_at: optional string`

      When this activity occurred.

      format: date-time

    - `organization_id: optional string or null`

      Organization ID this activity is associated with

    - `organization_uuid: optional string or null`

      Organization UUID where the activity occurred. Null when the activity is not tied to an organization (for example, login and logout events or calls to the Compliance API).

    - `project_type: optional string or null`

      The project's type: "project", "template", or "design_system".

  - `DesignProjectMemberRemoved object`

    A member's access to a Claude Design project was revoked.

    - `type: optional "design_project_member_removed"`

      default: design_project_member_removed

    - `actor: APIActor or UserActor or UnauthenticatedUserActor or 9 more`

      - `APIActor object`

        - `type: optional "api_actor"`

          default: api_actor

        - `api_key_id: string`

        - `ip_address: string`

        - `user_agent: string`

      - `UserActor object`

        - `type: optional "user_actor"`

          default: user_actor

        - `email_address: string`

          format: email

        - `ip_address: string`

        - `user_agent: string`

        - `user_id: string`

      - `UnauthenticatedUserActor object`

        - `type: optional "unauthenticated_user_actor"`

          default: unauthenticated_user_actor

        - `ip_address: string`

        - `user_agent: string`

        - `unauthenticated_email_address: optional string or null`

          format: email

      - `AnthropicActor object`

        - `type: optional "anthropic_actor"`

          default: anthropic_actor

        - `email_address: optional string or null`

          format: email

      - `SystemActor object`

        Automated background processing performed by Anthropic systems, acting
        without a user or customer credential.

        - `type: optional "system_actor"`

          default: system_actor

        - `service: optional string or null`

          Name of the automated process that performed the action, when known.

      - `AgentActor object`

        An agent acting under its own identity rather than a user's.

        - `type: optional "agent_actor"`

          default: agent_actor

        - `agent_id: string`

          The agent's ID, such as "cagt_01HX...".

      - `AdminAPIKeyActor object`

        - `type: optional "admin_api_key_actor"`

          default: admin_api_key_actor

        - `admin_api_key_id: string`

        - `ip_address: string`

        - `user_agent: string`

      - `ServiceAccountActor object`

        - `type: optional "service_account_actor"`

          default: service_account_actor

        - `ip_address: string`

        - `service_account_id: string`

        - `user_agent: string`

      - `ScimDirectorySyncActor object`

        - `type: optional "scim_directory_sync_actor"`

          default: scim_directory_sync_actor

        - `directory_id: string`

        - `workos_event_id: string`

        - `idp_connection_type: optional string or null`

      - `FederatedIdentityActor object`

        A federated external workload authenticated via a verified OIDC token.

        Carries the verified issuer, subject, and audience claims from the
        presented JWT.

        - `type: optional "federated_identity_actor"`

          default: federated_identity_actor

        - `issuer: string`

        - `subject: string`

        - `audience: optional array of string`

        - `ip_address: optional string or null`

        - `user_agent: optional string or null`

      - `FederatedActor object`

        An external identity asserted by a trusted provider — a cloud-provider
        gateway or a customer-registered federation issuer — acting without an
        Anthropic-provisioned account or service account.

        - `type: optional "federated_actor"`

          default: federated_actor

        - `provider: Aws or Azure or Gcp or Oidc`

          - `Aws object`

            Asserting party: the AWS account the organization is bound to.

            - `type: optional "aws"`

              default: aws

            - `account_id: string`

            - `signed_principal: string`

              The AWS-signed ARN of the IAM principal that requested the token.

          - `Azure object`

            Asserting party: the Azure subscription the organization is bound to.

            - `type: optional "azure"`

              default: azure

            - `subscription_id: string`

          - `Gcp object`

            Asserting party: the GCP project the organization is bound to.

            - `type: optional "gcp"`

              default: gcp

            - `project_number: string`

          - `Oidc object`

            Asserting party: a customer-registered OIDC federation issuer.

            - `type: optional "oidc"`

              default: oidc

            - `issuer: optional string or null`

              The federation issuer's URL. Null when the presented credential failed verification.

        - `ip_address: optional string or null`

        - `subject: optional string or null`

          The provider's verified identifier for the caller; its form depends on the provider.

        - `user_agent: optional string or null`

      - `AttestedDeviceActor object`

        An attested mobile device authenticated via Apple App Attest.

        - `type: optional "attested_device_actor"`

          default: attested_device_actor

        - `external_client_id: string`

        - `kid_hash: string`

        - `ip_address: optional string or null`

        - `user_agent: optional string or null`

    - `design_project_id: string`

      The Design project the member was removed from, e.g. "design_proj_01HX...".

    - `principal_id: string`

      The member's identifier: a tagged user ID (e.g. "user_01HX...") for "account", the group's identifier for "compartment", or the service's identifier for "trusted_service".

    - `principal_type: string`

      The kind of member that was removed: "account" (a user), "compartment" (a named access group), or "trusted_service" (an authorized agent).

    - `id: optional string`

      Unique identifier for the activity e.g. 'activity_abcd1234'

    - `created_at: optional string`

      When this activity occurred.

      format: date-time

    - `organization_id: optional string or null`

      Organization ID this activity is associated with

    - `organization_uuid: optional string or null`

      Organization UUID where the activity occurred. Null when the activity is not tied to an organization (for example, login and logout events or calls to the Compliance API).

    - `project_type: optional string or null`

      The project's type: "project", "template", or "design_system".

  - `DesignProjectMemberRoleUpdated object`

    A Claude Design project member's role was changed.

    - `type: optional "design_project_member_role_updated"`

      default: design_project_member_role_updated

    - `actor: APIActor or UserActor or UnauthenticatedUserActor or 9 more`

      - `APIActor object`

        - `type: optional "api_actor"`

          default: api_actor

        - `api_key_id: string`

        - `ip_address: string`

        - `user_agent: string`

      - `UserActor object`

        - `type: optional "user_actor"`

          default: user_actor

        - `email_address: string`

          format: email

        - `ip_address: string`

        - `user_agent: string`

        - `user_id: string`

      - `UnauthenticatedUserActor object`

        - `type: optional "unauthenticated_user_actor"`

          default: unauthenticated_user_actor

        - `ip_address: string`

        - `user_agent: string`

        - `unauthenticated_email_address: optional string or null`

          format: email

      - `AnthropicActor object`

        - `type: optional "anthropic_actor"`

          default: anthropic_actor

        - `email_address: optional string or null`

          format: email

      - `SystemActor object`

        Automated background processing performed by Anthropic systems, acting
        without a user or customer credential.

        - `type: optional "system_actor"`

          default: system_actor

        - `service: optional string or null`

          Name of the automated process that performed the action, when known.

      - `AgentActor object`

        An agent acting under its own identity rather than a user's.

        - `type: optional "agent_actor"`

          default: agent_actor

        - `agent_id: string`

          The agent's ID, such as "cagt_01HX...".

      - `AdminAPIKeyActor object`

        - `type: optional "admin_api_key_actor"`

          default: admin_api_key_actor

        - `admin_api_key_id: string`

        - `ip_address: string`

        - `user_agent: string`

      - `ServiceAccountActor object`

        - `type: optional "service_account_actor"`

          default: service_account_actor

        - `ip_address: string`

        - `service_account_id: string`

        - `user_agent: string`

      - `ScimDirectorySyncActor object`

        - `type: optional "scim_directory_sync_actor"`

          default: scim_directory_sync_actor

        - `directory_id: string`

        - `workos_event_id: string`

        - `idp_connection_type: optional string or null`

      - `FederatedIdentityActor object`

        A federated external workload authenticated via a verified OIDC token.

        Carries the verified issuer, subject, and audience claims from the
        presented JWT.

        - `type: optional "federated_identity_actor"`

          default: federated_identity_actor

        - `issuer: string`

        - `subject: string`

        - `audience: optional array of string`

        - `ip_address: optional string or null`

        - `user_agent: optional string or null`

      - `FederatedActor object`

        An external identity asserted by a trusted provider — a cloud-provider
        gateway or a customer-registered federation issuer — acting without an
        Anthropic-provisioned account or service account.

        - `type: optional "federated_actor"`

          default: federated_actor

        - `provider: Aws or Azure or Gcp or Oidc`

          - `Aws object`

            Asserting party: the AWS account the organization is bound to.

            - `type: optional "aws"`

              default: aws

            - `account_id: string`

            - `signed_principal: string`

              The AWS-signed ARN of the IAM principal that requested the token.

          - `Azure object`

            Asserting party: the Azure subscription the organization is bound to.

            - `type: optional "azure"`

              default: azure

            - `subscription_id: string`

          - `Gcp object`

            Asserting party: the GCP project the organization is bound to.

            - `type: optional "gcp"`

              default: gcp

            - `project_number: string`

          - `Oidc object`

            Asserting party: a customer-registered OIDC federation issuer.

            - `type: optional "oidc"`

              default: oidc

            - `issuer: optional string or null`

              The federation issuer's URL. Null when the presented credential failed verification.

        - `ip_address: optional string or null`

        - `subject: optional string or null`

          The provider's verified identifier for the caller; its form depends on the provider.

        - `user_agent: optional string or null`

      - `AttestedDeviceActor object`

        An attested mobile device authenticated via Apple App Attest.

        - `type: optional "attested_device_actor"`

          default: attested_device_actor

        - `external_client_id: string`

        - `kid_hash: string`

        - `ip_address: optional string or null`

        - `user_agent: optional string or null`

    - `design_project_id: string`

      The Design project the member belongs to, e.g. "design_proj_01HX...".

    - `principal_id: string`

      The member's identifier: a tagged user ID (e.g. "user_01HX...") for "account", the group's identifier for "compartment", or the service's identifier for "trusted_service".

    - `principal_type: string`

      The kind of member whose role was changed: "account" (a user), "compartment" (a named access group), or "trusted_service" (an authorized agent).

    - `role: string`

      The member's role after the change: "viewer", "commenter", or "editor".

    - `id: optional string`

      Unique identifier for the activity e.g. 'activity_abcd1234'

    - `created_at: optional string`

      When this activity occurred.

      format: date-time

    - `organization_id: optional string or null`

      Organization ID this activity is associated with

    - `organization_uuid: optional string or null`

      Organization UUID where the activity occurred. Null when the activity is not tied to an organization (for example, login and logout events or calls to the Compliance API).

    - `previous_role: optional string or null`

      The member's role before the change.

    - `project_type: optional string or null`

      The project's type: "project", "template", or "design_system".

  - `DesignProjectPublished object`

    A Claude Design template or design system was published, making it discoverable by everyone in its organization.

    - `type: optional "design_project_published"`

      default: design_project_published

    - `actor: APIActor or UserActor or UnauthenticatedUserActor or 9 more`

      - `APIActor object`

        - `type: optional "api_actor"`

          default: api_actor

        - `api_key_id: string`

        - `ip_address: string`

        - `user_agent: string`

      - `UserActor object`

        - `type: optional "user_actor"`

          default: user_actor

        - `email_address: string`

          format: email

        - `ip_address: string`

        - `user_agent: string`

        - `user_id: string`

      - `UnauthenticatedUserActor object`

        - `type: optional "unauthenticated_user_actor"`

          default: unauthenticated_user_actor

        - `ip_address: string`

        - `user_agent: string`

        - `unauthenticated_email_address: optional string or null`

          format: email

      - `AnthropicActor object`

        - `type: optional "anthropic_actor"`

          default: anthropic_actor

        - `email_address: optional string or null`

          format: email

      - `SystemActor object`

        Automated background processing performed by Anthropic systems, acting
        without a user or customer credential.

        - `type: optional "system_actor"`

          default: system_actor

        - `service: optional string or null`

          Name of the automated process that performed the action, when known.

      - `AgentActor object`

        An agent acting under its own identity rather than a user's.

        - `type: optional "agent_actor"`

          default: agent_actor

        - `agent_id: string`

          The agent's ID, such as "cagt_01HX...".

      - `AdminAPIKeyActor object`

        - `type: optional "admin_api_key_actor"`

          default: admin_api_key_actor

        - `admin_api_key_id: string`

        - `ip_address: string`

        - `user_agent: string`

      - `ServiceAccountActor object`

        - `type: optional "service_account_actor"`

          default: service_account_actor

        - `ip_address: string`

        - `service_account_id: string`

        - `user_agent: string`

      - `ScimDirectorySyncActor object`

        - `type: optional "scim_directory_sync_actor"`

          default: scim_directory_sync_actor

        - `directory_id: string`

        - `workos_event_id: string`

        - `idp_connection_type: optional string or null`

      - `FederatedIdentityActor object`

        A federated external workload authenticated via a verified OIDC token.

        Carries the verified issuer, subject, and audience claims from the
        presented JWT.

        - `type: optional "federated_identity_actor"`

          default: federated_identity_actor

        - `issuer: string`

        - `subject: string`

        - `audience: optional array of string`

        - `ip_address: optional string or null`

        - `user_agent: optional string or null`

      - `FederatedActor object`

        An external identity asserted by a trusted provider — a cloud-provider
        gateway or a customer-registered federation issuer — acting without an
        Anthropic-provisioned account or service account.

        - `type: optional "federated_actor"`

          default: federated_actor

        - `provider: Aws or Azure or Gcp or Oidc`

          - `Aws object`

            Asserting party: the AWS account the organization is bound to.

            - `type: optional "aws"`

              default: aws

            - `account_id: string`

            - `signed_principal: string`

              The AWS-signed ARN of the IAM principal that requested the token.

          - `Azure object`

            Asserting party: the Azure subscription the organization is bound to.

            - `type: optional "azure"`

              default: azure

            - `subscription_id: string`

          - `Gcp object`

            Asserting party: the GCP project the organization is bound to.

            - `type: optional "gcp"`

              default: gcp

            - `project_number: string`

          - `Oidc object`

            Asserting party: a customer-registered OIDC federation issuer.

            - `type: optional "oidc"`

              default: oidc

            - `issuer: optional string or null`

              The federation issuer's URL. Null when the presented credential failed verification.

        - `ip_address: optional string or null`

        - `subject: optional string or null`

          The provider's verified identifier for the caller; its form depends on the provider.

        - `user_agent: optional string or null`

      - `AttestedDeviceActor object`

        An attested mobile device authenticated via Apple App Attest.

        - `type: optional "attested_device_actor"`

          default: attested_device_actor

        - `external_client_id: string`

        - `kid_hash: string`

        - `ip_address: optional string or null`

        - `user_agent: optional string or null`

    - `design_project_id: string`

      The Design project that was published, e.g. "design_proj_01HX...".

    - `id: optional string`

      Unique identifier for the activity e.g. 'activity_abcd1234'

    - `created_at: optional string`

      When this activity occurred.

      format: date-time

    - `organization_id: optional string or null`

      Organization ID this activity is associated with

    - `organization_uuid: optional string or null`

      Organization UUID where the activity occurred. Null when the activity is not tied to an organization (for example, login and logout events or calls to the Compliance API).

    - `project_type: optional string or null`

      The project's type: "template" or "design_system".

  - `DesignProjectSharingUpdated object`

    A Claude Design project's link-sharing settings were changed — who the project's link works for, and what people opening it through the link may do. Access granted to individual members is reported separately (see design_project_member_added).

    - `type: optional "design_project_sharing_updated"`

      default: design_project_sharing_updated

    - `actor: APIActor or UserActor or UnauthenticatedUserActor or 9 more`

      - `APIActor object`

        - `type: optional "api_actor"`

          default: api_actor

        - `api_key_id: string`

        - `ip_address: string`

        - `user_agent: string`

      - `UserActor object`

        - `type: optional "user_actor"`

          default: user_actor

        - `email_address: string`

          format: email

        - `ip_address: string`

        - `user_agent: string`

        - `user_id: string`

      - `UnauthenticatedUserActor object`

        - `type: optional "unauthenticated_user_actor"`

          default: unauthenticated_user_actor

        - `ip_address: string`

        - `user_agent: string`

        - `unauthenticated_email_address: optional string or null`

          format: email

      - `AnthropicActor object`

        - `type: optional "anthropic_actor"`

          default: anthropic_actor

        - `email_address: optional string or null`

          format: email

      - `SystemActor object`

        Automated background processing performed by Anthropic systems, acting
        without a user or customer credential.

        - `type: optional "system_actor"`

          default: system_actor

        - `service: optional string or null`

          Name of the automated process that performed the action, when known.

      - `AgentActor object`

        An agent acting under its own identity rather than a user's.

        - `type: optional "agent_actor"`

          default: agent_actor

        - `agent_id: string`

          The agent's ID, such as "cagt_01HX...".

      - `AdminAPIKeyActor object`

        - `type: optional "admin_api_key_actor"`

          default: admin_api_key_actor

        - `admin_api_key_id: string`

        - `ip_address: string`

        - `user_agent: string`

      - `ServiceAccountActor object`

        - `type: optional "service_account_actor"`

          default: service_account_actor

        - `ip_address: string`

        - `service_account_id: string`

        - `user_agent: string`

      - `ScimDirectorySyncActor object`

        - `type: optional "scim_directory_sync_actor"`

          default: scim_directory_sync_actor

        - `directory_id: string`

        - `workos_event_id: string`

        - `idp_connection_type: optional string or null`

      - `FederatedIdentityActor object`

        A federated external workload authenticated via a verified OIDC token.

        Carries the verified issuer, subject, and audience claims from the
        presented JWT.

        - `type: optional "federated_identity_actor"`

          default: federated_identity_actor

        - `issuer: string`

        - `subject: string`

        - `audience: optional array of string`

        - `ip_address: optional string or null`

        - `user_agent: optional string or null`

      - `FederatedActor object`

        An external identity asserted by a trusted provider — a cloud-provider
        gateway or a customer-registered federation issuer — acting without an
        Anthropic-provisioned account or service account.

        - `type: optional "federated_actor"`

          default: federated_actor

        - `provider: Aws or Azure or Gcp or Oidc`

          - `Aws object`

            Asserting party: the AWS account the organization is bound to.

            - `type: optional "aws"`

              default: aws

            - `account_id: string`

            - `signed_principal: string`

              The AWS-signed ARN of the IAM principal that requested the token.

          - `Azure object`

            Asserting party: the Azure subscription the organization is bound to.

            - `type: optional "azure"`

              default: azure

            - `subscription_id: string`

          - `Gcp object`

            Asserting party: the GCP project the organization is bound to.

            - `type: optional "gcp"`

              default: gcp

            - `project_number: string`

          - `Oidc object`

            Asserting party: a customer-registered OIDC federation issuer.

            - `type: optional "oidc"`

              default: oidc

            - `issuer: optional string or null`

              The federation issuer's URL. Null when the presented credential failed verification.

        - `ip_address: optional string or null`

        - `subject: optional string or null`

          The provider's verified identifier for the caller; its form depends on the provider.

        - `user_agent: optional string or null`

      - `AttestedDeviceActor object`

        An attested mobile device authenticated via Apple App Attest.

        - `type: optional "attested_device_actor"`

          default: attested_device_actor

        - `external_client_id: string`

        - `kid_hash: string`

        - `ip_address: optional string or null`

        - `user_agent: optional string or null`

    - `design_project_id: string`

      The Design project whose sharing settings changed, e.g. "design_proj_01HX...".

    - `new_link_permission: string`

      What people opening the project through its link may do after the change: "view", "comment", or "edit".

    - `new_scope: string`

      Who the project link is set to work for after the change: "invited" (only the owner and individually invited members) or "org" (anyone in the project's organization, where the organization's own sharing settings allow org-wide visibility). This records the project's stored setting as changed by the actor; organization-level settings can further restrict who the link actually admits, and changes to those settings are not project events. Projects created before link sharing was restricted may also report a legacy "public" value.

    - `id: optional string`

      Unique identifier for the activity e.g. 'activity_abcd1234'

    - `created_at: optional string`

      When this activity occurred.

      format: date-time

    - `organization_id: optional string or null`

      Organization ID this activity is associated with

    - `organization_uuid: optional string or null`

      Organization UUID where the activity occurred. Null when the activity is not tied to an organization (for example, login and logout events or calls to the Compliance API).

    - `previous_link_permission: optional string or null`

      What people opening the project through its link could do before the change.

    - `previous_scope: optional string or null`

      Who the project link was set to work for before the change — the stored setting, with the same organization-level caveat as new_scope. May include the legacy "public" value.

    - `project_type: optional string or null`

      The project's type: "project", "template", or "design_system".

  - `DesignProjectStatementAccepted object`

    A member at a HIPAA organization chose to move Claude Design projects to claude.ai artifacts after being shown a statement about the move.

    - `type: optional "design_project_statement_accepted"`

      default: design_project_statement_accepted

    - `action: "move" or "unspecified"`

      What the member chose to do.

      - `"move"`

      - `"unspecified"`

    - `actor: APIActor or UserActor or UnauthenticatedUserActor or 9 more`

      - `APIActor object`

        - `type: optional "api_actor"`

          default: api_actor

        - `api_key_id: string`

        - `ip_address: string`

        - `user_agent: string`

      - `UserActor object`

        - `type: optional "user_actor"`

          default: user_actor

        - `email_address: string`

          format: email

        - `ip_address: string`

        - `user_agent: string`

        - `user_id: string`

      - `UnauthenticatedUserActor object`

        - `type: optional "unauthenticated_user_actor"`

          default: unauthenticated_user_actor

        - `ip_address: string`

        - `user_agent: string`

        - `unauthenticated_email_address: optional string or null`

          format: email

      - `AnthropicActor object`

        - `type: optional "anthropic_actor"`

          default: anthropic_actor

        - `email_address: optional string or null`

          format: email

      - `SystemActor object`

        Automated background processing performed by Anthropic systems, acting
        without a user or customer credential.

        - `type: optional "system_actor"`

          default: system_actor

        - `service: optional string or null`

          Name of the automated process that performed the action, when known.

      - `AgentActor object`

        An agent acting under its own identity rather than a user's.

        - `type: optional "agent_actor"`

          default: agent_actor

        - `agent_id: string`

          The agent's ID, such as "cagt_01HX...".

      - `AdminAPIKeyActor object`

        - `type: optional "admin_api_key_actor"`

          default: admin_api_key_actor

        - `admin_api_key_id: string`

        - `ip_address: string`

        - `user_agent: string`

      - `ServiceAccountActor object`

        - `type: optional "service_account_actor"`

          default: service_account_actor

        - `ip_address: string`

        - `service_account_id: string`

        - `user_agent: string`

      - `ScimDirectorySyncActor object`

        - `type: optional "scim_directory_sync_actor"`

          default: scim_directory_sync_actor

        - `directory_id: string`

        - `workos_event_id: string`

        - `idp_connection_type: optional string or null`

      - `FederatedIdentityActor object`

        A federated external workload authenticated via a verified OIDC token.

        Carries the verified issuer, subject, and audience claims from the
        presented JWT.

        - `type: optional "federated_identity_actor"`

          default: federated_identity_actor

        - `issuer: string`

        - `subject: string`

        - `audience: optional array of string`

        - `ip_address: optional string or null`

        - `user_agent: optional string or null`

      - `FederatedActor object`

        An external identity asserted by a trusted provider — a cloud-provider
        gateway or a customer-registered federation issuer — acting without an
        Anthropic-provisioned account or service account.

        - `type: optional "federated_actor"`

          default: federated_actor

        - `provider: Aws or Azure or Gcp or Oidc`

          - `Aws object`

            Asserting party: the AWS account the organization is bound to.

            - `type: optional "aws"`

              default: aws

            - `account_id: string`

            - `signed_principal: string`

              The AWS-signed ARN of the IAM principal that requested the token.

          - `Azure object`

            Asserting party: the Azure subscription the organization is bound to.

            - `type: optional "azure"`

              default: azure

            - `subscription_id: string`

          - `Gcp object`

            Asserting party: the GCP project the organization is bound to.

            - `type: optional "gcp"`

              default: gcp

            - `project_number: string`

          - `Oidc object`

            Asserting party: a customer-registered OIDC federation issuer.

            - `type: optional "oidc"`

              default: oidc

            - `issuer: optional string or null`

              The federation issuer's URL. Null when the presented credential failed verification.

        - `ip_address: optional string or null`

        - `subject: optional string or null`

          The provider's verified identifier for the caller; its form depends on the provider.

        - `user_agent: optional string or null`

      - `AttestedDeviceActor object`

        An attested mobile device authenticated via Apple App Attest.

        - `type: optional "attested_device_actor"`

          default: attested_device_actor

        - `external_client_id: string`

        - `kid_hash: string`

        - `ip_address: optional string or null`

        - `user_agent: optional string or null`

    - `statement_id: string`

      Which statement it was, e.g. "one-2026-11". New wording gets a new value.

    - `id: optional string`

      Unique identifier for the activity e.g. 'activity_abcd1234'

    - `created_at: optional string`

      When this activity occurred.

      format: date-time

    - `design_project_id: optional string or null`

      The project, where the member moved one project, e.g. "design_proj_01HX...". Absent otherwise.

    - `design_systems_migration_id: optional string or null`

      The migration the member started or joined, as named by its design_systems_migration_started activity, e.g. "dsmg_01HX...". A migration that never began has no such activity. Absent otherwise.

    - `organization_id: optional string or null`

      Organization ID this activity is associated with

    - `organization_uuid: optional string or null`

      Organization UUID where the activity occurred. Null when the activity is not tied to an organization (for example, login and logout events or calls to the Compliance API).

    - `project_count: optional number or null`

      How many projects were on the migration's list when the member made that choice. Their page may have shown more. Absent where there was no list.

  - `DesignProjectUnpublished object`

    A Claude Design template or design system was unpublished, removing it from its organization's shared gallery.

    - `type: optional "design_project_unpublished"`

      default: design_project_unpublished

    - `actor: APIActor or UserActor or UnauthenticatedUserActor or 9 more`

      - `APIActor object`

        - `type: optional "api_actor"`

          default: api_actor

        - `api_key_id: string`

        - `ip_address: string`

        - `user_agent: string`

      - `UserActor object`

        - `type: optional "user_actor"`

          default: user_actor

        - `email_address: string`

          format: email

        - `ip_address: string`

        - `user_agent: string`

        - `user_id: string`

      - `UnauthenticatedUserActor object`

        - `type: optional "unauthenticated_user_actor"`

          default: unauthenticated_user_actor

        - `ip_address: string`

        - `user_agent: string`

        - `unauthenticated_email_address: optional string or null`

          format: email

      - `AnthropicActor object`

        - `type: optional "anthropic_actor"`

          default: anthropic_actor

        - `email_address: optional string or null`

          format: email

      - `SystemActor object`

        Automated background processing performed by Anthropic systems, acting
        without a user or customer credential.

        - `type: optional "system_actor"`

          default: system_actor

        - `service: optional string or null`

          Name of the automated process that performed the action, when known.

      - `AgentActor object`

        An agent acting under its own identity rather than a user's.

        - `type: optional "agent_actor"`

          default: agent_actor

        - `agent_id: string`

          The agent's ID, such as "cagt_01HX...".

      - `AdminAPIKeyActor object`

        - `type: optional "admin_api_key_actor"`

          default: admin_api_key_actor

        - `admin_api_key_id: string`

        - `ip_address: string`

        - `user_agent: string`

      - `ServiceAccountActor object`

        - `type: optional "service_account_actor"`

          default: service_account_actor

        - `ip_address: string`

        - `service_account_id: string`

        - `user_agent: string`

      - `ScimDirectorySyncActor object`

        - `type: optional "scim_directory_sync_actor"`

          default: scim_directory_sync_actor

        - `directory_id: string`

        - `workos_event_id: string`

        - `idp_connection_type: optional string or null`

      - `FederatedIdentityActor object`

        A federated external workload authenticated via a verified OIDC token.

        Carries the verified issuer, subject, and audience claims from the
        presented JWT.

        - `type: optional "federated_identity_actor"`

          default: federated_identity_actor

        - `issuer: string`

        - `subject: string`

        - `audience: optional array of string`

        - `ip_address: optional string or null`

        - `user_agent: optional string or null`

      - `FederatedActor object`

        An external identity asserted by a trusted provider — a cloud-provider
        gateway or a customer-registered federation issuer — acting without an
        Anthropic-provisioned account or service account.

        - `type: optional "federated_actor"`

          default: federated_actor

        - `provider: Aws or Azure or Gcp or Oidc`

          - `Aws object`

            Asserting party: the AWS account the organization is bound to.

            - `type: optional "aws"`

              default: aws

            - `account_id: string`

            - `signed_principal: string`

              The AWS-signed ARN of the IAM principal that requested the token.

          - `Azure object`

            Asserting party: the Azure subscription the organization is bound to.

            - `type: optional "azure"`

              default: azure

            - `subscription_id: string`

          - `Gcp object`

            Asserting party: the GCP project the organization is bound to.

            - `type: optional "gcp"`

              default: gcp

            - `project_number: string`

          - `Oidc object`

            Asserting party: a customer-registered OIDC federation issuer.

            - `type: optional "oidc"`

              default: oidc

            - `issuer: optional string or null`

              The federation issuer's URL. Null when the presented credential failed verification.

        - `ip_address: optional string or null`

        - `subject: optional string or null`

          The provider's verified identifier for the caller; its form depends on the provider.

        - `user_agent: optional string or null`

      - `AttestedDeviceActor object`

        An attested mobile device authenticated via Apple App Attest.

        - `type: optional "attested_device_actor"`

          default: attested_device_actor

        - `external_client_id: string`

        - `kid_hash: string`

        - `ip_address: optional string or null`

        - `user_agent: optional string or null`

    - `design_project_id: string`

      The Design project that was unpublished, e.g. "design_proj_01HX...".

    - `id: optional string`

      Unique identifier for the activity e.g. 'activity_abcd1234'

    - `created_at: optional string`

      When this activity occurred.

      format: date-time

    - `organization_id: optional string or null`

      Organization ID this activity is associated with

    - `organization_uuid: optional string or null`

      Organization UUID where the activity occurred. Null when the activity is not tied to an organization (for example, login and logout events or calls to the Compliance API).

    - `project_type: optional string or null`

      The project's type: "template" or "design_system".

  - `DesignProjectUpdated object`

    A Claude Design project's metadata was updated.

    - `type: optional "design_project_updated"`

      default: design_project_updated

    - `actor: APIActor or UserActor or UnauthenticatedUserActor or 9 more`

      - `APIActor object`

        - `type: optional "api_actor"`

          default: api_actor

        - `api_key_id: string`

        - `ip_address: string`

        - `user_agent: string`

      - `UserActor object`

        - `type: optional "user_actor"`

          default: user_actor

        - `email_address: string`

          format: email

        - `ip_address: string`

        - `user_agent: string`

        - `user_id: string`

      - `UnauthenticatedUserActor object`

        - `type: optional "unauthenticated_user_actor"`

          default: unauthenticated_user_actor

        - `ip_address: string`

        - `user_agent: string`

        - `unauthenticated_email_address: optional string or null`

          format: email

      - `AnthropicActor object`

        - `type: optional "anthropic_actor"`

          default: anthropic_actor

        - `email_address: optional string or null`

          format: email

      - `SystemActor object`

        Automated background processing performed by Anthropic systems, acting
        without a user or customer credential.

        - `type: optional "system_actor"`

          default: system_actor

        - `service: optional string or null`

          Name of the automated process that performed the action, when known.

      - `AgentActor object`

        An agent acting under its own identity rather than a user's.

        - `type: optional "agent_actor"`

          default: agent_actor

        - `agent_id: string`

          The agent's ID, such as "cagt_01HX...".

      - `AdminAPIKeyActor object`

        - `type: optional "admin_api_key_actor"`

          default: admin_api_key_actor

        - `admin_api_key_id: string`

        - `ip_address: string`

        - `user_agent: string`

      - `ServiceAccountActor object`

        - `type: optional "service_account_actor"`

          default: service_account_actor

        - `ip_address: string`

        - `service_account_id: string`

        - `user_agent: string`

      - `ScimDirectorySyncActor object`

        - `type: optional "scim_directory_sync_actor"`

          default: scim_directory_sync_actor

        - `directory_id: string`

        - `workos_event_id: string`

        - `idp_connection_type: optional string or null`

      - `FederatedIdentityActor object`

        A federated external workload authenticated via a verified OIDC token.

        Carries the verified issuer, subject, and audience claims from the
        presented JWT.

        - `type: optional "federated_identity_actor"`

          default: federated_identity_actor

        - `issuer: string`

        - `subject: string`

        - `audience: optional array of string`

        - `ip_address: optional string or null`

        - `user_agent: optional string or null`

      - `FederatedActor object`

        An external identity asserted by a trusted provider — a cloud-provider
        gateway or a customer-registered federation issuer — acting without an
        Anthropic-provisioned account or service account.

        - `type: optional "federated_actor"`

          default: federated_actor

        - `provider: Aws or Azure or Gcp or Oidc`

          - `Aws object`

            Asserting party: the AWS account the organization is bound to.

            - `type: optional "aws"`

              default: aws

            - `account_id: string`

            - `signed_principal: string`

              The AWS-signed ARN of the IAM principal that requested the token.

          - `Azure object`

            Asserting party: the Azure subscription the organization is bound to.

            - `type: optional "azure"`

              default: azure

            - `subscription_id: string`

          - `Gcp object`

            Asserting party: the GCP project the organization is bound to.

            - `type: optional "gcp"`

              default: gcp

            - `project_number: string`

          - `Oidc object`

            Asserting party: a customer-registered OIDC federation issuer.

            - `type: optional "oidc"`

              default: oidc

            - `issuer: optional string or null`

              The federation issuer's URL. Null when the presented credential failed verification.

        - `ip_address: optional string or null`

        - `subject: optional string or null`

          The provider's verified identifier for the caller; its form depends on the provider.

        - `user_agent: optional string or null`

      - `AttestedDeviceActor object`

        An attested mobile device authenticated via Apple App Attest.

        - `type: optional "attested_device_actor"`

          default: attested_device_actor

        - `external_client_id: string`

        - `kid_hash: string`

        - `ip_address: optional string or null`

        - `user_agent: optional string or null`

    - `design_project_id: string`

      The Design project that was updated, e.g. "design_proj_01HX...".

    - `id: optional string`

      Unique identifier for the activity e.g. 'activity_abcd1234'

    - `created_at: optional string`

      When this activity occurred.

      format: date-time

    - `organization_id: optional string or null`

      Organization ID this activity is associated with

    - `organization_uuid: optional string or null`

      Organization UUID where the activity occurred. Null when the activity is not tied to an organization (for example, login and logout events or calls to the Compliance API).

    - `project_type: optional string or null`

      The project's type after the update: "project", "template", or "design_system". Present only when the update changed it.

    - `updated_fields: optional array of string`

      Names of the fields changed by this update, e.g. "name", "description", "project_type", "design_systems".

  - `DesignProjectVersionRestored object`

    A Claude Design project's working tree was rolled back to a previously saved version, replacing its current files with that version's files.

    - `type: optional "design_project_version_restored"`

      default: design_project_version_restored

    - `actor: APIActor or UserActor or UnauthenticatedUserActor or 9 more`

      - `APIActor object`

        - `type: optional "api_actor"`

          default: api_actor

        - `api_key_id: string`

        - `ip_address: string`

        - `user_agent: string`

      - `UserActor object`

        - `type: optional "user_actor"`

          default: user_actor

        - `email_address: string`

          format: email

        - `ip_address: string`

        - `user_agent: string`

        - `user_id: string`

      - `UnauthenticatedUserActor object`

        - `type: optional "unauthenticated_user_actor"`

          default: unauthenticated_user_actor

        - `ip_address: string`

        - `user_agent: string`

        - `unauthenticated_email_address: optional string or null`

          format: email

      - `AnthropicActor object`

        - `type: optional "anthropic_actor"`

          default: anthropic_actor

        - `email_address: optional string or null`

          format: email

      - `SystemActor object`

        Automated background processing performed by Anthropic systems, acting
        without a user or customer credential.

        - `type: optional "system_actor"`

          default: system_actor

        - `service: optional string or null`

          Name of the automated process that performed the action, when known.

      - `AgentActor object`

        An agent acting under its own identity rather than a user's.

        - `type: optional "agent_actor"`

          default: agent_actor

        - `agent_id: string`

          The agent's ID, such as "cagt_01HX...".

      - `AdminAPIKeyActor object`

        - `type: optional "admin_api_key_actor"`

          default: admin_api_key_actor

        - `admin_api_key_id: string`

        - `ip_address: string`

        - `user_agent: string`

      - `ServiceAccountActor object`

        - `type: optional "service_account_actor"`

          default: service_account_actor

        - `ip_address: string`

        - `service_account_id: string`

        - `user_agent: string`

      - `ScimDirectorySyncActor object`

        - `type: optional "scim_directory_sync_actor"`

          default: scim_directory_sync_actor

        - `directory_id: string`

        - `workos_event_id: string`

        - `idp_connection_type: optional string or null`

      - `FederatedIdentityActor object`

        A federated external workload authenticated via a verified OIDC token.

        Carries the verified issuer, subject, and audience claims from the
        presented JWT.

        - `type: optional "federated_identity_actor"`

          default: federated_identity_actor

        - `issuer: string`

        - `subject: string`

        - `audience: optional array of string`

        - `ip_address: optional string or null`

        - `user_agent: optional string or null`

      - `FederatedActor object`

        An external identity asserted by a trusted provider — a cloud-provider
        gateway or a customer-registered federation issuer — acting without an
        Anthropic-provisioned account or service account.

        - `type: optional "federated_actor"`

          default: federated_actor

        - `provider: Aws or Azure or Gcp or Oidc`

          - `Aws object`

            Asserting party: the AWS account the organization is bound to.

            - `type: optional "aws"`

              default: aws

            - `account_id: string`

            - `signed_principal: string`

              The AWS-signed ARN of the IAM principal that requested the token.

          - `Azure object`

            Asserting party: the Azure subscription the organization is bound to.

            - `type: optional "azure"`

              default: azure

            - `subscription_id: string`

          - `Gcp object`

            Asserting party: the GCP project the organization is bound to.

            - `type: optional "gcp"`

              default: gcp

            - `project_number: string`

          - `Oidc object`

            Asserting party: a customer-registered OIDC federation issuer.

            - `type: optional "oidc"`

              default: oidc

            - `issuer: optional string or null`

              The federation issuer's URL. Null when the presented credential failed verification.

        - `ip_address: optional string or null`

        - `subject: optional string or null`

          The provider's verified identifier for the caller; its form depends on the provider.

        - `user_agent: optional string or null`

      - `AttestedDeviceActor object`

        An attested mobile device authenticated via Apple App Attest.

        - `type: optional "attested_device_actor"`

          default: attested_device_actor

        - `external_client_id: string`

        - `kid_hash: string`

        - `ip_address: optional string or null`

        - `user_agent: optional string or null`

    - `design_project_id: string`

      The Design project that was restored, e.g. "design_proj_01HX...".

    - `id: optional string`

      Unique identifier for the activity e.g. 'activity_abcd1234'

    - `created_at: optional string`

      When this activity occurred.

      format: date-time

    - `organization_id: optional string or null`

      Organization ID this activity is associated with

    - `organization_uuid: optional string or null`

      Organization UUID where the activity occurred. Null when the activity is not tied to an organization (for example, login and logout events or calls to the Compliance API).

    - `project_type: optional string or null`

      The project's type: "project", "template", or "design_system".

  - `DesignProjectViewed object`

    A Claude Design project's content was read. The surface field records which kind of read — a project open, a full-content read, a single-file read, a saved-version read, or an export request. The actor is the reader.

    This activity type is retired: project content reads are no longer
    recorded. Events of this type may still appear in feeds for reads that
    occurred while it was active.

    - `type: optional "design_project_viewed"`

      default: design_project_viewed

    - `actor: APIActor or UserActor or UnauthenticatedUserActor or 9 more`

      - `APIActor object`

        - `type: optional "api_actor"`

          default: api_actor

        - `api_key_id: string`

        - `ip_address: string`

        - `user_agent: string`

      - `UserActor object`

        - `type: optional "user_actor"`

          default: user_actor

        - `email_address: string`

          format: email

        - `ip_address: string`

        - `user_agent: string`

        - `user_id: string`

      - `UnauthenticatedUserActor object`

        - `type: optional "unauthenticated_user_actor"`

          default: unauthenticated_user_actor

        - `ip_address: string`

        - `user_agent: string`

        - `unauthenticated_email_address: optional string or null`

          format: email

      - `AnthropicActor object`

        - `type: optional "anthropic_actor"`

          default: anthropic_actor

        - `email_address: optional string or null`

          format: email

      - `SystemActor object`

        Automated background processing performed by Anthropic systems, acting
        without a user or customer credential.

        - `type: optional "system_actor"`

          default: system_actor

        - `service: optional string or null`

          Name of the automated process that performed the action, when known.

      - `AgentActor object`

        An agent acting under its own identity rather than a user's.

        - `type: optional "agent_actor"`

          default: agent_actor

        - `agent_id: string`

          The agent's ID, such as "cagt_01HX...".

      - `AdminAPIKeyActor object`

        - `type: optional "admin_api_key_actor"`

          default: admin_api_key_actor

        - `admin_api_key_id: string`

        - `ip_address: string`

        - `user_agent: string`

      - `ServiceAccountActor object`

        - `type: optional "service_account_actor"`

          default: service_account_actor

        - `ip_address: string`

        - `service_account_id: string`

        - `user_agent: string`

      - `ScimDirectorySyncActor object`

        - `type: optional "scim_directory_sync_actor"`

          default: scim_directory_sync_actor

        - `directory_id: string`

        - `workos_event_id: string`

        - `idp_connection_type: optional string or null`

      - `FederatedIdentityActor object`

        A federated external workload authenticated via a verified OIDC token.

        Carries the verified issuer, subject, and audience claims from the
        presented JWT.

        - `type: optional "federated_identity_actor"`

          default: federated_identity_actor

        - `issuer: string`

        - `subject: string`

        - `audience: optional array of string`

        - `ip_address: optional string or null`

        - `user_agent: optional string or null`

      - `FederatedActor object`

        An external identity asserted by a trusted provider — a cloud-provider
        gateway or a customer-registered federation issuer — acting without an
        Anthropic-provisioned account or service account.

        - `type: optional "federated_actor"`

          default: federated_actor

        - `provider: Aws or Azure or Gcp or Oidc`

          - `Aws object`

            Asserting party: the AWS account the organization is bound to.

            - `type: optional "aws"`

              default: aws

            - `account_id: string`

            - `signed_principal: string`

              The AWS-signed ARN of the IAM principal that requested the token.

          - `Azure object`

            Asserting party: the Azure subscription the organization is bound to.

            - `type: optional "azure"`

              default: azure

            - `subscription_id: string`

          - `Gcp object`

            Asserting party: the GCP project the organization is bound to.

            - `type: optional "gcp"`

              default: gcp

            - `project_number: string`

          - `Oidc object`

            Asserting party: a customer-registered OIDC federation issuer.

            - `type: optional "oidc"`

              default: oidc

            - `issuer: optional string or null`

              The federation issuer's URL. Null when the presented credential failed verification.

        - `ip_address: optional string or null`

        - `subject: optional string or null`

          The provider's verified identifier for the caller; its form depends on the provider.

        - `user_agent: optional string or null`

      - `AttestedDeviceActor object`

        An attested mobile device authenticated via Apple App Attest.

        - `type: optional "attested_device_actor"`

          default: attested_device_actor

        - `external_client_id: string`

        - `kid_hash: string`

        - `ip_address: optional string or null`

        - `user_agent: optional string or null`

    - `design_project_id: string`

      The Design project whose content was read, e.g. "design_proj_01HX...".

    - `surface: string`

      Which read surface recorded this open: "project" (the project was opened), "project_data" (the project's full contents were read or made readable — either a direct data read, which also includes the project's conversations when the reader's access extends to them, or a render-token request, which exposes the project's files for the token's lifetime; the two share this value and are not distinguished), "file" (one of the project's files was read), "version" (a saved version of the project's files, including their contents, was read — version-history browsing that lists names without contents is not recorded), or "export" (an authenticated export of the project's contents was requested).

    - `id: optional string`

      Unique identifier for the activity e.g. 'activity_abcd1234'

    - `access_via: optional string or null`

      How the viewer was authorized to open the project: "owner" (the project's owner), "member_grant" (an individually invited member), "org_link" (org-wide link sharing), "trusted_service" (an authorized agent), or "design_system_reference" (an indirect read of a design system through a project that uses it).

    - `created_at: optional string`

      When this activity occurred.

      format: date-time

    - `organization_id: optional string or null`

      Organization ID this activity is associated with

    - `organization_uuid: optional string or null`

      Organization UUID where the activity occurred. Null when the activity is not tied to an organization (for example, login and logout events or calls to the Compliance API).

    - `project_type: optional string or null`

      The project's type: "project", "template", or "design_system".

  - `DesignSystemsMigrationStarted object`

    A member started a migration run that publishes Claude Design projects, of the types listed in project_types, as claude.ai artifacts.

    - `type: optional "design_systems_migration_started"`

      default: design_systems_migration_started

    - `actor: APIActor or UserActor or UnauthenticatedUserActor or 9 more`

      - `APIActor object`

        - `type: optional "api_actor"`

          default: api_actor

        - `api_key_id: string`

        - `ip_address: string`

        - `user_agent: string`

      - `UserActor object`

        - `type: optional "user_actor"`

          default: user_actor

        - `email_address: string`

          format: email

        - `ip_address: string`

        - `user_agent: string`

        - `user_id: string`

      - `UnauthenticatedUserActor object`

        - `type: optional "unauthenticated_user_actor"`

          default: unauthenticated_user_actor

        - `ip_address: string`

        - `user_agent: string`

        - `unauthenticated_email_address: optional string or null`

          format: email

      - `AnthropicActor object`

        - `type: optional "anthropic_actor"`

          default: anthropic_actor

        - `email_address: optional string or null`

          format: email

      - `SystemActor object`

        Automated background processing performed by Anthropic systems, acting
        without a user or customer credential.

        - `type: optional "system_actor"`

          default: system_actor

        - `service: optional string or null`

          Name of the automated process that performed the action, when known.

      - `AgentActor object`

        An agent acting under its own identity rather than a user's.

        - `type: optional "agent_actor"`

          default: agent_actor

        - `agent_id: string`

          The agent's ID, such as "cagt_01HX...".

      - `AdminAPIKeyActor object`

        - `type: optional "admin_api_key_actor"`

          default: admin_api_key_actor

        - `admin_api_key_id: string`

        - `ip_address: string`

        - `user_agent: string`

      - `ServiceAccountActor object`

        - `type: optional "service_account_actor"`

          default: service_account_actor

        - `ip_address: string`

        - `service_account_id: string`

        - `user_agent: string`

      - `ScimDirectorySyncActor object`

        - `type: optional "scim_directory_sync_actor"`

          default: scim_directory_sync_actor

        - `directory_id: string`

        - `workos_event_id: string`

        - `idp_connection_type: optional string or null`

      - `FederatedIdentityActor object`

        A federated external workload authenticated via a verified OIDC token.

        Carries the verified issuer, subject, and audience claims from the
        presented JWT.

        - `type: optional "federated_identity_actor"`

          default: federated_identity_actor

        - `issuer: string`

        - `subject: string`

        - `audience: optional array of string`

        - `ip_address: optional string or null`

        - `user_agent: optional string or null`

      - `FederatedActor object`

        An external identity asserted by a trusted provider — a cloud-provider
        gateway or a customer-registered federation issuer — acting without an
        Anthropic-provisioned account or service account.

        - `type: optional "federated_actor"`

          default: federated_actor

        - `provider: Aws or Azure or Gcp or Oidc`

          - `Aws object`

            Asserting party: the AWS account the organization is bound to.

            - `type: optional "aws"`

              default: aws

            - `account_id: string`

            - `signed_principal: string`

              The AWS-signed ARN of the IAM principal that requested the token.

          - `Azure object`

            Asserting party: the Azure subscription the organization is bound to.

            - `type: optional "azure"`

              default: azure

            - `subscription_id: string`

          - `Gcp object`

            Asserting party: the GCP project the organization is bound to.

            - `type: optional "gcp"`

              default: gcp

            - `project_number: string`

          - `Oidc object`

            Asserting party: a customer-registered OIDC federation issuer.

            - `type: optional "oidc"`

              default: oidc

            - `issuer: optional string or null`

              The federation issuer's URL. Null when the presented credential failed verification.

        - `ip_address: optional string or null`

        - `subject: optional string or null`

          The provider's verified identifier for the caller; its form depends on the provider.

        - `user_agent: optional string or null`

      - `AttestedDeviceActor object`

        An attested mobile device authenticated via Apple App Attest.

        - `type: optional "attested_device_actor"`

          default: attested_device_actor

        - `external_client_id: string`

        - `kid_hash: string`

        - `ip_address: optional string or null`

        - `user_agent: optional string or null`

    - `design_systems_migration_id: string`

      The migration that was started, e.g. "dsmg_01HX...". Each design_project_artifact_published activity the migration causes carries the same value.

    - `id: optional string`

      Unique identifier for the activity e.g. 'activity_abcd1234'

    - `created_at: optional string`

      When this activity occurred.

      format: date-time

    - `omits_unsupported_files: optional boolean or null`

      True when the member who started a migration of the whole organization chose to publish projects without the files a claude.ai artifact cannot hold, where those files were all that kept a project from being published whole. Otherwise absent, including on activities recorded before this field existed. A migration can leave files out in other ways that this field does not record.

    - `organization_id: optional string or null`

      Organization ID this activity is associated with

    - `organization_uuid: optional string or null`

      Organization UUID where the activity occurred. Null when the activity is not tied to an organization (for example, login and logout events or calls to the Compliance API).

    - `project_types: optional array of string`

      The types of Claude Design project the migration covers: any of "design_system", "template" and "project". Empty on activities recorded before this field existed.

  - `DesignSystemsMigrationStopRequested object`

    A member asked to stop a migration of Claude Design projects to claude.ai artifacts before it ended: from then on the migration starts publishing no further projects and does not interrupt any it is already publishing. Only an accepted request is recorded, and at most one for each migration.

    - `type: optional "design_systems_migration_stop_requested"`

      default: design_systems_migration_stop_requested

    - `actor: APIActor or UserActor or UnauthenticatedUserActor or 9 more`

      - `APIActor object`

        - `type: optional "api_actor"`

          default: api_actor

        - `api_key_id: string`

        - `ip_address: string`

        - `user_agent: string`

      - `UserActor object`

        - `type: optional "user_actor"`

          default: user_actor

        - `email_address: string`

          format: email

        - `ip_address: string`

        - `user_agent: string`

        - `user_id: string`

      - `UnauthenticatedUserActor object`

        - `type: optional "unauthenticated_user_actor"`

          default: unauthenticated_user_actor

        - `ip_address: string`

        - `user_agent: string`

        - `unauthenticated_email_address: optional string or null`

          format: email

      - `AnthropicActor object`

        - `type: optional "anthropic_actor"`

          default: anthropic_actor

        - `email_address: optional string or null`

          format: email

      - `SystemActor object`

        Automated background processing performed by Anthropic systems, acting
        without a user or customer credential.

        - `type: optional "system_actor"`

          default: system_actor

        - `service: optional string or null`

          Name of the automated process that performed the action, when known.

      - `AgentActor object`

        An agent acting under its own identity rather than a user's.

        - `type: optional "agent_actor"`

          default: agent_actor

        - `agent_id: string`

          The agent's ID, such as "cagt_01HX...".

      - `AdminAPIKeyActor object`

        - `type: optional "admin_api_key_actor"`

          default: admin_api_key_actor

        - `admin_api_key_id: string`

        - `ip_address: string`

        - `user_agent: string`

      - `ServiceAccountActor object`

        - `type: optional "service_account_actor"`

          default: service_account_actor

        - `ip_address: string`

        - `service_account_id: string`

        - `user_agent: string`

      - `ScimDirectorySyncActor object`

        - `type: optional "scim_directory_sync_actor"`

          default: scim_directory_sync_actor

        - `directory_id: string`

        - `workos_event_id: string`

        - `idp_connection_type: optional string or null`

      - `FederatedIdentityActor object`

        A federated external workload authenticated via a verified OIDC token.

        Carries the verified issuer, subject, and audience claims from the
        presented JWT.

        - `type: optional "federated_identity_actor"`

          default: federated_identity_actor

        - `issuer: string`

        - `subject: string`

        - `audience: optional array of string`

        - `ip_address: optional string or null`

        - `user_agent: optional string or null`

      - `FederatedActor object`

        An external identity asserted by a trusted provider — a cloud-provider
        gateway or a customer-registered federation issuer — acting without an
        Anthropic-provisioned account or service account.

        - `type: optional "federated_actor"`

          default: federated_actor

        - `provider: Aws or Azure or Gcp or Oidc`

          - `Aws object`

            Asserting party: the AWS account the organization is bound to.

            - `type: optional "aws"`

              default: aws

            - `account_id: string`

            - `signed_principal: string`

              The AWS-signed ARN of the IAM principal that requested the token.

          - `Azure object`

            Asserting party: the Azure subscription the organization is bound to.

            - `type: optional "azure"`

              default: azure

            - `subscription_id: string`

          - `Gcp object`

            Asserting party: the GCP project the organization is bound to.

            - `type: optional "gcp"`

              default: gcp

            - `project_number: string`

          - `Oidc object`

            Asserting party: a customer-registered OIDC federation issuer.

            - `type: optional "oidc"`

              default: oidc

            - `issuer: optional string or null`

              The federation issuer's URL. Null when the presented credential failed verification.

        - `ip_address: optional string or null`

        - `subject: optional string or null`

          The provider's verified identifier for the caller; its form depends on the provider.

        - `user_agent: optional string or null`

      - `AttestedDeviceActor object`

        An attested mobile device authenticated via Apple App Attest.

        - `type: optional "attested_device_actor"`

          default: attested_device_actor

        - `external_client_id: string`

        - `kid_hash: string`

        - `ip_address: optional string or null`

        - `user_agent: optional string or null`

    - `design_systems_migration_id: string`

      The migration that the member asked to stop, as named by its design_systems_migration_started activity, e.g. "dsmg_01HX...".

    - `id: optional string`

      Unique identifier for the activity e.g. 'activity_abcd1234'

    - `created_at: optional string`

      When this activity occurred.

      format: date-time

    - `organization_id: optional string or null`

      Organization ID this activity is associated with

    - `organization_uuid: optional string or null`

      Organization UUID where the activity occurred. Null when the activity is not tied to an organization (for example, login and logout events or calls to the Compliance API).

  - `DesktopExtensionAllowlisted object`

    A desktop extension was added to an org's allowlist.

    - `type: optional "desktop_extension_allowlisted"`

      default: desktop_extension_allowlisted

    - `actor: APIActor or UserActor or UnauthenticatedUserActor or 9 more`

      - `APIActor object`

        - `type: optional "api_actor"`

          default: api_actor

        - `api_key_id: string`

        - `ip_address: string`

        - `user_agent: string`

      - `UserActor object`

        - `type: optional "user_actor"`

          default: user_actor

        - `email_address: string`

          format: email

        - `ip_address: string`

        - `user_agent: string`

        - `user_id: string`

      - `UnauthenticatedUserActor object`

        - `type: optional "unauthenticated_user_actor"`

          default: unauthenticated_user_actor

        - `ip_address: string`

        - `user_agent: string`

        - `unauthenticated_email_address: optional string or null`

          format: email

      - `AnthropicActor object`

        - `type: optional "anthropic_actor"`

          default: anthropic_actor

        - `email_address: optional string or null`

          format: email

      - `SystemActor object`

        Automated background processing performed by Anthropic systems, acting
        without a user or customer credential.

        - `type: optional "system_actor"`

          default: system_actor

        - `service: optional string or null`

          Name of the automated process that performed the action, when known.

      - `AgentActor object`

        An agent acting under its own identity rather than a user's.

        - `type: optional "agent_actor"`

          default: agent_actor

        - `agent_id: string`

          The agent's ID, such as "cagt_01HX...".

      - `AdminAPIKeyActor object`

        - `type: optional "admin_api_key_actor"`

          default: admin_api_key_actor

        - `admin_api_key_id: string`

        - `ip_address: string`

        - `user_agent: string`

      - `ServiceAccountActor object`

        - `type: optional "service_account_actor"`

          default: service_account_actor

        - `ip_address: string`

        - `service_account_id: string`

        - `user_agent: string`

      - `ScimDirectorySyncActor object`

        - `type: optional "scim_directory_sync_actor"`

          default: scim_directory_sync_actor

        - `directory_id: string`

        - `workos_event_id: string`

        - `idp_connection_type: optional string or null`

      - `FederatedIdentityActor object`

        A federated external workload authenticated via a verified OIDC token.

        Carries the verified issuer, subject, and audience claims from the
        presented JWT.

        - `type: optional "federated_identity_actor"`

          default: federated_identity_actor

        - `issuer: string`

        - `subject: string`

        - `audience: optional array of string`

        - `ip_address: optional string or null`

        - `user_agent: optional string or null`

      - `FederatedActor object`

        An external identity asserted by a trusted provider — a cloud-provider
        gateway or a customer-registered federation issuer — acting without an
        Anthropic-provisioned account or service account.

        - `type: optional "federated_actor"`

          default: federated_actor

        - `provider: Aws or Azure or Gcp or Oidc`

          - `Aws object`

            Asserting party: the AWS account the organization is bound to.

            - `type: optional "aws"`

              default: aws

            - `account_id: string`

            - `signed_principal: string`

              The AWS-signed ARN of the IAM principal that requested the token.

          - `Azure object`

            Asserting party: the Azure subscription the organization is bound to.

            - `type: optional "azure"`

              default: azure

            - `subscription_id: string`

          - `Gcp object`

            Asserting party: the GCP project the organization is bound to.

            - `type: optional "gcp"`

              default: gcp

            - `project_number: string`

          - `Oidc object`

            Asserting party: a customer-registered OIDC federation issuer.

            - `type: optional "oidc"`

              default: oidc

            - `issuer: optional string or null`

              The federation issuer's URL. Null when the presented credential failed verification.

        - `ip_address: optional string or null`

        - `subject: optional string or null`

          The provider's verified identifier for the caller; its form depends on the provider.

        - `user_agent: optional string or null`

      - `AttestedDeviceActor object`

        An attested mobile device authenticated via Apple App Attest.

        - `type: optional "attested_device_actor"`

          default: attested_device_actor

        - `external_client_id: string`

        - `kid_hash: string`

        - `ip_address: optional string or null`

        - `user_agent: optional string or null`

    - `extension_id: string`

      Allowlisted DXT extension ID

    - `id: optional string`

      Unique identifier for the activity e.g. 'activity_abcd1234'

    - `attestations: optional array of object`

      Legal attestations given with this change, such as "safe_for_phi"; empty when the request carried none.

      - `type: string`

        Attestation type, such as "safe_for_phi" (acceptance of the HIPAA notice shown for the change).

      - `content_hash: string`

        Digest of the legal text that was accepted, identifying its version, as the actor's client reported it (not verified against a known document).

    - `created_at: optional string`

      When this activity occurred.

      format: date-time

    - `organization_id: optional string or null`

      Organization ID this activity is associated with

    - `organization_uuid: optional string or null`

      Organization UUID where the activity occurred. Null when the activity is not tied to an organization (for example, login and logout events or calls to the Compliance API).

  - `DesktopExtensionBlocklisted object`

    A desktop extension was added to the global blocklist.

    - `type: optional "desktop_extension_blocklisted"`

      default: desktop_extension_blocklisted

    - `actor: APIActor or UserActor or UnauthenticatedUserActor or 9 more`

      - `APIActor object`

        - `type: optional "api_actor"`

          default: api_actor

        - `api_key_id: string`

        - `ip_address: string`

        - `user_agent: string`

      - `UserActor object`

        - `type: optional "user_actor"`

          default: user_actor

        - `email_address: string`

          format: email

        - `ip_address: string`

        - `user_agent: string`

        - `user_id: string`

      - `UnauthenticatedUserActor object`

        - `type: optional "unauthenticated_user_actor"`

          default: unauthenticated_user_actor

        - `ip_address: string`

        - `user_agent: string`

        - `unauthenticated_email_address: optional string or null`

          format: email

      - `AnthropicActor object`

        - `type: optional "anthropic_actor"`

          default: anthropic_actor

        - `email_address: optional string or null`

          format: email

      - `SystemActor object`

        Automated background processing performed by Anthropic systems, acting
        without a user or customer credential.

        - `type: optional "system_actor"`

          default: system_actor

        - `service: optional string or null`

          Name of the automated process that performed the action, when known.

      - `AgentActor object`

        An agent acting under its own identity rather than a user's.

        - `type: optional "agent_actor"`

          default: agent_actor

        - `agent_id: string`

          The agent's ID, such as "cagt_01HX...".

      - `AdminAPIKeyActor object`

        - `type: optional "admin_api_key_actor"`

          default: admin_api_key_actor

        - `admin_api_key_id: string`

        - `ip_address: string`

        - `user_agent: string`

      - `ServiceAccountActor object`

        - `type: optional "service_account_actor"`

          default: service_account_actor

        - `ip_address: string`

        - `service_account_id: string`

        - `user_agent: string`

      - `ScimDirectorySyncActor object`

        - `type: optional "scim_directory_sync_actor"`

          default: scim_directory_sync_actor

        - `directory_id: string`

        - `workos_event_id: string`

        - `idp_connection_type: optional string or null`

      - `FederatedIdentityActor object`

        A federated external workload authenticated via a verified OIDC token.

        Carries the verified issuer, subject, and audience claims from the
        presented JWT.

        - `type: optional "federated_identity_actor"`

          default: federated_identity_actor

        - `issuer: string`

        - `subject: string`

        - `audience: optional array of string`

        - `ip_address: optional string or null`

        - `user_agent: optional string or null`

      - `FederatedActor object`

        An external identity asserted by a trusted provider — a cloud-provider
        gateway or a customer-registered federation issuer — acting without an
        Anthropic-provisioned account or service account.

        - `type: optional "federated_actor"`

          default: federated_actor

        - `provider: Aws or Azure or Gcp or Oidc`

          - `Aws object`

            Asserting party: the AWS account the organization is bound to.

            - `type: optional "aws"`

              default: aws

            - `account_id: string`

            - `signed_principal: string`

              The AWS-signed ARN of the IAM principal that requested the token.

          - `Azure object`

            Asserting party: the Azure subscription the organization is bound to.

            - `type: optional "azure"`

              default: azure

            - `subscription_id: string`

          - `Gcp object`

            Asserting party: the GCP project the organization is bound to.

            - `type: optional "gcp"`

              default: gcp

            - `project_number: string`

          - `Oidc object`

            Asserting party: a customer-registered OIDC federation issuer.

            - `type: optional "oidc"`

              default: oidc

            - `issuer: optional string or null`

              The federation issuer's URL. Null when the presented credential failed verification.

        - `ip_address: optional string or null`

        - `subject: optional string or null`

          The provider's verified identifier for the caller; its form depends on the provider.

        - `user_agent: optional string or null`

      - `AttestedDeviceActor object`

        An attested mobile device authenticated via Apple App Attest.

        - `type: optional "attested_device_actor"`

          default: attested_device_actor

        - `external_client_id: string`

        - `kid_hash: string`

        - `ip_address: optional string or null`

        - `user_agent: optional string or null`

    - `extension_id: string`

      Blocklisted DXT extension ID

    - `id: optional string`

      Unique identifier for the activity e.g. 'activity_abcd1234'

    - `created_at: optional string`

      When this activity occurred.

      format: date-time

    - `organization_id: optional string or null`

      Organization ID this activity is associated with

    - `organization_uuid: optional string or null`

      Organization UUID where the activity occurred. Null when the activity is not tied to an organization (for example, login and logout events or calls to the Compliance API).

  - `DesktopExtensionDeleted object`

    A desktop extension was deleted, either globally by an admin or org-scoped by an org owner.

    - `type: optional "desktop_extension_deleted"`

      default: desktop_extension_deleted

    - `actor: APIActor or UserActor or UnauthenticatedUserActor or 9 more`

      - `APIActor object`

        - `type: optional "api_actor"`

          default: api_actor

        - `api_key_id: string`

        - `ip_address: string`

        - `user_agent: string`

      - `UserActor object`

        - `type: optional "user_actor"`

          default: user_actor

        - `email_address: string`

          format: email

        - `ip_address: string`

        - `user_agent: string`

        - `user_id: string`

      - `UnauthenticatedUserActor object`

        - `type: optional "unauthenticated_user_actor"`

          default: unauthenticated_user_actor

        - `ip_address: string`

        - `user_agent: string`

        - `unauthenticated_email_address: optional string or null`

          format: email

      - `AnthropicActor object`

        - `type: optional "anthropic_actor"`

          default: anthropic_actor

        - `email_address: optional string or null`

          format: email

      - `SystemActor object`

        Automated background processing performed by Anthropic systems, acting
        without a user or customer credential.

        - `type: optional "system_actor"`

          default: system_actor

        - `service: optional string or null`

          Name of the automated process that performed the action, when known.

      - `AgentActor object`

        An agent acting under its own identity rather than a user's.

        - `type: optional "agent_actor"`

          default: agent_actor

        - `agent_id: string`

          The agent's ID, such as "cagt_01HX...".

      - `AdminAPIKeyActor object`

        - `type: optional "admin_api_key_actor"`

          default: admin_api_key_actor

        - `admin_api_key_id: string`

        - `ip_address: string`

        - `user_agent: string`

      - `ServiceAccountActor object`

        - `type: optional "service_account_actor"`

          default: service_account_actor

        - `ip_address: string`

        - `service_account_id: string`

        - `user_agent: string`

      - `ScimDirectorySyncActor object`

        - `type: optional "scim_directory_sync_actor"`

          default: scim_directory_sync_actor

        - `directory_id: string`

        - `workos_event_id: string`

        - `idp_connection_type: optional string or null`

      - `FederatedIdentityActor object`

        A federated external workload authenticated via a verified OIDC token.

        Carries the verified issuer, subject, and audience claims from the
        presented JWT.

        - `type: optional "federated_identity_actor"`

          default: federated_identity_actor

        - `issuer: string`

        - `subject: string`

        - `audience: optional array of string`

        - `ip_address: optional string or null`

        - `user_agent: optional string or null`

      - `FederatedActor object`

        An external identity asserted by a trusted provider — a cloud-provider
        gateway or a customer-registered federation issuer — acting without an
        Anthropic-provisioned account or service account.

        - `type: optional "federated_actor"`

          default: federated_actor

        - `provider: Aws or Azure or Gcp or Oidc`

          - `Aws object`

            Asserting party: the AWS account the organization is bound to.

            - `type: optional "aws"`

              default: aws

            - `account_id: string`

            - `signed_principal: string`

              The AWS-signed ARN of the IAM principal that requested the token.

          - `Azure object`

            Asserting party: the Azure subscription the organization is bound to.

            - `type: optional "azure"`

              default: azure

            - `subscription_id: string`

          - `Gcp object`

            Asserting party: the GCP project the organization is bound to.

            - `type: optional "gcp"`

              default: gcp

            - `project_number: string`

          - `Oidc object`

            Asserting party: a customer-registered OIDC federation issuer.

            - `type: optional "oidc"`

              default: oidc

            - `issuer: optional string or null`

              The federation issuer's URL. Null when the presented credential failed verification.

        - `ip_address: optional string or null`

        - `subject: optional string or null`

          The provider's verified identifier for the caller; its form depends on the provider.

        - `user_agent: optional string or null`

      - `AttestedDeviceActor object`

        An attested mobile device authenticated via Apple App Attest.

        - `type: optional "attested_device_actor"`

          default: attested_device_actor

        - `external_client_id: string`

        - `kid_hash: string`

        - `ip_address: optional string or null`

        - `user_agent: optional string or null`

    - `extension_id: string`

      DXT extension ID

    - `id: optional string`

      Unique identifier for the activity e.g. 'activity_abcd1234'

    - `created_at: optional string`

      When this activity occurred.

      format: date-time

    - `organization_id: optional string or null`

      Organization ID this activity is associated with

    - `organization_uuid: optional string or null`

      Organization UUID where the activity occurred. Null when the activity is not tied to an organization (for example, login and logout events or calls to the Compliance API).

    - `version: optional string or null`

      Specific version deleted (null if all versions)

  - `DesktopExtensionRemovedFromAllowlist object`

    A desktop extension was removed from an org's allowlist.

    - `type: optional "desktop_extension_removed_from_allowlist"`

      default: desktop_extension_removed_from_allowlist

    - `actor: APIActor or UserActor or UnauthenticatedUserActor or 9 more`

      - `APIActor object`

        - `type: optional "api_actor"`

          default: api_actor

        - `api_key_id: string`

        - `ip_address: string`

        - `user_agent: string`

      - `UserActor object`

        - `type: optional "user_actor"`

          default: user_actor

        - `email_address: string`

          format: email

        - `ip_address: string`

        - `user_agent: string`

        - `user_id: string`

      - `UnauthenticatedUserActor object`

        - `type: optional "unauthenticated_user_actor"`

          default: unauthenticated_user_actor

        - `ip_address: string`

        - `user_agent: string`

        - `unauthenticated_email_address: optional string or null`

          format: email

      - `AnthropicActor object`

        - `type: optional "anthropic_actor"`

          default: anthropic_actor

        - `email_address: optional string or null`

          format: email

      - `SystemActor object`

        Automated background processing performed by Anthropic systems, acting
        without a user or customer credential.

        - `type: optional "system_actor"`

          default: system_actor

        - `service: optional string or null`

          Name of the automated process that performed the action, when known.

      - `AgentActor object`

        An agent acting under its own identity rather than a user's.

        - `type: optional "agent_actor"`

          default: agent_actor

        - `agent_id: string`

          The agent's ID, such as "cagt_01HX...".

      - `AdminAPIKeyActor object`

        - `type: optional "admin_api_key_actor"`

          default: admin_api_key_actor

        - `admin_api_key_id: string`

        - `ip_address: string`

        - `user_agent: string`

      - `ServiceAccountActor object`

        - `type: optional "service_account_actor"`

          default: service_account_actor

        - `ip_address: string`

        - `service_account_id: string`

        - `user_agent: string`

      - `ScimDirectorySyncActor object`

        - `type: optional "scim_directory_sync_actor"`

          default: scim_directory_sync_actor

        - `directory_id: string`

        - `workos_event_id: string`

        - `idp_connection_type: optional string or null`

      - `FederatedIdentityActor object`

        A federated external workload authenticated via a verified OIDC token.

        Carries the verified issuer, subject, and audience claims from the
        presented JWT.

        - `type: optional "federated_identity_actor"`

          default: federated_identity_actor

        - `issuer: string`

        - `subject: string`

        - `audience: optional array of string`

        - `ip_address: optional string or null`

        - `user_agent: optional string or null`

      - `FederatedActor object`

        An external identity asserted by a trusted provider — a cloud-provider
        gateway or a customer-registered federation issuer — acting without an
        Anthropic-provisioned account or service account.

        - `type: optional "federated_actor"`

          default: federated_actor

        - `provider: Aws or Azure or Gcp or Oidc`

          - `Aws object`

            Asserting party: the AWS account the organization is bound to.

            - `type: optional "aws"`

              default: aws

            - `account_id: string`

            - `signed_principal: string`

              The AWS-signed ARN of the IAM principal that requested the token.

          - `Azure object`

            Asserting party: the Azure subscription the organization is bound to.

            - `type: optional "azure"`

              default: azure

            - `subscription_id: string`

          - `Gcp object`

            Asserting party: the GCP project the organization is bound to.

            - `type: optional "gcp"`

              default: gcp

            - `project_number: string`

          - `Oidc object`

            Asserting party: a customer-registered OIDC federation issuer.

            - `type: optional "oidc"`

              default: oidc

            - `issuer: optional string or null`

              The federation issuer's URL. Null when the presented credential failed verification.

        - `ip_address: optional string or null`

        - `subject: optional string or null`

          The provider's verified identifier for the caller; its form depends on the provider.

        - `user_agent: optional string or null`

      - `AttestedDeviceActor object`

        An attested mobile device authenticated via Apple App Attest.

        - `type: optional "attested_device_actor"`

          default: attested_device_actor

        - `external_client_id: string`

        - `kid_hash: string`

        - `ip_address: optional string or null`

        - `user_agent: optional string or null`

    - `extension_id: string`

      DXT extension ID removed from allowlist

    - `id: optional string`

      Unique identifier for the activity e.g. 'activity_abcd1234'

    - `created_at: optional string`

      When this activity occurred.

      format: date-time

    - `organization_id: optional string or null`

      Organization ID this activity is associated with

    - `organization_uuid: optional string or null`

      Organization UUID where the activity occurred. Null when the activity is not tied to an organization (for example, login and logout events or calls to the Compliance API).

  - `DesktopExtensionUnblocked object`

    A desktop extension was removed from the global blocklist.

    - `type: optional "desktop_extension_unblocked"`

      default: desktop_extension_unblocked

    - `actor: APIActor or UserActor or UnauthenticatedUserActor or 9 more`

      - `APIActor object`

        - `type: optional "api_actor"`

          default: api_actor

        - `api_key_id: string`

        - `ip_address: string`

        - `user_agent: string`

      - `UserActor object`

        - `type: optional "user_actor"`

          default: user_actor

        - `email_address: string`

          format: email

        - `ip_address: string`

        - `user_agent: string`

        - `user_id: string`

      - `UnauthenticatedUserActor object`

        - `type: optional "unauthenticated_user_actor"`

          default: unauthenticated_user_actor

        - `ip_address: string`

        - `user_agent: string`

        - `unauthenticated_email_address: optional string or null`

          format: email

      - `AnthropicActor object`

        - `type: optional "anthropic_actor"`

          default: anthropic_actor

        - `email_address: optional string or null`

          format: email

      - `SystemActor object`

        Automated background processing performed by Anthropic systems, acting
        without a user or customer credential.

        - `type: optional "system_actor"`

          default: system_actor

        - `service: optional string or null`

          Name of the automated process that performed the action, when known.

      - `AgentActor object`

        An agent acting under its own identity rather than a user's.

        - `type: optional "agent_actor"`

          default: agent_actor

        - `agent_id: string`

          The agent's ID, such as "cagt_01HX...".

      - `AdminAPIKeyActor object`

        - `type: optional "admin_api_key_actor"`

          default: admin_api_key_actor

        - `admin_api_key_id: string`

        - `ip_address: string`

        - `user_agent: string`

      - `ServiceAccountActor object`

        - `type: optional "service_account_actor"`

          default: service_account_actor

        - `ip_address: string`

        - `service_account_id: string`

        - `user_agent: string`

      - `ScimDirectorySyncActor object`

        - `type: optional "scim_directory_sync_actor"`

          default: scim_directory_sync_actor

        - `directory_id: string`

        - `workos_event_id: string`

        - `idp_connection_type: optional string or null`

      - `FederatedIdentityActor object`

        A federated external workload authenticated via a verified OIDC token.

        Carries the verified issuer, subject, and audience claims from the
        presented JWT.

        - `type: optional "federated_identity_actor"`

          default: federated_identity_actor

        - `issuer: string`

        - `subject: string`

        - `audience: optional array of string`

        - `ip_address: optional string or null`

        - `user_agent: optional string or null`

      - `FederatedActor object`

        An external identity asserted by a trusted provider — a cloud-provider
        gateway or a customer-registered federation issuer — acting without an
        Anthropic-provisioned account or service account.

        - `type: optional "federated_actor"`

          default: federated_actor

        - `provider: Aws or Azure or Gcp or Oidc`

          - `Aws object`

            Asserting party: the AWS account the organization is bound to.

            - `type: optional "aws"`

              default: aws

            - `account_id: string`

            - `signed_principal: string`

              The AWS-signed ARN of the IAM principal that requested the token.

          - `Azure object`

            Asserting party: the Azure subscription the organization is bound to.

            - `type: optional "azure"`

              default: azure

            - `subscription_id: string`

          - `Gcp object`

            Asserting party: the GCP project the organization is bound to.

            - `type: optional "gcp"`

              default: gcp

            - `project_number: string`

          - `Oidc object`

            Asserting party: a customer-registered OIDC federation issuer.

            - `type: optional "oidc"`

              default: oidc

            - `issuer: optional string or null`

              The federation issuer's URL. Null when the presented credential failed verification.

        - `ip_address: optional string or null`

        - `subject: optional string or null`

          The provider's verified identifier for the caller; its form depends on the provider.

        - `user_agent: optional string or null`

      - `AttestedDeviceActor object`

        An attested mobile device authenticated via Apple App Attest.

        - `type: optional "attested_device_actor"`

          default: attested_device_actor

        - `external_client_id: string`

        - `kid_hash: string`

        - `ip_address: optional string or null`

        - `user_agent: optional string or null`

    - `extension_id: string`

      Unblocked DXT extension ID

    - `id: optional string`

      Unique identifier for the activity e.g. 'activity_abcd1234'

    - `created_at: optional string`

      When this activity occurred.

      format: date-time

    - `organization_id: optional string or null`

      Organization ID this activity is associated with

    - `organization_uuid: optional string or null`

      Organization UUID where the activity occurred. Null when the activity is not tied to an organization (for example, login and logout events or calls to the Compliance API).

  - `DesktopExtensionUploaded object`

    A desktop extension was uploaded, either globally by an admin or org-scoped by an org owner.

    - `type: optional "desktop_extension_uploaded"`

      default: desktop_extension_uploaded

    - `actor: APIActor or UserActor or UnauthenticatedUserActor or 9 more`

      - `APIActor object`

        - `type: optional "api_actor"`

          default: api_actor

        - `api_key_id: string`

        - `ip_address: string`

        - `user_agent: string`

      - `UserActor object`

        - `type: optional "user_actor"`

          default: user_actor

        - `email_address: string`

          format: email

        - `ip_address: string`

        - `user_agent: string`

        - `user_id: string`

      - `UnauthenticatedUserActor object`

        - `type: optional "unauthenticated_user_actor"`

          default: unauthenticated_user_actor

        - `ip_address: string`

        - `user_agent: string`

        - `unauthenticated_email_address: optional string or null`

          format: email

      - `AnthropicActor object`

        - `type: optional "anthropic_actor"`

          default: anthropic_actor

        - `email_address: optional string or null`

          format: email

      - `SystemActor object`

        Automated background processing performed by Anthropic systems, acting
        without a user or customer credential.

        - `type: optional "system_actor"`

          default: system_actor

        - `service: optional string or null`

          Name of the automated process that performed the action, when known.

      - `AgentActor object`

        An agent acting under its own identity rather than a user's.

        - `type: optional "agent_actor"`

          default: agent_actor

        - `agent_id: string`

          The agent's ID, such as "cagt_01HX...".

      - `AdminAPIKeyActor object`

        - `type: optional "admin_api_key_actor"`

          default: admin_api_key_actor

        - `admin_api_key_id: string`

        - `ip_address: string`

        - `user_agent: string`

      - `ServiceAccountActor object`

        - `type: optional "service_account_actor"`

          default: service_account_actor

        - `ip_address: string`

        - `service_account_id: string`

        - `user_agent: string`

      - `ScimDirectorySyncActor object`

        - `type: optional "scim_directory_sync_actor"`

          default: scim_directory_sync_actor

        - `directory_id: string`

        - `workos_event_id: string`

        - `idp_connection_type: optional string or null`

      - `FederatedIdentityActor object`

        A federated external workload authenticated via a verified OIDC token.

        Carries the verified issuer, subject, and audience claims from the
        presented JWT.

        - `type: optional "federated_identity_actor"`

          default: federated_identity_actor

        - `issuer: string`

        - `subject: string`

        - `audience: optional array of string`

        - `ip_address: optional string or null`

        - `user_agent: optional string or null`

      - `FederatedActor object`

        An external identity asserted by a trusted provider — a cloud-provider
        gateway or a customer-registered federation issuer — acting without an
        Anthropic-provisioned account or service account.

        - `type: optional "federated_actor"`

          default: federated_actor

        - `provider: Aws or Azure or Gcp or Oidc`

          - `Aws object`

            Asserting party: the AWS account the organization is bound to.

            - `type: optional "aws"`

              default: aws

            - `account_id: string`

            - `signed_principal: string`

              The AWS-signed ARN of the IAM principal that requested the token.

          - `Azure object`

            Asserting party: the Azure subscription the organization is bound to.

            - `type: optional "azure"`

              default: azure

            - `subscription_id: string`

          - `Gcp object`

            Asserting party: the GCP project the organization is bound to.

            - `type: optional "gcp"`

              default: gcp

            - `project_number: string`

          - `Oidc object`

            Asserting party: a customer-registered OIDC federation issuer.

            - `type: optional "oidc"`

              default: oidc

            - `issuer: optional string or null`

              The federation issuer's URL. Null when the presented credential failed verification.

        - `ip_address: optional string or null`

        - `subject: optional string or null`

          The provider's verified identifier for the caller; its form depends on the provider.

        - `user_agent: optional string or null`

      - `AttestedDeviceActor object`

        An attested mobile device authenticated via Apple App Attest.

        - `type: optional "attested_device_actor"`

          default: attested_device_actor

        - `external_client_id: string`

        - `kid_hash: string`

        - `ip_address: optional string or null`

        - `user_agent: optional string or null`

    - `extension_id: string`

      DXT extension ID

    - `version: string`

      Version string from the manifest

    - `id: optional string`

      Unique identifier for the activity e.g. 'activity_abcd1234'

    - `attestations: optional array of object`

      Legal attestations given with this change, such as "safe_for_phi"; empty when the request carried none.

      - `type: string`

        Attestation type, such as "safe_for_phi" (acceptance of the HIPAA notice shown for the change).

      - `content_hash: string`

        Digest of the legal text that was accepted, identifying its version, as the actor's client reported it (not verified against a known document).

    - `created_at: optional string`

      When this activity occurred.

      format: date-time

    - `organization_id: optional string or null`

      Organization ID this activity is associated with

    - `organization_uuid: optional string or null`

      Organization UUID where the activity occurred. Null when the activity is not tied to an organization (for example, login and logout events or calls to the Compliance API).

  - `DesktopExtensionVersionUploaded object`

    A new version of an existing org-owned desktop extension was uploaded.

    - `type: optional "desktop_extension_version_uploaded"`

      default: desktop_extension_version_uploaded

    - `actor: APIActor or UserActor or UnauthenticatedUserActor or 9 more`

      - `APIActor object`

        - `type: optional "api_actor"`

          default: api_actor

        - `api_key_id: string`

        - `ip_address: string`

        - `user_agent: string`

      - `UserActor object`

        - `type: optional "user_actor"`

          default: user_actor

        - `email_address: string`

          format: email

        - `ip_address: string`

        - `user_agent: string`

        - `user_id: string`

      - `UnauthenticatedUserActor object`

        - `type: optional "unauthenticated_user_actor"`

          default: unauthenticated_user_actor

        - `ip_address: string`

        - `user_agent: string`

        - `unauthenticated_email_address: optional string or null`

          format: email

      - `AnthropicActor object`

        - `type: optional "anthropic_actor"`

          default: anthropic_actor

        - `email_address: optional string or null`

          format: email

      - `SystemActor object`

        Automated background processing performed by Anthropic systems, acting
        without a user or customer credential.

        - `type: optional "system_actor"`

          default: system_actor

        - `service: optional string or null`

          Name of the automated process that performed the action, when known.

      - `AgentActor object`

        An agent acting under its own identity rather than a user's.

        - `type: optional "agent_actor"`

          default: agent_actor

        - `agent_id: string`

          The agent's ID, such as "cagt_01HX...".

      - `AdminAPIKeyActor object`

        - `type: optional "admin_api_key_actor"`

          default: admin_api_key_actor

        - `admin_api_key_id: string`

        - `ip_address: string`

        - `user_agent: string`

      - `ServiceAccountActor object`

        - `type: optional "service_account_actor"`

          default: service_account_actor

        - `ip_address: string`

        - `service_account_id: string`

        - `user_agent: string`

      - `ScimDirectorySyncActor object`

        - `type: optional "scim_directory_sync_actor"`

          default: scim_directory_sync_actor

        - `directory_id: string`

        - `workos_event_id: string`

        - `idp_connection_type: optional string or null`

      - `FederatedIdentityActor object`

        A federated external workload authenticated via a verified OIDC token.

        Carries the verified issuer, subject, and audience claims from the
        presented JWT.

        - `type: optional "federated_identity_actor"`

          default: federated_identity_actor

        - `issuer: string`

        - `subject: string`

        - `audience: optional array of string`

        - `ip_address: optional string or null`

        - `user_agent: optional string or null`

      - `FederatedActor object`

        An external identity asserted by a trusted provider — a cloud-provider
        gateway or a customer-registered federation issuer — acting without an
        Anthropic-provisioned account or service account.

        - `type: optional "federated_actor"`

          default: federated_actor

        - `provider: Aws or Azure or Gcp or Oidc`

          - `Aws object`

            Asserting party: the AWS account the organization is bound to.

            - `type: optional "aws"`

              default: aws

            - `account_id: string`

            - `signed_principal: string`

              The AWS-signed ARN of the IAM principal that requested the token.

          - `Azure object`

            Asserting party: the Azure subscription the organization is bound to.

            - `type: optional "azure"`

              default: azure

            - `subscription_id: string`

          - `Gcp object`

            Asserting party: the GCP project the organization is bound to.

            - `type: optional "gcp"`

              default: gcp

            - `project_number: string`

          - `Oidc object`

            Asserting party: a customer-registered OIDC federation issuer.

            - `type: optional "oidc"`

              default: oidc

            - `issuer: optional string or null`

              The federation issuer's URL. Null when the presented credential failed verification.

        - `ip_address: optional string or null`

        - `subject: optional string or null`

          The provider's verified identifier for the caller; its form depends on the provider.

        - `user_agent: optional string or null`

      - `AttestedDeviceActor object`

        An attested mobile device authenticated via Apple App Attest.

        - `type: optional "attested_device_actor"`

          default: attested_device_actor

        - `external_client_id: string`

        - `kid_hash: string`

        - `ip_address: optional string or null`

        - `user_agent: optional string or null`

    - `extension_id: string`

      DXT extension ID

    - `version: string`

      Version string from the manifest

    - `id: optional string`

      Unique identifier for the activity e.g. 'activity_abcd1234'

    - `attestations: optional array of object`

      Legal attestations given with this change, such as "safe_for_phi"; empty when the request carried none.

      - `type: string`

        Attestation type, such as "safe_for_phi" (acceptance of the HIPAA notice shown for the change).

      - `content_hash: string`

        Digest of the legal text that was accepted, identifying its version, as the actor's client reported it (not verified against a known document).

    - `created_at: optional string`

      When this activity occurred.

      format: date-time

    - `organization_id: optional string or null`

      Organization ID this activity is associated with

    - `organization_uuid: optional string or null`

      Organization UUID where the activity occurred. Null when the activity is not tied to an organization (for example, login and logout events or calls to the Compliance API).

  - `InferenceHooksConfigDeleted object`

    Inference hooks configuration was removed for the organization.

    - `type: optional "inference_hooks_config_deleted"`

      default: inference_hooks_config_deleted

    - `actor: APIActor or UserActor or UnauthenticatedUserActor or 9 more`

      - `APIActor object`

        - `type: optional "api_actor"`

          default: api_actor

        - `api_key_id: string`

        - `ip_address: string`

        - `user_agent: string`

      - `UserActor object`

        - `type: optional "user_actor"`

          default: user_actor

        - `email_address: string`

          format: email

        - `ip_address: string`

        - `user_agent: string`

        - `user_id: string`

      - `UnauthenticatedUserActor object`

        - `type: optional "unauthenticated_user_actor"`

          default: unauthenticated_user_actor

        - `ip_address: string`

        - `user_agent: string`

        - `unauthenticated_email_address: optional string or null`

          format: email

      - `AnthropicActor object`

        - `type: optional "anthropic_actor"`

          default: anthropic_actor

        - `email_address: optional string or null`

          format: email

      - `SystemActor object`

        Automated background processing performed by Anthropic systems, acting
        without a user or customer credential.

        - `type: optional "system_actor"`

          default: system_actor

        - `service: optional string or null`

          Name of the automated process that performed the action, when known.

      - `AgentActor object`

        An agent acting under its own identity rather than a user's.

        - `type: optional "agent_actor"`

          default: agent_actor

        - `agent_id: string`

          The agent's ID, such as "cagt_01HX...".

      - `AdminAPIKeyActor object`

        - `type: optional "admin_api_key_actor"`

          default: admin_api_key_actor

        - `admin_api_key_id: string`

        - `ip_address: string`

        - `user_agent: string`

      - `ServiceAccountActor object`

        - `type: optional "service_account_actor"`

          default: service_account_actor

        - `ip_address: string`

        - `service_account_id: string`

        - `user_agent: string`

      - `ScimDirectorySyncActor object`

        - `type: optional "scim_directory_sync_actor"`

          default: scim_directory_sync_actor

        - `directory_id: string`

        - `workos_event_id: string`

        - `idp_connection_type: optional string or null`

      - `FederatedIdentityActor object`

        A federated external workload authenticated via a verified OIDC token.

        Carries the verified issuer, subject, and audience claims from the
        presented JWT.

        - `type: optional "federated_identity_actor"`

          default: federated_identity_actor

        - `issuer: string`

        - `subject: string`

        - `audience: optional array of string`

        - `ip_address: optional string or null`

        - `user_agent: optional string or null`

      - `FederatedActor object`

        An external identity asserted by a trusted provider — a cloud-provider
        gateway or a customer-registered federation issuer — acting without an
        Anthropic-provisioned account or service account.

        - `type: optional "federated_actor"`

          default: federated_actor

        - `provider: Aws or Azure or Gcp or Oidc`

          - `Aws object`

            Asserting party: the AWS account the organization is bound to.

            - `type: optional "aws"`

              default: aws

            - `account_id: string`

            - `signed_principal: string`

              The AWS-signed ARN of the IAM principal that requested the token.

          - `Azure object`

            Asserting party: the Azure subscription the organization is bound to.

            - `type: optional "azure"`

              default: azure

            - `subscription_id: string`

          - `Gcp object`

            Asserting party: the GCP project the organization is bound to.

            - `type: optional "gcp"`

              default: gcp

            - `project_number: string`

          - `Oidc object`

            Asserting party: a customer-registered OIDC federation issuer.

            - `type: optional "oidc"`

              default: oidc

            - `issuer: optional string or null`

              The federation issuer's URL. Null when the presented credential failed verification.

        - `ip_address: optional string or null`

        - `subject: optional string or null`

          The provider's verified identifier for the caller; its form depends on the provider.

        - `user_agent: optional string or null`

      - `AttestedDeviceActor object`

        An attested mobile device authenticated via Apple App Attest.

        - `type: optional "attested_device_actor"`

          default: attested_device_actor

        - `external_client_id: string`

        - `kid_hash: string`

        - `ip_address: optional string or null`

        - `user_agent: optional string or null`

    - `id: optional string`

      Unique identifier for the activity e.g. 'activity_abcd1234'

    - `created_at: optional string`

      When this activity occurred.

      format: date-time

    - `organization_id: optional string or null`

      Organization ID this activity is associated with

    - `organization_uuid: optional string or null`

      Organization UUID where the activity occurred. Null when the activity is not tied to an organization (for example, login and logout events or calls to the Compliance API).

  - `InferenceHooksConfigUpdated object`

    Inference hooks configuration was created or updated for the organization.

    - `type: optional "inference_hooks_config_updated"`

      default: inference_hooks_config_updated

    - `actor: APIActor or UserActor or UnauthenticatedUserActor or 9 more`

      - `APIActor object`

        - `type: optional "api_actor"`

          default: api_actor

        - `api_key_id: string`

        - `ip_address: string`

        - `user_agent: string`

      - `UserActor object`

        - `type: optional "user_actor"`

          default: user_actor

        - `email_address: string`

          format: email

        - `ip_address: string`

        - `user_agent: string`

        - `user_id: string`

      - `UnauthenticatedUserActor object`

        - `type: optional "unauthenticated_user_actor"`

          default: unauthenticated_user_actor

        - `ip_address: string`

        - `user_agent: string`

        - `unauthenticated_email_address: optional string or null`

          format: email

      - `AnthropicActor object`

        - `type: optional "anthropic_actor"`

          default: anthropic_actor

        - `email_address: optional string or null`

          format: email

      - `SystemActor object`

        Automated background processing performed by Anthropic systems, acting
        without a user or customer credential.

        - `type: optional "system_actor"`

          default: system_actor

        - `service: optional string or null`

          Name of the automated process that performed the action, when known.

      - `AgentActor object`

        An agent acting under its own identity rather than a user's.

        - `type: optional "agent_actor"`

          default: agent_actor

        - `agent_id: string`

          The agent's ID, such as "cagt_01HX...".

      - `AdminAPIKeyActor object`

        - `type: optional "admin_api_key_actor"`

          default: admin_api_key_actor

        - `admin_api_key_id: string`

        - `ip_address: string`

        - `user_agent: string`

      - `ServiceAccountActor object`

        - `type: optional "service_account_actor"`

          default: service_account_actor

        - `ip_address: string`

        - `service_account_id: string`

        - `user_agent: string`

      - `ScimDirectorySyncActor object`

        - `type: optional "scim_directory_sync_actor"`

          default: scim_directory_sync_actor

        - `directory_id: string`

        - `workos_event_id: string`

        - `idp_connection_type: optional string or null`

      - `FederatedIdentityActor object`

        A federated external workload authenticated via a verified OIDC token.

        Carries the verified issuer, subject, and audience claims from the
        presented JWT.

        - `type: optional "federated_identity_actor"`

          default: federated_identity_actor

        - `issuer: string`

        - `subject: string`

        - `audience: optional array of string`

        - `ip_address: optional string or null`

        - `user_agent: optional string or null`

      - `FederatedActor object`

        An external identity asserted by a trusted provider — a cloud-provider
        gateway or a customer-registered federation issuer — acting without an
        Anthropic-provisioned account or service account.

        - `type: optional "federated_actor"`

          default: federated_actor

        - `provider: Aws or Azure or Gcp or Oidc`

          - `Aws object`

            Asserting party: the AWS account the organization is bound to.

            - `type: optional "aws"`

              default: aws

            - `account_id: string`

            - `signed_principal: string`

              The AWS-signed ARN of the IAM principal that requested the token.

          - `Azure object`

            Asserting party: the Azure subscription the organization is bound to.

            - `type: optional "azure"`

              default: azure

            - `subscription_id: string`

          - `Gcp object`

            Asserting party: the GCP project the organization is bound to.

            - `type: optional "gcp"`

              default: gcp

            - `project_number: string`

          - `Oidc object`

            Asserting party: a customer-registered OIDC federation issuer.

            - `type: optional "oidc"`

              default: oidc

            - `issuer: optional string or null`

              The federation issuer's URL. Null when the presented credential failed verification.

        - `ip_address: optional string or null`

        - `subject: optional string or null`

          The provider's verified identifier for the caller; its form depends on the provider.

        - `user_agent: optional string or null`

      - `AttestedDeviceActor object`

        An attested mobile device authenticated via Apple App Attest.

        - `type: optional "attested_device_actor"`

          default: attested_device_actor

        - `external_client_id: string`

        - `kid_hash: string`

        - `ip_address: optional string or null`

        - `user_agent: optional string or null`

    - `enabled: boolean`

      Whether Inference hooks enforcement is enabled after this change.

    - `enforcement_mode: string`

      Whether Inference hooks inspects both prompts and responses (prompt_and_response) or prompts only (prompt_only).

    - `fail_mode: string`

      Whether requests are allowed (fail_open) or blocked (fail_closed) when the Inference hooks endpoint cannot be reached.

    - `final_verdict_timeout_ms: number`

      Milliseconds inference waits for the Inference hooks verdict on the response.

    - `prompt_verdict_timeout_ms: number`

      Milliseconds inference waits for the Inference hooks verdict on the prompt.

    - `webhook_url: string`

      Scheme and host of the endpoint that Inference hooks sends prompts, responses and files or their details to after this change, for example `https://hooks.example.com`; the port, path and query are never included. Empty when the address cannot be shown safely, and on activities recorded before this field was limited to scheme and host.

    - `id: optional string`

      Unique identifier for the activity e.g. 'activity_abcd1234'

    - `allow_files_over_limit: optional boolean or null`

      Whether a file over the size limit is accepted with no file validation, as configured after this change. On a save of these settings, null or absent when the save left the setting out and it is not available to the organization. On the record written when the organization's Inference hooks setting was turned on, which sets enabled to false: null or absent unless file validation was on.

    - `created_at: optional string`

      When this activity occurred.

      format: date-time

    - `deny_message: optional string or null`

      Administrator-written text shown to users at the end of the error message when a request is blocked by the organization's Inference hooks policy, as configured after this change. Null when the built-in default message is in effect; an empty string when the administrator configured an empty message, in which case no text is appended.

    - `deny_message_enabled: optional boolean or null`

      Whether the organization has the appended deny message turned on, as configured after this change. When on, the administrator-written message (or the built-in default, when none is configured) is appended to the error users see when a request is blocked by the organization's Inference hooks policy; no text is appended when the administrator-written message is empty, or when this is off.

    - `extra_header_names: optional array of string or null`

      Names of the custom HTTP headers attached to every Inference hooks request after this change, or null when this update did not change headers. Header values are write-only and are not recorded.

    - `file_upload_max_bytes: optional number or null`

      Size limit of file validation, in bytes, as configured after this change. On a save of these settings, null or absent when the save left the setting out and it is not available to the organization. On the record written when the organization's Inference hooks setting was turned on, which sets enabled to false: null or absent unless file validation was on.

    - `file_upload_verdict_timeout_ms: optional number or null`

      Milliseconds a file upload waits for the Inference hooks verdict, as configured after this change. On a save of these settings, null or absent when the save left the setting out and it is not available to the organization. On the record written when the organization's Inference hooks setting was turned on, which sets enabled to false: null or absent unless file validation was on.

    - `organization_id: optional string or null`

      Organization ID this activity is associated with

    - `organization_uuid: optional string or null`

      Organization UUID where the activity occurred. Null when the activity is not tied to an organization (for example, login and logout events or calls to the Compliance API).

    - `rbac_inclusion_enabled: optional boolean or null`

      Whether Inference hooks apply only to members whose role grants the Inference hooks inspection permission, as configured after this change. Null means the setting is off: either nothing has been saved for it, or it is not available to the organization. When on, requests from members whose roles do not grant that permission are not sent to the organization's endpoint. Only a custom role that this permission was added to grants it; setting a role's "Capability access" to "All capabilities" or "All generally available" does not grant it. Members on one of the organization's built-in roles (such as User, Admin, or Owner) rather than a custom role never have this permission. Requests not tied to a member, such as those made with an API key, are not sent either, and neither are requests from Claude in Slack conversations.

    - `reset_circuit_breaker: optional boolean or null`

      Whether this update carried an explicit request to clear the circuit breaker. A tripped breaker otherwise survives configuration updates; it also clears whenever an update enables enforcement.

    - `rollout_percentage: optional number or null`

      Percentage of requests and uploads (0-100) inspected by Inference hooks after this change, or null when this update did not change it. 0 disables inspection.

    - `send_file_content: optional boolean or null`

      Whether the organization's endpoint gets file content as well as metadata, as configured after this change. On a save of these settings, null or absent when the save left the setting out and it is not available to the organization. On the record written when the organization's Inference hooks setting was turned on, which sets enabled to false: null or absent unless file validation was on.

    - `shadow_mode: optional boolean or null`

      Whether the organization's Inference hooks run in shadow mode after this change, or null when this update did not change it. In shadow mode, prompts and files or their details are still sent to the organization's endpoint, but no verdict blocks a request or an upload.

    - `validate_file_uploads: optional boolean or null`

      Whether Inference hooks validate file uploads, as configured after this change. On a save of these settings, null or absent when the save left the setting out and it is not available to the organization. On the record written when the organization's Inference hooks setting was turned on, which sets enabled to false: null or absent unless file validation was on.

    - `validate_prompts: optional boolean or null`

      Whether Inference hooks validate prompts and tool calls, as configured after this change. When off, prompts and tool calls are not sent to the organization's endpoint. On a save of these settings, null or absent when all of these hold: the save left the setting out, prompt validation is on, and the setting is not available to the organization. On the record written when the organization's Inference hooks setting was turned on, which sets enabled to false: null or absent unless prompt validation was off or file validation was on.

    - `validate_tool_calls: optional boolean or null`

      Whether Inference hooks validate tool calls, as configured after this change. Null means tool calls are not validated: either nothing has been saved for this setting, as in a configuration created before the setting became available, or the setting is not yet available to the organization. A configuration created once the setting is available starts with it on by default. When on, tool calls the model requests are also sent to the organization's endpoint before they run, and its verdict is applied as it is for prompts.

    - `webhook_url_changed: optional boolean or null`

      Whether this update changed the endpoint address, including a port, path or query that webhook_url does not show. Null or absent on the record written when the organization's Inference hooks setting was turned on, which sets enabled to false and changes no address, and on activities recorded before this field was set on every save.

  - `InferenceHooksSigningSecretGenerated object`

    A request signing secret was generated for the organization's Inference hooks configuration.

    - `type: optional "inference_hooks_signing_secret_generated"`

      default: inference_hooks_signing_secret_generated

    - `actor: APIActor or UserActor or UnauthenticatedUserActor or 9 more`

      - `APIActor object`

        - `type: optional "api_actor"`

          default: api_actor

        - `api_key_id: string`

        - `ip_address: string`

        - `user_agent: string`

      - `UserActor object`

        - `type: optional "user_actor"`

          default: user_actor

        - `email_address: string`

          format: email

        - `ip_address: string`

        - `user_agent: string`

        - `user_id: string`

      - `UnauthenticatedUserActor object`

        - `type: optional "unauthenticated_user_actor"`

          default: unauthenticated_user_actor

        - `ip_address: string`

        - `user_agent: string`

        - `unauthenticated_email_address: optional string or null`

          format: email

      - `AnthropicActor object`

        - `type: optional "anthropic_actor"`

          default: anthropic_actor

        - `email_address: optional string or null`

          format: email

      - `SystemActor object`

        Automated background processing performed by Anthropic systems, acting
        without a user or customer credential.

        - `type: optional "system_actor"`

          default: system_actor

        - `service: optional string or null`

          Name of the automated process that performed the action, when known.

      - `AgentActor object`

        An agent acting under its own identity rather than a user's.

        - `type: optional "agent_actor"`

          default: agent_actor

        - `agent_id: string`

          The agent's ID, such as "cagt_01HX...".

      - `AdminAPIKeyActor object`

        - `type: optional "admin_api_key_actor"`

          default: admin_api_key_actor

        - `admin_api_key_id: string`

        - `ip_address: string`

        - `user_agent: string`

      - `ServiceAccountActor object`

        - `type: optional "service_account_actor"`

          default: service_account_actor

        - `ip_address: string`

        - `service_account_id: string`

        - `user_agent: string`

      - `ScimDirectorySyncActor object`

        - `type: optional "scim_directory_sync_actor"`

          default: scim_directory_sync_actor

        - `directory_id: string`

        - `workos_event_id: string`

        - `idp_connection_type: optional string or null`

      - `FederatedIdentityActor object`

        A federated external workload authenticated via a verified OIDC token.

        Carries the verified issuer, subject, and audience claims from the
        presented JWT.

        - `type: optional "federated_identity_actor"`

          default: federated_identity_actor

        - `issuer: string`

        - `subject: string`

        - `audience: optional array of string`

        - `ip_address: optional string or null`

        - `user_agent: optional string or null`

      - `FederatedActor object`

        An external identity asserted by a trusted provider — a cloud-provider
        gateway or a customer-registered federation issuer — acting without an
        Anthropic-provisioned account or service account.

        - `type: optional "federated_actor"`

          default: federated_actor

        - `provider: Aws or Azure or Gcp or Oidc`

          - `Aws object`

            Asserting party: the AWS account the organization is bound to.

            - `type: optional "aws"`

              default: aws

            - `account_id: string`

            - `signed_principal: string`

              The AWS-signed ARN of the IAM principal that requested the token.

          - `Azure object`

            Asserting party: the Azure subscription the organization is bound to.

            - `type: optional "azure"`

              default: azure

            - `subscription_id: string`

          - `Gcp object`

            Asserting party: the GCP project the organization is bound to.

            - `type: optional "gcp"`

              default: gcp

            - `project_number: string`

          - `Oidc object`

            Asserting party: a customer-registered OIDC federation issuer.

            - `type: optional "oidc"`

              default: oidc

            - `issuer: optional string or null`

              The federation issuer's URL. Null when the presented credential failed verification.

        - `ip_address: optional string or null`

        - `subject: optional string or null`

          The provider's verified identifier for the caller; its form depends on the provider.

        - `user_agent: optional string or null`

      - `AttestedDeviceActor object`

        An attested mobile device authenticated via Apple App Attest.

        - `type: optional "attested_device_actor"`

          default: attested_device_actor

        - `external_client_id: string`

        - `kid_hash: string`

        - `ip_address: optional string or null`

        - `user_agent: optional string or null`

    - `rotated: boolean`

      Whether this generation replaced an existing signing secret (true) or created the organization's first one (false). Replacing a secret invalidates the previous one immediately.

    - `id: optional string`

      Unique identifier for the activity e.g. 'activity_abcd1234'

    - `created_at: optional string`

      When this activity occurred.

      format: date-time

    - `organization_id: optional string or null`

      Organization ID this activity is associated with

    - `organization_uuid: optional string or null`

      Organization UUID where the activity occurred. Null when the activity is not tied to an organization (for example, login and logout events or calls to the Compliance API).

  - `DomainClaimCancelled object`

    A pending domain claim was cancelled before it took effect, so the personal accounts on the claimed domains will no longer be migrated or deactivated at its deadline.

    - `type: optional "domain_claim_cancelled"`

      default: domain_claim_cancelled

    - `actor: APIActor or UserActor or UnauthenticatedUserActor or 9 more`

      - `APIActor object`

        - `type: optional "api_actor"`

          default: api_actor

        - `api_key_id: string`

        - `ip_address: string`

        - `user_agent: string`

      - `UserActor object`

        - `type: optional "user_actor"`

          default: user_actor

        - `email_address: string`

          format: email

        - `ip_address: string`

        - `user_agent: string`

        - `user_id: string`

      - `UnauthenticatedUserActor object`

        - `type: optional "unauthenticated_user_actor"`

          default: unauthenticated_user_actor

        - `ip_address: string`

        - `user_agent: string`

        - `unauthenticated_email_address: optional string or null`

          format: email

      - `AnthropicActor object`

        - `type: optional "anthropic_actor"`

          default: anthropic_actor

        - `email_address: optional string or null`

          format: email

      - `SystemActor object`

        Automated background processing performed by Anthropic systems, acting
        without a user or customer credential.

        - `type: optional "system_actor"`

          default: system_actor

        - `service: optional string or null`

          Name of the automated process that performed the action, when known.

      - `AgentActor object`

        An agent acting under its own identity rather than a user's.

        - `type: optional "agent_actor"`

          default: agent_actor

        - `agent_id: string`

          The agent's ID, such as "cagt_01HX...".

      - `AdminAPIKeyActor object`

        - `type: optional "admin_api_key_actor"`

          default: admin_api_key_actor

        - `admin_api_key_id: string`

        - `ip_address: string`

        - `user_agent: string`

      - `ServiceAccountActor object`

        - `type: optional "service_account_actor"`

          default: service_account_actor

        - `ip_address: string`

        - `service_account_id: string`

        - `user_agent: string`

      - `ScimDirectorySyncActor object`

        - `type: optional "scim_directory_sync_actor"`

          default: scim_directory_sync_actor

        - `directory_id: string`

        - `workos_event_id: string`

        - `idp_connection_type: optional string or null`

      - `FederatedIdentityActor object`

        A federated external workload authenticated via a verified OIDC token.

        Carries the verified issuer, subject, and audience claims from the
        presented JWT.

        - `type: optional "federated_identity_actor"`

          default: federated_identity_actor

        - `issuer: string`

        - `subject: string`

        - `audience: optional array of string`

        - `ip_address: optional string or null`

        - `user_agent: optional string or null`

      - `FederatedActor object`

        An external identity asserted by a trusted provider — a cloud-provider
        gateway or a customer-registered federation issuer — acting without an
        Anthropic-provisioned account or service account.

        - `type: optional "federated_actor"`

          default: federated_actor

        - `provider: Aws or Azure or Gcp or Oidc`

          - `Aws object`

            Asserting party: the AWS account the organization is bound to.

            - `type: optional "aws"`

              default: aws

            - `account_id: string`

            - `signed_principal: string`

              The AWS-signed ARN of the IAM principal that requested the token.

          - `Azure object`

            Asserting party: the Azure subscription the organization is bound to.

            - `type: optional "azure"`

              default: azure

            - `subscription_id: string`

          - `Gcp object`

            Asserting party: the GCP project the organization is bound to.

            - `type: optional "gcp"`

              default: gcp

            - `project_number: string`

          - `Oidc object`

            Asserting party: a customer-registered OIDC federation issuer.

            - `type: optional "oidc"`

              default: oidc

            - `issuer: optional string or null`

              The federation issuer's URL. Null when the presented credential failed verification.

        - `ip_address: optional string or null`

        - `subject: optional string or null`

          The provider's verified identifier for the caller; its form depends on the provider.

        - `user_agent: optional string or null`

      - `AttestedDeviceActor object`

        An attested mobile device authenticated via Apple App Attest.

        - `type: optional "attested_device_actor"`

          default: attested_device_actor

        - `external_client_id: string`

        - `kid_hash: string`

        - `ip_address: optional string or null`

        - `user_agent: optional string or null`

    - `domain_claim_id: string`

      The domain claim that was cancelled, e.g. "dclm_01Ab...".

    - `id: optional string`

      Unique identifier for the activity e.g. 'activity_abcd1234'

    - `created_at: optional string`

      When this activity occurred.

      format: date-time

    - `organization_id: optional string or null`

      Organization ID this activity is associated with

    - `organization_uuid: optional string or null`

      Organization UUID where the activity occurred. Null when the activity is not tied to an organization (for example, login and logout events or calls to the Compliance API).

  - `DomainClaimDeadlineUpdated object`

    The migration deadline of a pending domain claim was moved to a later or an earlier date by Anthropic staff or an automated process.

    - `type: optional "domain_claim_deadline_updated"`

      default: domain_claim_deadline_updated

    - `action: "extended" or "shortened" or "unspecified"`

      Whether the deadline was extended (moved later) or shortened (moved earlier).

      - `"extended"`

      - `"shortened"`

      - `"unspecified"`

    - `actor: APIActor or UserActor or UnauthenticatedUserActor or 9 more`

      - `APIActor object`

        - `type: optional "api_actor"`

          default: api_actor

        - `api_key_id: string`

        - `ip_address: string`

        - `user_agent: string`

      - `UserActor object`

        - `type: optional "user_actor"`

          default: user_actor

        - `email_address: string`

          format: email

        - `ip_address: string`

        - `user_agent: string`

        - `user_id: string`

      - `UnauthenticatedUserActor object`

        - `type: optional "unauthenticated_user_actor"`

          default: unauthenticated_user_actor

        - `ip_address: string`

        - `user_agent: string`

        - `unauthenticated_email_address: optional string or null`

          format: email

      - `AnthropicActor object`

        - `type: optional "anthropic_actor"`

          default: anthropic_actor

        - `email_address: optional string or null`

          format: email

      - `SystemActor object`

        Automated background processing performed by Anthropic systems, acting
        without a user or customer credential.

        - `type: optional "system_actor"`

          default: system_actor

        - `service: optional string or null`

          Name of the automated process that performed the action, when known.

      - `AgentActor object`

        An agent acting under its own identity rather than a user's.

        - `type: optional "agent_actor"`

          default: agent_actor

        - `agent_id: string`

          The agent's ID, such as "cagt_01HX...".

      - `AdminAPIKeyActor object`

        - `type: optional "admin_api_key_actor"`

          default: admin_api_key_actor

        - `admin_api_key_id: string`

        - `ip_address: string`

        - `user_agent: string`

      - `ServiceAccountActor object`

        - `type: optional "service_account_actor"`

          default: service_account_actor

        - `ip_address: string`

        - `service_account_id: string`

        - `user_agent: string`

      - `ScimDirectorySyncActor object`

        - `type: optional "scim_directory_sync_actor"`

          default: scim_directory_sync_actor

        - `directory_id: string`

        - `workos_event_id: string`

        - `idp_connection_type: optional string or null`

      - `FederatedIdentityActor object`

        A federated external workload authenticated via a verified OIDC token.

        Carries the verified issuer, subject, and audience claims from the
        presented JWT.

        - `type: optional "federated_identity_actor"`

          default: federated_identity_actor

        - `issuer: string`

        - `subject: string`

        - `audience: optional array of string`

        - `ip_address: optional string or null`

        - `user_agent: optional string or null`

      - `FederatedActor object`

        An external identity asserted by a trusted provider — a cloud-provider
        gateway or a customer-registered federation issuer — acting without an
        Anthropic-provisioned account or service account.

        - `type: optional "federated_actor"`

          default: federated_actor

        - `provider: Aws or Azure or Gcp or Oidc`

          - `Aws object`

            Asserting party: the AWS account the organization is bound to.

            - `type: optional "aws"`

              default: aws

            - `account_id: string`

            - `signed_principal: string`

              The AWS-signed ARN of the IAM principal that requested the token.

          - `Azure object`

            Asserting party: the Azure subscription the organization is bound to.

            - `type: optional "azure"`

              default: azure

            - `subscription_id: string`

          - `Gcp object`

            Asserting party: the GCP project the organization is bound to.

            - `type: optional "gcp"`

              default: gcp

            - `project_number: string`

          - `Oidc object`

            Asserting party: a customer-registered OIDC federation issuer.

            - `type: optional "oidc"`

              default: oidc

            - `issuer: optional string or null`

              The federation issuer's URL. Null when the presented credential failed verification.

        - `ip_address: optional string or null`

        - `subject: optional string or null`

          The provider's verified identifier for the caller; its form depends on the provider.

        - `user_agent: optional string or null`

      - `AttestedDeviceActor object`

        An attested mobile device authenticated via Apple App Attest.

        - `type: optional "attested_device_actor"`

          default: attested_device_actor

        - `external_client_id: string`

        - `kid_hash: string`

        - `ip_address: optional string or null`

        - `user_agent: optional string or null`

    - `domain_claim_id: string`

      The domain claim whose deadline was moved, e.g. "dclm_01Ab...".

    - `id: optional string`

      Unique identifier for the activity e.g. 'activity_abcd1234'

    - `created_at: optional string`

      When this activity occurred.

      format: date-time

    - `deadline_at: optional string or null`

      The deadline after the change.

      format: date-time

    - `organization_id: optional string or null`

      Organization ID this activity is associated with

    - `organization_uuid: optional string or null`

      Organization UUID where the activity occurred. Null when the activity is not tied to an organization (for example, login and logout events or calls to the Compliance API).

    - `previous_deadline_at: optional string or null`

      The deadline before the change.

      format: date-time

  - `DomainClaimInitiated object`

    Domain capture claim initiated over personal accounts on verified domains.

    - `type: optional "domain_claim_initiated"`

      default: domain_claim_initiated

    - `actor: APIActor or UserActor or UnauthenticatedUserActor or 9 more`

      - `APIActor object`

        - `type: optional "api_actor"`

          default: api_actor

        - `api_key_id: string`

        - `ip_address: string`

        - `user_agent: string`

      - `UserActor object`

        - `type: optional "user_actor"`

          default: user_actor

        - `email_address: string`

          format: email

        - `ip_address: string`

        - `user_agent: string`

        - `user_id: string`

      - `UnauthenticatedUserActor object`

        - `type: optional "unauthenticated_user_actor"`

          default: unauthenticated_user_actor

        - `ip_address: string`

        - `user_agent: string`

        - `unauthenticated_email_address: optional string or null`

          format: email

      - `AnthropicActor object`

        - `type: optional "anthropic_actor"`

          default: anthropic_actor

        - `email_address: optional string or null`

          format: email

      - `SystemActor object`

        Automated background processing performed by Anthropic systems, acting
        without a user or customer credential.

        - `type: optional "system_actor"`

          default: system_actor

        - `service: optional string or null`

          Name of the automated process that performed the action, when known.

      - `AgentActor object`

        An agent acting under its own identity rather than a user's.

        - `type: optional "agent_actor"`

          default: agent_actor

        - `agent_id: string`

          The agent's ID, such as "cagt_01HX...".

      - `AdminAPIKeyActor object`

        - `type: optional "admin_api_key_actor"`

          default: admin_api_key_actor

        - `admin_api_key_id: string`

        - `ip_address: string`

        - `user_agent: string`

      - `ServiceAccountActor object`

        - `type: optional "service_account_actor"`

          default: service_account_actor

        - `ip_address: string`

        - `service_account_id: string`

        - `user_agent: string`

      - `ScimDirectorySyncActor object`

        - `type: optional "scim_directory_sync_actor"`

          default: scim_directory_sync_actor

        - `directory_id: string`

        - `workos_event_id: string`

        - `idp_connection_type: optional string or null`

      - `FederatedIdentityActor object`

        A federated external workload authenticated via a verified OIDC token.

        Carries the verified issuer, subject, and audience claims from the
        presented JWT.

        - `type: optional "federated_identity_actor"`

          default: federated_identity_actor

        - `issuer: string`

        - `subject: string`

        - `audience: optional array of string`

        - `ip_address: optional string or null`

        - `user_agent: optional string or null`

      - `FederatedActor object`

        An external identity asserted by a trusted provider — a cloud-provider
        gateway or a customer-registered federation issuer — acting without an
        Anthropic-provisioned account or service account.

        - `type: optional "federated_actor"`

          default: federated_actor

        - `provider: Aws or Azure or Gcp or Oidc`

          - `Aws object`

            Asserting party: the AWS account the organization is bound to.

            - `type: optional "aws"`

              default: aws

            - `account_id: string`

            - `signed_principal: string`

              The AWS-signed ARN of the IAM principal that requested the token.

          - `Azure object`

            Asserting party: the Azure subscription the organization is bound to.

            - `type: optional "azure"`

              default: azure

            - `subscription_id: string`

          - `Gcp object`

            Asserting party: the GCP project the organization is bound to.

            - `type: optional "gcp"`

              default: gcp

            - `project_number: string`

          - `Oidc object`

            Asserting party: a customer-registered OIDC federation issuer.

            - `type: optional "oidc"`

              default: oidc

            - `issuer: optional string or null`

              The federation issuer's URL. Null when the presented credential failed verification.

        - `ip_address: optional string or null`

        - `subject: optional string or null`

          The provider's verified identifier for the caller; its form depends on the provider.

        - `user_agent: optional string or null`

      - `AttestedDeviceActor object`

        An attested mobile device authenticated via Apple App Attest.

        - `type: optional "attested_device_actor"`

          default: attested_device_actor

        - `external_client_id: string`

        - `kid_hash: string`

        - `ip_address: optional string or null`

        - `user_agent: optional string or null`

    - `id: optional string`

      Unique identifier for the activity e.g. 'activity_abcd1234'

    - `created_at: optional string`

      When this activity occurred.

      format: date-time

    - `organization_id: optional string or null`

      Organization ID this activity is associated with

    - `organization_uuid: optional string or null`

      Organization UUID where the activity occurred. Null when the activity is not tied to an organization (for example, login and logout events or calls to the Compliance API).

  - `EndUserInviteRequested object`

    Non-admin member submitted an invite request for a new org member.

    - `type: optional "end_user_invite_requested"`

      default: end_user_invite_requested

    - `actor: APIActor or UserActor or UnauthenticatedUserActor or 9 more`

      - `APIActor object`

        - `type: optional "api_actor"`

          default: api_actor

        - `api_key_id: string`

        - `ip_address: string`

        - `user_agent: string`

      - `UserActor object`

        - `type: optional "user_actor"`

          default: user_actor

        - `email_address: string`

          format: email

        - `ip_address: string`

        - `user_agent: string`

        - `user_id: string`

      - `UnauthenticatedUserActor object`

        - `type: optional "unauthenticated_user_actor"`

          default: unauthenticated_user_actor

        - `ip_address: string`

        - `user_agent: string`

        - `unauthenticated_email_address: optional string or null`

          format: email

      - `AnthropicActor object`

        - `type: optional "anthropic_actor"`

          default: anthropic_actor

        - `email_address: optional string or null`

          format: email

      - `SystemActor object`

        Automated background processing performed by Anthropic systems, acting
        without a user or customer credential.

        - `type: optional "system_actor"`

          default: system_actor

        - `service: optional string or null`

          Name of the automated process that performed the action, when known.

      - `AgentActor object`

        An agent acting under its own identity rather than a user's.

        - `type: optional "agent_actor"`

          default: agent_actor

        - `agent_id: string`

          The agent's ID, such as "cagt_01HX...".

      - `AdminAPIKeyActor object`

        - `type: optional "admin_api_key_actor"`

          default: admin_api_key_actor

        - `admin_api_key_id: string`

        - `ip_address: string`

        - `user_agent: string`

      - `ServiceAccountActor object`

        - `type: optional "service_account_actor"`

          default: service_account_actor

        - `ip_address: string`

        - `service_account_id: string`

        - `user_agent: string`

      - `ScimDirectorySyncActor object`

        - `type: optional "scim_directory_sync_actor"`

          default: scim_directory_sync_actor

        - `directory_id: string`

        - `workos_event_id: string`

        - `idp_connection_type: optional string or null`

      - `FederatedIdentityActor object`

        A federated external workload authenticated via a verified OIDC token.

        Carries the verified issuer, subject, and audience claims from the
        presented JWT.

        - `type: optional "federated_identity_actor"`

          default: federated_identity_actor

        - `issuer: string`

        - `subject: string`

        - `audience: optional array of string`

        - `ip_address: optional string or null`

        - `user_agent: optional string or null`

      - `FederatedActor object`

        An external identity asserted by a trusted provider — a cloud-provider
        gateway or a customer-registered federation issuer — acting without an
        Anthropic-provisioned account or service account.

        - `type: optional "federated_actor"`

          default: federated_actor

        - `provider: Aws or Azure or Gcp or Oidc`

          - `Aws object`

            Asserting party: the AWS account the organization is bound to.

            - `type: optional "aws"`

              default: aws

            - `account_id: string`

            - `signed_principal: string`

              The AWS-signed ARN of the IAM principal that requested the token.

          - `Azure object`

            Asserting party: the Azure subscription the organization is bound to.

            - `type: optional "azure"`

              default: azure

            - `subscription_id: string`

          - `Gcp object`

            Asserting party: the GCP project the organization is bound to.

            - `type: optional "gcp"`

              default: gcp

            - `project_number: string`

          - `Oidc object`

            Asserting party: a customer-registered OIDC federation issuer.

            - `type: optional "oidc"`

              default: oidc

            - `issuer: optional string or null`

              The federation issuer's URL. Null when the presented credential failed verification.

        - `ip_address: optional string or null`

        - `subject: optional string or null`

          The provider's verified identifier for the caller; its form depends on the provider.

        - `user_agent: optional string or null`

      - `AttestedDeviceActor object`

        An attested mobile device authenticated via Apple App Attest.

        - `type: optional "attested_device_actor"`

          default: attested_device_actor

        - `external_client_id: string`

        - `kid_hash: string`

        - `ip_address: optional string or null`

        - `user_agent: optional string or null`

    - `invitee_email: string`

    - `id: optional string`

      Unique identifier for the activity e.g. 'activity_abcd1234'

    - `created_at: optional string`

      When this activity occurred.

      format: date-time

    - `organization_id: optional string or null`

      Organization ID this activity is associated with

    - `organization_uuid: optional string or null`

      Organization UUID where the activity occurred. Null when the activity is not tied to an organization (for example, login and logout events or calls to the Compliance API).

  - `EnvironmentArchived object`

    An environment was archived.

    - `type: optional "environment_archived"`

      default: environment_archived

    - `actor: APIActor or UserActor or UnauthenticatedUserActor or 9 more`

      - `APIActor object`

        - `type: optional "api_actor"`

          default: api_actor

        - `api_key_id: string`

        - `ip_address: string`

        - `user_agent: string`

      - `UserActor object`

        - `type: optional "user_actor"`

          default: user_actor

        - `email_address: string`

          format: email

        - `ip_address: string`

        - `user_agent: string`

        - `user_id: string`

      - `UnauthenticatedUserActor object`

        - `type: optional "unauthenticated_user_actor"`

          default: unauthenticated_user_actor

        - `ip_address: string`

        - `user_agent: string`

        - `unauthenticated_email_address: optional string or null`

          format: email

      - `AnthropicActor object`

        - `type: optional "anthropic_actor"`

          default: anthropic_actor

        - `email_address: optional string or null`

          format: email

      - `SystemActor object`

        Automated background processing performed by Anthropic systems, acting
        without a user or customer credential.

        - `type: optional "system_actor"`

          default: system_actor

        - `service: optional string or null`

          Name of the automated process that performed the action, when known.

      - `AgentActor object`

        An agent acting under its own identity rather than a user's.

        - `type: optional "agent_actor"`

          default: agent_actor

        - `agent_id: string`

          The agent's ID, such as "cagt_01HX...".

      - `AdminAPIKeyActor object`

        - `type: optional "admin_api_key_actor"`

          default: admin_api_key_actor

        - `admin_api_key_id: string`

        - `ip_address: string`

        - `user_agent: string`

      - `ServiceAccountActor object`

        - `type: optional "service_account_actor"`

          default: service_account_actor

        - `ip_address: string`

        - `service_account_id: string`

        - `user_agent: string`

      - `ScimDirectorySyncActor object`

        - `type: optional "scim_directory_sync_actor"`

          default: scim_directory_sync_actor

        - `directory_id: string`

        - `workos_event_id: string`

        - `idp_connection_type: optional string or null`

      - `FederatedIdentityActor object`

        A federated external workload authenticated via a verified OIDC token.

        Carries the verified issuer, subject, and audience claims from the
        presented JWT.

        - `type: optional "federated_identity_actor"`

          default: federated_identity_actor

        - `issuer: string`

        - `subject: string`

        - `audience: optional array of string`

        - `ip_address: optional string or null`

        - `user_agent: optional string or null`

      - `FederatedActor object`

        An external identity asserted by a trusted provider — a cloud-provider
        gateway or a customer-registered federation issuer — acting without an
        Anthropic-provisioned account or service account.

        - `type: optional "federated_actor"`

          default: federated_actor

        - `provider: Aws or Azure or Gcp or Oidc`

          - `Aws object`

            Asserting party: the AWS account the organization is bound to.

            - `type: optional "aws"`

              default: aws

            - `account_id: string`

            - `signed_principal: string`

              The AWS-signed ARN of the IAM principal that requested the token.

          - `Azure object`

            Asserting party: the Azure subscription the organization is bound to.

            - `type: optional "azure"`

              default: azure

            - `subscription_id: string`

          - `Gcp object`

            Asserting party: the GCP project the organization is bound to.

            - `type: optional "gcp"`

              default: gcp

            - `project_number: string`

          - `Oidc object`

            Asserting party: a customer-registered OIDC federation issuer.

            - `type: optional "oidc"`

              default: oidc

            - `issuer: optional string or null`

              The federation issuer's URL. Null when the presented credential failed verification.

        - `ip_address: optional string or null`

        - `subject: optional string or null`

          The provider's verified identifier for the caller; its form depends on the provider.

        - `user_agent: optional string or null`

      - `AttestedDeviceActor object`

        An attested mobile device authenticated via Apple App Attest.

        - `type: optional "attested_device_actor"`

          default: attested_device_actor

        - `external_client_id: string`

        - `kid_hash: string`

        - `ip_address: optional string or null`

        - `user_agent: optional string or null`

    - `environment_id: string`

      Tagged ID of the archived environment

    - `id: optional string`

      Unique identifier for the activity e.g. 'activity_abcd1234'

    - `created_at: optional string`

      When this activity occurred.

      format: date-time

    - `organization_id: optional string or null`

      Organization ID this activity is associated with

    - `organization_uuid: optional string or null`

      Organization UUID where the activity occurred. Null when the activity is not tied to an organization (for example, login and logout events or calls to the Compliance API).

  - `EnvironmentCreated object`

    An environment was created.

    - `type: optional "environment_created"`

      default: environment_created

    - `actor: APIActor or UserActor or UnauthenticatedUserActor or 9 more`

      - `APIActor object`

        - `type: optional "api_actor"`

          default: api_actor

        - `api_key_id: string`

        - `ip_address: string`

        - `user_agent: string`

      - `UserActor object`

        - `type: optional "user_actor"`

          default: user_actor

        - `email_address: string`

          format: email

        - `ip_address: string`

        - `user_agent: string`

        - `user_id: string`

      - `UnauthenticatedUserActor object`

        - `type: optional "unauthenticated_user_actor"`

          default: unauthenticated_user_actor

        - `ip_address: string`

        - `user_agent: string`

        - `unauthenticated_email_address: optional string or null`

          format: email

      - `AnthropicActor object`

        - `type: optional "anthropic_actor"`

          default: anthropic_actor

        - `email_address: optional string or null`

          format: email

      - `SystemActor object`

        Automated background processing performed by Anthropic systems, acting
        without a user or customer credential.

        - `type: optional "system_actor"`

          default: system_actor

        - `service: optional string or null`

          Name of the automated process that performed the action, when known.

      - `AgentActor object`

        An agent acting under its own identity rather than a user's.

        - `type: optional "agent_actor"`

          default: agent_actor

        - `agent_id: string`

          The agent's ID, such as "cagt_01HX...".

      - `AdminAPIKeyActor object`

        - `type: optional "admin_api_key_actor"`

          default: admin_api_key_actor

        - `admin_api_key_id: string`

        - `ip_address: string`

        - `user_agent: string`

      - `ServiceAccountActor object`

        - `type: optional "service_account_actor"`

          default: service_account_actor

        - `ip_address: string`

        - `service_account_id: string`

        - `user_agent: string`

      - `ScimDirectorySyncActor object`

        - `type: optional "scim_directory_sync_actor"`

          default: scim_directory_sync_actor

        - `directory_id: string`

        - `workos_event_id: string`

        - `idp_connection_type: optional string or null`

      - `FederatedIdentityActor object`

        A federated external workload authenticated via a verified OIDC token.

        Carries the verified issuer, subject, and audience claims from the
        presented JWT.

        - `type: optional "federated_identity_actor"`

          default: federated_identity_actor

        - `issuer: string`

        - `subject: string`

        - `audience: optional array of string`

        - `ip_address: optional string or null`

        - `user_agent: optional string or null`

      - `FederatedActor object`

        An external identity asserted by a trusted provider — a cloud-provider
        gateway or a customer-registered federation issuer — acting without an
        Anthropic-provisioned account or service account.

        - `type: optional "federated_actor"`

          default: federated_actor

        - `provider: Aws or Azure or Gcp or Oidc`

          - `Aws object`

            Asserting party: the AWS account the organization is bound to.

            - `type: optional "aws"`

              default: aws

            - `account_id: string`

            - `signed_principal: string`

              The AWS-signed ARN of the IAM principal that requested the token.

          - `Azure object`

            Asserting party: the Azure subscription the organization is bound to.

            - `type: optional "azure"`

              default: azure

            - `subscription_id: string`

          - `Gcp object`

            Asserting party: the GCP project the organization is bound to.

            - `type: optional "gcp"`

              default: gcp

            - `project_number: string`

          - `Oidc object`

            Asserting party: a customer-registered OIDC federation issuer.

            - `type: optional "oidc"`

              default: oidc

            - `issuer: optional string or null`

              The federation issuer's URL. Null when the presented credential failed verification.

        - `ip_address: optional string or null`

        - `subject: optional string or null`

          The provider's verified identifier for the caller; its form depends on the provider.

        - `user_agent: optional string or null`

      - `AttestedDeviceActor object`

        An attested mobile device authenticated via Apple App Attest.

        - `type: optional "attested_device_actor"`

          default: attested_device_actor

        - `external_client_id: string`

        - `kid_hash: string`

        - `ip_address: optional string or null`

        - `user_agent: optional string or null`

    - `config: AnthropicCloud or Byoc or Bridge`

      Summary of the configuration the environment was created with

      - `AnthropicCloud object`

        An environment hosted by Anthropic (type `cloud` in the Claude API, a cloud environment in Claude Code): its networking mode, the size of its host allowlist, the size and SHA-256 digest of its init script, and how many environment variables and packages it sets.

        - `type: optional "anthropic_cloud"`

          default: anthropic_cloud

        - `networking_type: "custom_only" or "limited" or "package_managers_and_custom" or 2 more`

          Networking mode. Older records may say `package_managers_and_custom` or `custom_only`, earlier forms of `limited`.

          - `"custom_only"`

          - `"limited"`

          - `"package_managers_and_custom"`

          - `"unrestricted"`

          - `"unspecified"`

        - `init_script_sha256: optional string or null`

          SHA-256 digest (lowercase hex) of the init script's UTF-8 bytes; the digest of the empty string when no script is set. Lets an auditor match the event to the live script; the script itself is never recorded. May be absent on activities recorded before this field was introduced.

        - `init_script_size_bytes: optional number or null`

          Size of the init script (the setup script in Claude Code) in bytes; 0 when no script is set. May be absent on activities recorded before this field was introduced.

        - `num_allowed_hosts: optional number or null`

          Number of hosts on the environment's allowlist; unset when the networking mode carries no allowlist.

        - `num_environment_variables: optional number or null`

          Number of environment variables set. Variable names and values are never recorded. May be absent on activities recorded before this field was introduced.

        - `num_packages: optional number or null`

          Number of distinct package specs to install, counted across every package manager. Package specs are never recorded. May be absent on activities recorded before this field was introduced.

      - `Byoc object`

        A self-hosted environment, run on the customer's own infrastructure (type `self_hosted` in the Claude API).

        - `type: optional "byoc"`

          default: byoc

      - `Bridge object`

        An environment that represents a machine the customer runs, such as a laptop.

        - `type: optional "bridge"`

          default: bridge

    - `environment_id: string`

      Tagged ID of the created environment

    - `id: optional string`

      Unique identifier for the activity e.g. 'activity_abcd1234'

    - `created_at: optional string`

      When this activity occurred.

      format: date-time

    - `organization_id: optional string or null`

      Organization ID this activity is associated with

    - `organization_uuid: optional string or null`

      Organization UUID where the activity occurred. Null when the activity is not tied to an organization (for example, login and logout events or calls to the Compliance API).

  - `EnvironmentDeleted object`

    An environment was deleted.

    - `type: optional "environment_deleted"`

      default: environment_deleted

    - `actor: APIActor or UserActor or UnauthenticatedUserActor or 9 more`

      - `APIActor object`

        - `type: optional "api_actor"`

          default: api_actor

        - `api_key_id: string`

        - `ip_address: string`

        - `user_agent: string`

      - `UserActor object`

        - `type: optional "user_actor"`

          default: user_actor

        - `email_address: string`

          format: email

        - `ip_address: string`

        - `user_agent: string`

        - `user_id: string`

      - `UnauthenticatedUserActor object`

        - `type: optional "unauthenticated_user_actor"`

          default: unauthenticated_user_actor

        - `ip_address: string`

        - `user_agent: string`

        - `unauthenticated_email_address: optional string or null`

          format: email

      - `AnthropicActor object`

        - `type: optional "anthropic_actor"`

          default: anthropic_actor

        - `email_address: optional string or null`

          format: email

      - `SystemActor object`

        Automated background processing performed by Anthropic systems, acting
        without a user or customer credential.

        - `type: optional "system_actor"`

          default: system_actor

        - `service: optional string or null`

          Name of the automated process that performed the action, when known.

      - `AgentActor object`

        An agent acting under its own identity rather than a user's.

        - `type: optional "agent_actor"`

          default: agent_actor

        - `agent_id: string`

          The agent's ID, such as "cagt_01HX...".

      - `AdminAPIKeyActor object`

        - `type: optional "admin_api_key_actor"`

          default: admin_api_key_actor

        - `admin_api_key_id: string`

        - `ip_address: string`

        - `user_agent: string`

      - `ServiceAccountActor object`

        - `type: optional "service_account_actor"`

          default: service_account_actor

        - `ip_address: string`

        - `service_account_id: string`

        - `user_agent: string`

      - `ScimDirectorySyncActor object`

        - `type: optional "scim_directory_sync_actor"`

          default: scim_directory_sync_actor

        - `directory_id: string`

        - `workos_event_id: string`

        - `idp_connection_type: optional string or null`

      - `FederatedIdentityActor object`

        A federated external workload authenticated via a verified OIDC token.

        Carries the verified issuer, subject, and audience claims from the
        presented JWT.

        - `type: optional "federated_identity_actor"`

          default: federated_identity_actor

        - `issuer: string`

        - `subject: string`

        - `audience: optional array of string`

        - `ip_address: optional string or null`

        - `user_agent: optional string or null`

      - `FederatedActor object`

        An external identity asserted by a trusted provider — a cloud-provider
        gateway or a customer-registered federation issuer — acting without an
        Anthropic-provisioned account or service account.

        - `type: optional "federated_actor"`

          default: federated_actor

        - `provider: Aws or Azure or Gcp or Oidc`

          - `Aws object`

            Asserting party: the AWS account the organization is bound to.

            - `type: optional "aws"`

              default: aws

            - `account_id: string`

            - `signed_principal: string`

              The AWS-signed ARN of the IAM principal that requested the token.

          - `Azure object`

            Asserting party: the Azure subscription the organization is bound to.

            - `type: optional "azure"`

              default: azure

            - `subscription_id: string`

          - `Gcp object`

            Asserting party: the GCP project the organization is bound to.

            - `type: optional "gcp"`

              default: gcp

            - `project_number: string`

          - `Oidc object`

            Asserting party: a customer-registered OIDC federation issuer.

            - `type: optional "oidc"`

              default: oidc

            - `issuer: optional string or null`

              The federation issuer's URL. Null when the presented credential failed verification.

        - `ip_address: optional string or null`

        - `subject: optional string or null`

          The provider's verified identifier for the caller; its form depends on the provider.

        - `user_agent: optional string or null`

      - `AttestedDeviceActor object`

        An attested mobile device authenticated via Apple App Attest.

        - `type: optional "attested_device_actor"`

          default: attested_device_actor

        - `external_client_id: string`

        - `kid_hash: string`

        - `ip_address: optional string or null`

        - `user_agent: optional string or null`

    - `config: AnthropicCloud or Byoc or Bridge`

      Summary of the configuration the environment had when it was deleted

      - `AnthropicCloud object`

        An environment hosted by Anthropic (type `cloud` in the Claude API, a cloud environment in Claude Code): its networking mode, the size of its host allowlist, the size and SHA-256 digest of its init script, and how many environment variables and packages it sets.

        - `type: optional "anthropic_cloud"`

          default: anthropic_cloud

        - `networking_type: "custom_only" or "limited" or "package_managers_and_custom" or 2 more`

          Networking mode. Older records may say `package_managers_and_custom` or `custom_only`, earlier forms of `limited`.

          - `"custom_only"`

          - `"limited"`

          - `"package_managers_and_custom"`

          - `"unrestricted"`

          - `"unspecified"`

        - `init_script_sha256: optional string or null`

          SHA-256 digest (lowercase hex) of the init script's UTF-8 bytes; the digest of the empty string when no script is set. Lets an auditor match the event to the live script; the script itself is never recorded. May be absent on activities recorded before this field was introduced.

        - `init_script_size_bytes: optional number or null`

          Size of the init script (the setup script in Claude Code) in bytes; 0 when no script is set. May be absent on activities recorded before this field was introduced.

        - `num_allowed_hosts: optional number or null`

          Number of hosts on the environment's allowlist; unset when the networking mode carries no allowlist.

        - `num_environment_variables: optional number or null`

          Number of environment variables set. Variable names and values are never recorded. May be absent on activities recorded before this field was introduced.

        - `num_packages: optional number or null`

          Number of distinct package specs to install, counted across every package manager. Package specs are never recorded. May be absent on activities recorded before this field was introduced.

      - `Byoc object`

        A self-hosted environment, run on the customer's own infrastructure (type `self_hosted` in the Claude API).

        - `type: optional "byoc"`

          default: byoc

      - `Bridge object`

        An environment that represents a machine the customer runs, such as a laptop.

        - `type: optional "bridge"`

          default: bridge

    - `environment_id: string`

      Tagged ID of the deleted environment

    - `id: optional string`

      Unique identifier for the activity e.g. 'activity_abcd1234'

    - `created_at: optional string`

      When this activity occurred.

      format: date-time

    - `organization_id: optional string or null`

      Organization ID this activity is associated with

    - `organization_uuid: optional string or null`

      Organization UUID where the activity occurred. Null when the activity is not tied to an organization (for example, login and logout events or calls to the Compliance API).

  - `EnvironmentTokenMinted object`

    An environment access token, which the Claude Console calls an environment key, was generated.

    - `type: optional "environment_token_minted"`

      default: environment_token_minted

    - `actor: APIActor or UserActor or UnauthenticatedUserActor or 9 more`

      - `APIActor object`

        - `type: optional "api_actor"`

          default: api_actor

        - `api_key_id: string`

        - `ip_address: string`

        - `user_agent: string`

      - `UserActor object`

        - `type: optional "user_actor"`

          default: user_actor

        - `email_address: string`

          format: email

        - `ip_address: string`

        - `user_agent: string`

        - `user_id: string`

      - `UnauthenticatedUserActor object`

        - `type: optional "unauthenticated_user_actor"`

          default: unauthenticated_user_actor

        - `ip_address: string`

        - `user_agent: string`

        - `unauthenticated_email_address: optional string or null`

          format: email

      - `AnthropicActor object`

        - `type: optional "anthropic_actor"`

          default: anthropic_actor

        - `email_address: optional string or null`

          format: email

      - `SystemActor object`

        Automated background processing performed by Anthropic systems, acting
        without a user or customer credential.

        - `type: optional "system_actor"`

          default: system_actor

        - `service: optional string or null`

          Name of the automated process that performed the action, when known.

      - `AgentActor object`

        An agent acting under its own identity rather than a user's.

        - `type: optional "agent_actor"`

          default: agent_actor

        - `agent_id: string`

          The agent's ID, such as "cagt_01HX...".

      - `AdminAPIKeyActor object`

        - `type: optional "admin_api_key_actor"`

          default: admin_api_key_actor

        - `admin_api_key_id: string`

        - `ip_address: string`

        - `user_agent: string`

      - `ServiceAccountActor object`

        - `type: optional "service_account_actor"`

          default: service_account_actor

        - `ip_address: string`

        - `service_account_id: string`

        - `user_agent: string`

      - `ScimDirectorySyncActor object`

        - `type: optional "scim_directory_sync_actor"`

          default: scim_directory_sync_actor

        - `directory_id: string`

        - `workos_event_id: string`

        - `idp_connection_type: optional string or null`

      - `FederatedIdentityActor object`

        A federated external workload authenticated via a verified OIDC token.

        Carries the verified issuer, subject, and audience claims from the
        presented JWT.

        - `type: optional "federated_identity_actor"`

          default: federated_identity_actor

        - `issuer: string`

        - `subject: string`

        - `audience: optional array of string`

        - `ip_address: optional string or null`

        - `user_agent: optional string or null`

      - `FederatedActor object`

        An external identity asserted by a trusted provider — a cloud-provider
        gateway or a customer-registered federation issuer — acting without an
        Anthropic-provisioned account or service account.

        - `type: optional "federated_actor"`

          default: federated_actor

        - `provider: Aws or Azure or Gcp or Oidc`

          - `Aws object`

            Asserting party: the AWS account the organization is bound to.

            - `type: optional "aws"`

              default: aws

            - `account_id: string`

            - `signed_principal: string`

              The AWS-signed ARN of the IAM principal that requested the token.

          - `Azure object`

            Asserting party: the Azure subscription the organization is bound to.

            - `type: optional "azure"`

              default: azure

            - `subscription_id: string`

          - `Gcp object`

            Asserting party: the GCP project the organization is bound to.

            - `type: optional "gcp"`

              default: gcp

            - `project_number: string`

          - `Oidc object`

            Asserting party: a customer-registered OIDC federation issuer.

            - `type: optional "oidc"`

              default: oidc

            - `issuer: optional string or null`

              The federation issuer's URL. Null when the presented credential failed verification.

        - `ip_address: optional string or null`

        - `subject: optional string or null`

          The provider's verified identifier for the caller; its form depends on the provider.

        - `user_agent: optional string or null`

      - `AttestedDeviceActor object`

        An attested mobile device authenticated via Apple App Attest.

        - `type: optional "attested_device_actor"`

          default: attested_device_actor

        - `external_client_id: string`

        - `kid_hash: string`

        - `ip_address: optional string or null`

        - `user_agent: optional string or null`

    - `environment_id: string`

      Tagged ID of the environment the token grants access to

    - `token_id: string`

      Tagged ID of the generated token

    - `id: optional string`

      Unique identifier for the activity e.g. 'activity_abcd1234'

    - `created_at: optional string`

      When this activity occurred.

      format: date-time

    - `organization_id: optional string or null`

      Organization ID this activity is associated with

    - `organization_uuid: optional string or null`

      Organization UUID where the activity occurred. Null when the activity is not tied to an organization (for example, login and logout events or calls to the Compliance API).

    - `token_name: optional string or null`

      Name given to the token when it was generated, if any

    - `workspace_id: optional string or null`

      Tagged ID of the workspace given when the token was generated; unset when none was given, which means the organization's default workspace, if any

  - `EnvironmentTokenRevoked object`

    An environment access token, which the Claude Console calls an environment key, was revoked.

    - `type: optional "environment_token_revoked"`

      default: environment_token_revoked

    - `actor: APIActor or UserActor or UnauthenticatedUserActor or 9 more`

      - `APIActor object`

        - `type: optional "api_actor"`

          default: api_actor

        - `api_key_id: string`

        - `ip_address: string`

        - `user_agent: string`

      - `UserActor object`

        - `type: optional "user_actor"`

          default: user_actor

        - `email_address: string`

          format: email

        - `ip_address: string`

        - `user_agent: string`

        - `user_id: string`

      - `UnauthenticatedUserActor object`

        - `type: optional "unauthenticated_user_actor"`

          default: unauthenticated_user_actor

        - `ip_address: string`

        - `user_agent: string`

        - `unauthenticated_email_address: optional string or null`

          format: email

      - `AnthropicActor object`

        - `type: optional "anthropic_actor"`

          default: anthropic_actor

        - `email_address: optional string or null`

          format: email

      - `SystemActor object`

        Automated background processing performed by Anthropic systems, acting
        without a user or customer credential.

        - `type: optional "system_actor"`

          default: system_actor

        - `service: optional string or null`

          Name of the automated process that performed the action, when known.

      - `AgentActor object`

        An agent acting under its own identity rather than a user's.

        - `type: optional "agent_actor"`

          default: agent_actor

        - `agent_id: string`

          The agent's ID, such as "cagt_01HX...".

      - `AdminAPIKeyActor object`

        - `type: optional "admin_api_key_actor"`

          default: admin_api_key_actor

        - `admin_api_key_id: string`

        - `ip_address: string`

        - `user_agent: string`

      - `ServiceAccountActor object`

        - `type: optional "service_account_actor"`

          default: service_account_actor

        - `ip_address: string`

        - `service_account_id: string`

        - `user_agent: string`

      - `ScimDirectorySyncActor object`

        - `type: optional "scim_directory_sync_actor"`

          default: scim_directory_sync_actor

        - `directory_id: string`

        - `workos_event_id: string`

        - `idp_connection_type: optional string or null`

      - `FederatedIdentityActor object`

        A federated external workload authenticated via a verified OIDC token.

        Carries the verified issuer, subject, and audience claims from the
        presented JWT.

        - `type: optional "federated_identity_actor"`

          default: federated_identity_actor

        - `issuer: string`

        - `subject: string`

        - `audience: optional array of string`

        - `ip_address: optional string or null`

        - `user_agent: optional string or null`

      - `FederatedActor object`

        An external identity asserted by a trusted provider — a cloud-provider
        gateway or a customer-registered federation issuer — acting without an
        Anthropic-provisioned account or service account.

        - `type: optional "federated_actor"`

          default: federated_actor

        - `provider: Aws or Azure or Gcp or Oidc`

          - `Aws object`

            Asserting party: the AWS account the organization is bound to.

            - `type: optional "aws"`

              default: aws

            - `account_id: string`

            - `signed_principal: string`

              The AWS-signed ARN of the IAM principal that requested the token.

          - `Azure object`

            Asserting party: the Azure subscription the organization is bound to.

            - `type: optional "azure"`

              default: azure

            - `subscription_id: string`

          - `Gcp object`

            Asserting party: the GCP project the organization is bound to.

            - `type: optional "gcp"`

              default: gcp

            - `project_number: string`

          - `Oidc object`

            Asserting party: a customer-registered OIDC federation issuer.

            - `type: optional "oidc"`

              default: oidc

            - `issuer: optional string or null`

              The federation issuer's URL. Null when the presented credential failed verification.

        - `ip_address: optional string or null`

        - `subject: optional string or null`

          The provider's verified identifier for the caller; its form depends on the provider.

        - `user_agent: optional string or null`

      - `AttestedDeviceActor object`

        An attested mobile device authenticated via Apple App Attest.

        - `type: optional "attested_device_actor"`

          default: attested_device_actor

        - `external_client_id: string`

        - `kid_hash: string`

        - `ip_address: optional string or null`

        - `user_agent: optional string or null`

    - `environment_id: string`

      Tagged ID of the environment the token granted access to

    - `token_id: string`

      Tagged ID of the revoked token

    - `id: optional string`

      Unique identifier for the activity e.g. 'activity_abcd1234'

    - `created_at: optional string`

      When this activity occurred.

      format: date-time

    - `organization_id: optional string or null`

      Organization ID this activity is associated with

    - `organization_uuid: optional string or null`

      Organization UUID where the activity occurred. Null when the activity is not tied to an organization (for example, login and logout events or calls to the Compliance API).

    - `workspace_id: optional string or null`

      Tagged ID of the workspace given when the token was revoked; unset when none was given, which means the organization's default workspace, if any

  - `EnvironmentUpdated object`

    An environment was updated.

    - `type: optional "environment_updated"`

      default: environment_updated

    - `actor: APIActor or UserActor or UnauthenticatedUserActor or 9 more`

      - `APIActor object`

        - `type: optional "api_actor"`

          default: api_actor

        - `api_key_id: string`

        - `ip_address: string`

        - `user_agent: string`

      - `UserActor object`

        - `type: optional "user_actor"`

          default: user_actor

        - `email_address: string`

          format: email

        - `ip_address: string`

        - `user_agent: string`

        - `user_id: string`

      - `UnauthenticatedUserActor object`

        - `type: optional "unauthenticated_user_actor"`

          default: unauthenticated_user_actor

        - `ip_address: string`

        - `user_agent: string`

        - `unauthenticated_email_address: optional string or null`

          format: email

      - `AnthropicActor object`

        - `type: optional "anthropic_actor"`

          default: anthropic_actor

        - `email_address: optional string or null`

          format: email

      - `SystemActor object`

        Automated background processing performed by Anthropic systems, acting
        without a user or customer credential.

        - `type: optional "system_actor"`

          default: system_actor

        - `service: optional string or null`

          Name of the automated process that performed the action, when known.

      - `AgentActor object`

        An agent acting under its own identity rather than a user's.

        - `type: optional "agent_actor"`

          default: agent_actor

        - `agent_id: string`

          The agent's ID, such as "cagt_01HX...".

      - `AdminAPIKeyActor object`

        - `type: optional "admin_api_key_actor"`

          default: admin_api_key_actor

        - `admin_api_key_id: string`

        - `ip_address: string`

        - `user_agent: string`

      - `ServiceAccountActor object`

        - `type: optional "service_account_actor"`

          default: service_account_actor

        - `ip_address: string`

        - `service_account_id: string`

        - `user_agent: string`

      - `ScimDirectorySyncActor object`

        - `type: optional "scim_directory_sync_actor"`

          default: scim_directory_sync_actor

        - `directory_id: string`

        - `workos_event_id: string`

        - `idp_connection_type: optional string or null`

      - `FederatedIdentityActor object`

        A federated external workload authenticated via a verified OIDC token.

        Carries the verified issuer, subject, and audience claims from the
        presented JWT.

        - `type: optional "federated_identity_actor"`

          default: federated_identity_actor

        - `issuer: string`

        - `subject: string`

        - `audience: optional array of string`

        - `ip_address: optional string or null`

        - `user_agent: optional string or null`

      - `FederatedActor object`

        An external identity asserted by a trusted provider — a cloud-provider
        gateway or a customer-registered federation issuer — acting without an
        Anthropic-provisioned account or service account.

        - `type: optional "federated_actor"`

          default: federated_actor

        - `provider: Aws or Azure or Gcp or Oidc`

          - `Aws object`

            Asserting party: the AWS account the organization is bound to.

            - `type: optional "aws"`

              default: aws

            - `account_id: string`

            - `signed_principal: string`

              The AWS-signed ARN of the IAM principal that requested the token.

          - `Azure object`

            Asserting party: the Azure subscription the organization is bound to.

            - `type: optional "azure"`

              default: azure

            - `subscription_id: string`

          - `Gcp object`

            Asserting party: the GCP project the organization is bound to.

            - `type: optional "gcp"`

              default: gcp

            - `project_number: string`

          - `Oidc object`

            Asserting party: a customer-registered OIDC federation issuer.

            - `type: optional "oidc"`

              default: oidc

            - `issuer: optional string or null`

              The federation issuer's URL. Null when the presented credential failed verification.

        - `ip_address: optional string or null`

        - `subject: optional string or null`

          The provider's verified identifier for the caller; its form depends on the provider.

        - `user_agent: optional string or null`

      - `AttestedDeviceActor object`

        An attested mobile device authenticated via Apple App Attest.

        - `type: optional "attested_device_actor"`

          default: attested_device_actor

        - `external_client_id: string`

        - `kid_hash: string`

        - `ip_address: optional string or null`

        - `user_agent: optional string or null`

    - `environment_id: string`

      Tagged ID of the updated environment

    - `updates: array of Name or Description or Visibility or 6 more`

      The field-level changes applied in this update

      - `Name object`

        The environment's name was changed; the name itself is never recorded.

        - `type: optional "name"`

          default: name

      - `Description object`

        The environment's description was changed; the description itself is never recorded.

        - `type: optional "description"`

          default: description

      - `Visibility object`

        The environment's visibility scope was changed.

        - `type: optional "visibility"`

          default: visibility

        - `current_scope: optional "account" or "organization" or "unspecified" or null`

          Visibility scope after the change.

          - `"account"`

          - `"organization"`

          - `"unspecified"`

        - `previous_scope: optional "account" or "organization" or "unspecified" or null`

          Visibility scope before the change.

          - `"account"`

          - `"organization"`

          - `"unspecified"`

      - `Network object`

        The environment's networking settings were changed: its mode, its host allowlist, or whether package-manager or MCP server egress is allowed. On older records the mode may be `package_managers_and_custom` or `custom_only`, earlier forms of `limited`.

        - `type: optional "network"`

          default: network

        - `current_value: "custom_only" or "limited" or "package_managers_and_custom" or 2 more`

          Networking mode after the change.

          - `"custom_only"`

          - `"limited"`

          - `"package_managers_and_custom"`

          - `"unrestricted"`

          - `"unspecified"`

        - `previous_value: "custom_only" or "limited" or "package_managers_and_custom" or 2 more`

          Networking mode before the change.

          - `"custom_only"`

          - `"limited"`

          - `"package_managers_and_custom"`

          - `"unrestricted"`

          - `"unspecified"`

        - `current_allow_mcp_servers: optional boolean or null`

          Whether MCP server egress is allowed after the change; unset when the new networking mode has no such setting.

        - `current_allow_package_managers: optional boolean or null`

          Whether package-manager egress is allowed after the change; unset when the new networking mode has no such setting.

        - `current_num_allowed_hosts: optional number or null`

          Number of allowlisted hosts after the change; unset when the new networking mode carries no allowlist.

        - `num_added_hosts: optional number or null`

          Number of hosts added to the allowlist; unset when either side of the change carried no allowlist.

        - `num_removed_hosts: optional number or null`

          Number of hosts removed from the allowlist; unset when either side of the change carried no allowlist.

        - `previous_allow_mcp_servers: optional boolean or null`

          Whether MCP server egress was allowed before the change; unset when the previous networking mode has no such setting.

        - `previous_allow_package_managers: optional boolean or null`

          Whether package-manager egress was allowed before the change; unset when the previous networking mode has no such setting.

        - `previous_num_allowed_hosts: optional number or null`

          Number of allowlisted hosts before the change; unset when the previous networking mode carried no allowlist.

      - `Metadata object`

        The environment's metadata was changed; only the number of keys is recorded.

        - `type: optional "metadata"`

          default: metadata

        - `current_num_keys: number`

          Number of metadata keys after the change.

        - `previous_num_keys: number`

          Number of metadata keys before the change.

      - `InitScript object`

        The environment's init script (the setup script in Claude Code) was changed; only its size and SHA-256 digest before and after are recorded.

        - `type: optional "init_script"`

          default: init_script

        - `current_sha256: string`

          SHA-256 digest (lowercase hex) of the init script's UTF-8 bytes after the change; the digest of the empty string when no script is set.

        - `current_size_bytes: number`

          Size of the init script in bytes after the change; 0 when no script is set.

        - `previous_sha256: string`

          SHA-256 digest (lowercase hex) of the init script's UTF-8 bytes before the change; the digest of the empty string when no script was set. Lets an auditor match an event to the live script and detect a swap to a different script of the same length; the script itself is never recorded.

        - `previous_size_bytes: number`

          Size of the init script in bytes before the change; 0 when no script was set.

      - `EnvironmentVariables object`

        The environment variables were changed; only key counts are recorded, never variable names or values.

        - `type: optional "environment_variables"`

          default: environment_variables

        - `current_num_keys: number`

          Number of environment variables after the change.

        - `num_added_keys: number`

          Number of environment variables added.

        - `num_changed_keys: number`

          Number of environment variables whose value changed.

        - `num_removed_keys: number`

          Number of environment variables removed.

        - `previous_num_keys: number`

          Number of environment variables before the change.

      - `Packages object`

        The environment's packages to install were changed; only distinct-spec counts across every package manager are recorded, never the specs. A version change counts as one removed and one added.

        - `type: optional "packages"`

          default: packages

        - `current_num_packages: number`

          Number of distinct package specs to install after the change.

        - `num_added_packages: number`

          Number of package specs added under any package manager.

        - `num_removed_packages: number`

          Number of package specs removed under any package manager.

        - `previous_num_packages: number`

          Number of distinct package specs to install before the change, counted across every package manager.

      - `Products object`

        The products that may start new sessions in the environment were set, or may have been where the outcome of a failed change is not known. The earlier list is not recorded.

        - `type: optional "products"`

          default: products

        - `current_products: optional array of string`

          Names of the products that may start new sessions in the environment after the change, such as `claude_tag`; empty when every product may.

    - `id: optional string`

      Unique identifier for the activity e.g. 'activity_abcd1234'

    - `created_at: optional string`

      When this activity occurred.

      format: date-time

    - `organization_id: optional string or null`

      Organization ID this activity is associated with

    - `organization_uuid: optional string or null`

      Organization UUID where the activity occurred. Null when the activity is not tied to an organization (for example, login and logout events or calls to the Compliance API).

  - `ExtraUsageBillingEnabled object`

    Usage credit billing was enabled for an organization.

    - `type: optional "extra_usage_billing_enabled"`

      default: extra_usage_billing_enabled

    - `actor: APIActor or UserActor or UnauthenticatedUserActor or 9 more`

      - `APIActor object`

        - `type: optional "api_actor"`

          default: api_actor

        - `api_key_id: string`

        - `ip_address: string`

        - `user_agent: string`

      - `UserActor object`

        - `type: optional "user_actor"`

          default: user_actor

        - `email_address: string`

          format: email

        - `ip_address: string`

        - `user_agent: string`

        - `user_id: string`

      - `UnauthenticatedUserActor object`

        - `type: optional "unauthenticated_user_actor"`

          default: unauthenticated_user_actor

        - `ip_address: string`

        - `user_agent: string`

        - `unauthenticated_email_address: optional string or null`

          format: email

      - `AnthropicActor object`

        - `type: optional "anthropic_actor"`

          default: anthropic_actor

        - `email_address: optional string or null`

          format: email

      - `SystemActor object`

        Automated background processing performed by Anthropic systems, acting
        without a user or customer credential.

        - `type: optional "system_actor"`

          default: system_actor

        - `service: optional string or null`

          Name of the automated process that performed the action, when known.

      - `AgentActor object`

        An agent acting under its own identity rather than a user's.

        - `type: optional "agent_actor"`

          default: agent_actor

        - `agent_id: string`

          The agent's ID, such as "cagt_01HX...".

      - `AdminAPIKeyActor object`

        - `type: optional "admin_api_key_actor"`

          default: admin_api_key_actor

        - `admin_api_key_id: string`

        - `ip_address: string`

        - `user_agent: string`

      - `ServiceAccountActor object`

        - `type: optional "service_account_actor"`

          default: service_account_actor

        - `ip_address: string`

        - `service_account_id: string`

        - `user_agent: string`

      - `ScimDirectorySyncActor object`

        - `type: optional "scim_directory_sync_actor"`

          default: scim_directory_sync_actor

        - `directory_id: string`

        - `workos_event_id: string`

        - `idp_connection_type: optional string or null`

      - `FederatedIdentityActor object`

        A federated external workload authenticated via a verified OIDC token.

        Carries the verified issuer, subject, and audience claims from the
        presented JWT.

        - `type: optional "federated_identity_actor"`

          default: federated_identity_actor

        - `issuer: string`

        - `subject: string`

        - `audience: optional array of string`

        - `ip_address: optional string or null`

        - `user_agent: optional string or null`

      - `FederatedActor object`

        An external identity asserted by a trusted provider — a cloud-provider
        gateway or a customer-registered federation issuer — acting without an
        Anthropic-provisioned account or service account.

        - `type: optional "federated_actor"`

          default: federated_actor

        - `provider: Aws or Azure or Gcp or Oidc`

          - `Aws object`

            Asserting party: the AWS account the organization is bound to.

            - `type: optional "aws"`

              default: aws

            - `account_id: string`

            - `signed_principal: string`

              The AWS-signed ARN of the IAM principal that requested the token.

          - `Azure object`

            Asserting party: the Azure subscription the organization is bound to.

            - `type: optional "azure"`

              default: azure

            - `subscription_id: string`

          - `Gcp object`

            Asserting party: the GCP project the organization is bound to.

            - `type: optional "gcp"`

              default: gcp

            - `project_number: string`

          - `Oidc object`

            Asserting party: a customer-registered OIDC federation issuer.

            - `type: optional "oidc"`

              default: oidc

            - `issuer: optional string or null`

              The federation issuer's URL. Null when the presented credential failed verification.

        - `ip_address: optional string or null`

        - `subject: optional string or null`

          The provider's verified identifier for the caller; its form depends on the provider.

        - `user_agent: optional string or null`

      - `AttestedDeviceActor object`

        An attested mobile device authenticated via Apple App Attest.

        - `type: optional "attested_device_actor"`

          default: attested_device_actor

        - `external_client_id: string`

        - `kid_hash: string`

        - `ip_address: optional string or null`

        - `user_agent: optional string or null`

    - `id: optional string`

      Unique identifier for the activity e.g. 'activity_abcd1234'

    - `created_at: optional string`

      When this activity occurred.

      format: date-time

    - `organization_id: optional string or null`

      Organization ID this activity is associated with

    - `organization_uuid: optional string or null`

      Organization UUID where the activity occurred. Null when the activity is not tied to an organization (for example, login and logout events or calls to the Compliance API).

  - `ExtraUsageCreditGranted object`

    A promotional usage credit grant was claimed.

    - `type: optional "extra_usage_credit_granted"`

      default: extra_usage_credit_granted

    - `actor: APIActor or UserActor or UnauthenticatedUserActor or 9 more`

      - `APIActor object`

        - `type: optional "api_actor"`

          default: api_actor

        - `api_key_id: string`

        - `ip_address: string`

        - `user_agent: string`

      - `UserActor object`

        - `type: optional "user_actor"`

          default: user_actor

        - `email_address: string`

          format: email

        - `ip_address: string`

        - `user_agent: string`

        - `user_id: string`

      - `UnauthenticatedUserActor object`

        - `type: optional "unauthenticated_user_actor"`

          default: unauthenticated_user_actor

        - `ip_address: string`

        - `user_agent: string`

        - `unauthenticated_email_address: optional string or null`

          format: email

      - `AnthropicActor object`

        - `type: optional "anthropic_actor"`

          default: anthropic_actor

        - `email_address: optional string or null`

          format: email

      - `SystemActor object`

        Automated background processing performed by Anthropic systems, acting
        without a user or customer credential.

        - `type: optional "system_actor"`

          default: system_actor

        - `service: optional string or null`

          Name of the automated process that performed the action, when known.

      - `AgentActor object`

        An agent acting under its own identity rather than a user's.

        - `type: optional "agent_actor"`

          default: agent_actor

        - `agent_id: string`

          The agent's ID, such as "cagt_01HX...".

      - `AdminAPIKeyActor object`

        - `type: optional "admin_api_key_actor"`

          default: admin_api_key_actor

        - `admin_api_key_id: string`

        - `ip_address: string`

        - `user_agent: string`

      - `ServiceAccountActor object`

        - `type: optional "service_account_actor"`

          default: service_account_actor

        - `ip_address: string`

        - `service_account_id: string`

        - `user_agent: string`

      - `ScimDirectorySyncActor object`

        - `type: optional "scim_directory_sync_actor"`

          default: scim_directory_sync_actor

        - `directory_id: string`

        - `workos_event_id: string`

        - `idp_connection_type: optional string or null`

      - `FederatedIdentityActor object`

        A federated external workload authenticated via a verified OIDC token.

        Carries the verified issuer, subject, and audience claims from the
        presented JWT.

        - `type: optional "federated_identity_actor"`

          default: federated_identity_actor

        - `issuer: string`

        - `subject: string`

        - `audience: optional array of string`

        - `ip_address: optional string or null`

        - `user_agent: optional string or null`

      - `FederatedActor object`

        An external identity asserted by a trusted provider — a cloud-provider
        gateway or a customer-registered federation issuer — acting without an
        Anthropic-provisioned account or service account.

        - `type: optional "federated_actor"`

          default: federated_actor

        - `provider: Aws or Azure or Gcp or Oidc`

          - `Aws object`

            Asserting party: the AWS account the organization is bound to.

            - `type: optional "aws"`

              default: aws

            - `account_id: string`

            - `signed_principal: string`

              The AWS-signed ARN of the IAM principal that requested the token.

          - `Azure object`

            Asserting party: the Azure subscription the organization is bound to.

            - `type: optional "azure"`

              default: azure

            - `subscription_id: string`

          - `Gcp object`

            Asserting party: the GCP project the organization is bound to.

            - `type: optional "gcp"`

              default: gcp

            - `project_number: string`

          - `Oidc object`

            Asserting party: a customer-registered OIDC federation issuer.

            - `type: optional "oidc"`

              default: oidc

            - `issuer: optional string or null`

              The federation issuer's URL. Null when the presented credential failed verification.

        - `ip_address: optional string or null`

        - `subject: optional string or null`

          The provider's verified identifier for the caller; its form depends on the provider.

        - `user_agent: optional string or null`

      - `AttestedDeviceActor object`

        An attested mobile device authenticated via Apple App Attest.

        - `type: optional "attested_device_actor"`

          default: attested_device_actor

        - `external_client_id: string`

        - `kid_hash: string`

        - `ip_address: optional string or null`

        - `user_agent: optional string or null`

    - `id: optional string`

      Unique identifier for the activity e.g. 'activity_abcd1234'

    - `created_at: optional string`

      When this activity occurred.

      format: date-time

    - `organization_id: optional string or null`

      Organization ID this activity is associated with

    - `organization_uuid: optional string or null`

      Organization UUID where the activity occurred. Null when the activity is not tied to an organization (for example, login and logout events or calls to the Compliance API).

  - `ExtraUsageSpendLimitCreated object`

    Usage credit spend limit was created.

    - `type: optional "extra_usage_spend_limit_created"`

      default: extra_usage_spend_limit_created

    - `actor: APIActor or UserActor or UnauthenticatedUserActor or 9 more`

      - `APIActor object`

        - `type: optional "api_actor"`

          default: api_actor

        - `api_key_id: string`

        - `ip_address: string`

        - `user_agent: string`

      - `UserActor object`

        - `type: optional "user_actor"`

          default: user_actor

        - `email_address: string`

          format: email

        - `ip_address: string`

        - `user_agent: string`

        - `user_id: string`

      - `UnauthenticatedUserActor object`

        - `type: optional "unauthenticated_user_actor"`

          default: unauthenticated_user_actor

        - `ip_address: string`

        - `user_agent: string`

        - `unauthenticated_email_address: optional string or null`

          format: email

      - `AnthropicActor object`

        - `type: optional "anthropic_actor"`

          default: anthropic_actor

        - `email_address: optional string or null`

          format: email

      - `SystemActor object`

        Automated background processing performed by Anthropic systems, acting
        without a user or customer credential.

        - `type: optional "system_actor"`

          default: system_actor

        - `service: optional string or null`

          Name of the automated process that performed the action, when known.

      - `AgentActor object`

        An agent acting under its own identity rather than a user's.

        - `type: optional "agent_actor"`

          default: agent_actor

        - `agent_id: string`

          The agent's ID, such as "cagt_01HX...".

      - `AdminAPIKeyActor object`

        - `type: optional "admin_api_key_actor"`

          default: admin_api_key_actor

        - `admin_api_key_id: string`

        - `ip_address: string`

        - `user_agent: string`

      - `ServiceAccountActor object`

        - `type: optional "service_account_actor"`

          default: service_account_actor

        - `ip_address: string`

        - `service_account_id: string`

        - `user_agent: string`

      - `ScimDirectorySyncActor object`

        - `type: optional "scim_directory_sync_actor"`

          default: scim_directory_sync_actor

        - `directory_id: string`

        - `workos_event_id: string`

        - `idp_connection_type: optional string or null`

      - `FederatedIdentityActor object`

        A federated external workload authenticated via a verified OIDC token.

        Carries the verified issuer, subject, and audience claims from the
        presented JWT.

        - `type: optional "federated_identity_actor"`

          default: federated_identity_actor

        - `issuer: string`

        - `subject: string`

        - `audience: optional array of string`

        - `ip_address: optional string or null`

        - `user_agent: optional string or null`

      - `FederatedActor object`

        An external identity asserted by a trusted provider — a cloud-provider
        gateway or a customer-registered federation issuer — acting without an
        Anthropic-provisioned account or service account.

        - `type: optional "federated_actor"`

          default: federated_actor

        - `provider: Aws or Azure or Gcp or Oidc`

          - `Aws object`

            Asserting party: the AWS account the organization is bound to.

            - `type: optional "aws"`

              default: aws

            - `account_id: string`

            - `signed_principal: string`

              The AWS-signed ARN of the IAM principal that requested the token.

          - `Azure object`

            Asserting party: the Azure subscription the organization is bound to.

            - `type: optional "azure"`

              default: azure

            - `subscription_id: string`

          - `Gcp object`

            Asserting party: the GCP project the organization is bound to.

            - `type: optional "gcp"`

              default: gcp

            - `project_number: string`

          - `Oidc object`

            Asserting party: a customer-registered OIDC federation issuer.

            - `type: optional "oidc"`

              default: oidc

            - `issuer: optional string or null`

              The federation issuer's URL. Null when the presented credential failed verification.

        - `ip_address: optional string or null`

        - `subject: optional string or null`

          The provider's verified identifier for the caller; its form depends on the provider.

        - `user_agent: optional string or null`

      - `AttestedDeviceActor object`

        An attested mobile device authenticated via Apple App Attest.

        - `type: optional "attested_device_actor"`

          default: attested_device_actor

        - `external_client_id: string`

        - `kid_hash: string`

        - `ip_address: optional string or null`

        - `user_agent: optional string or null`

    - `id: optional string`

      Unique identifier for the activity e.g. 'activity_abcd1234'

    - `amount: optional number or null`

      The monthly credit limit amount in minor units (e.g. cents).

    - `created_at: optional string`

      When this activity occurred.

      format: date-time

    - `is_enabled: optional boolean or null`

      Whether the spend limit is enabled.

    - `limit_type: optional string or null`

      The type of spend limit created (e.g. organization, seat_tier, member, service, group).

    - `organization_id: optional string or null`

      Organization ID this activity is associated with

    - `organization_uuid: optional string or null`

      Organization UUID where the activity occurred. Null when the activity is not tied to an organization (for example, login and logout events or calls to the Compliance API).

    - `spend_limit_id: optional string or null`

      Tagged ID of the spend limit.

    - `user_id: optional string or null`

      **Deprecated**

      Deprecated. Tagged ID of the admin who performed the action — not the target member. Use `spend_limit_id` to look up the target member.

  - `ExtraUsageSpendLimitDeleted object`

    Usage credit spend limit was deleted.

    - `type: optional "extra_usage_spend_limit_deleted"`

      default: extra_usage_spend_limit_deleted

    - `actor: APIActor or UserActor or UnauthenticatedUserActor or 9 more`

      - `APIActor object`

        - `type: optional "api_actor"`

          default: api_actor

        - `api_key_id: string`

        - `ip_address: string`

        - `user_agent: string`

      - `UserActor object`

        - `type: optional "user_actor"`

          default: user_actor

        - `email_address: string`

          format: email

        - `ip_address: string`

        - `user_agent: string`

        - `user_id: string`

      - `UnauthenticatedUserActor object`

        - `type: optional "unauthenticated_user_actor"`

          default: unauthenticated_user_actor

        - `ip_address: string`

        - `user_agent: string`

        - `unauthenticated_email_address: optional string or null`

          format: email

      - `AnthropicActor object`

        - `type: optional "anthropic_actor"`

          default: anthropic_actor

        - `email_address: optional string or null`

          format: email

      - `SystemActor object`

        Automated background processing performed by Anthropic systems, acting
        without a user or customer credential.

        - `type: optional "system_actor"`

          default: system_actor

        - `service: optional string or null`

          Name of the automated process that performed the action, when known.

      - `AgentActor object`

        An agent acting under its own identity rather than a user's.

        - `type: optional "agent_actor"`

          default: agent_actor

        - `agent_id: string`

          The agent's ID, such as "cagt_01HX...".

      - `AdminAPIKeyActor object`

        - `type: optional "admin_api_key_actor"`

          default: admin_api_key_actor

        - `admin_api_key_id: string`

        - `ip_address: string`

        - `user_agent: string`

      - `ServiceAccountActor object`

        - `type: optional "service_account_actor"`

          default: service_account_actor

        - `ip_address: string`

        - `service_account_id: string`

        - `user_agent: string`

      - `ScimDirectorySyncActor object`

        - `type: optional "scim_directory_sync_actor"`

          default: scim_directory_sync_actor

        - `directory_id: string`

        - `workos_event_id: string`

        - `idp_connection_type: optional string or null`

      - `FederatedIdentityActor object`

        A federated external workload authenticated via a verified OIDC token.

        Carries the verified issuer, subject, and audience claims from the
        presented JWT.

        - `type: optional "federated_identity_actor"`

          default: federated_identity_actor

        - `issuer: string`

        - `subject: string`

        - `audience: optional array of string`

        - `ip_address: optional string or null`

        - `user_agent: optional string or null`

      - `FederatedActor object`

        An external identity asserted by a trusted provider — a cloud-provider
        gateway or a customer-registered federation issuer — acting without an
        Anthropic-provisioned account or service account.

        - `type: optional "federated_actor"`

          default: federated_actor

        - `provider: Aws or Azure or Gcp or Oidc`

          - `Aws object`

            Asserting party: the AWS account the organization is bound to.

            - `type: optional "aws"`

              default: aws

            - `account_id: string`

            - `signed_principal: string`

              The AWS-signed ARN of the IAM principal that requested the token.

          - `Azure object`

            Asserting party: the Azure subscription the organization is bound to.

            - `type: optional "azure"`

              default: azure

            - `subscription_id: string`

          - `Gcp object`

            Asserting party: the GCP project the organization is bound to.

            - `type: optional "gcp"`

              default: gcp

            - `project_number: string`

          - `Oidc object`

            Asserting party: a customer-registered OIDC federation issuer.

            - `type: optional "oidc"`

              default: oidc

            - `issuer: optional string or null`

              The federation issuer's URL. Null when the presented credential failed verification.

        - `ip_address: optional string or null`

        - `subject: optional string or null`

          The provider's verified identifier for the caller; its form depends on the provider.

        - `user_agent: optional string or null`

      - `AttestedDeviceActor object`

        An attested mobile device authenticated via Apple App Attest.

        - `type: optional "attested_device_actor"`

          default: attested_device_actor

        - `external_client_id: string`

        - `kid_hash: string`

        - `ip_address: optional string or null`

        - `user_agent: optional string or null`

    - `id: optional string`

      Unique identifier for the activity e.g. 'activity_abcd1234'

    - `created_at: optional string`

      When this activity occurred.

      format: date-time

    - `organization_id: optional string or null`

      Organization ID this activity is associated with

    - `organization_uuid: optional string or null`

      Organization UUID where the activity occurred. Null when the activity is not tied to an organization (for example, login and logout events or calls to the Compliance API).

    - `spend_limit_id: optional string or null`

      Tagged ID of the spend limit.

    - `user_id: optional string or null`

      **Deprecated**

      Deprecated. Tagged ID of the admin who performed the action — not the target member. Use `spend_limit_id` to look up the target member.

  - `ExtraUsageSpendLimitIncreaseRequestApproved object`

    A usage credit spend limit increase request was approved.

    - `type: optional "extra_usage_spend_limit_increase_request_approved"`

      default: extra_usage_spend_limit_increase_request_approved

    - `actor: APIActor or UserActor or UnauthenticatedUserActor or 9 more`

      - `APIActor object`

        - `type: optional "api_actor"`

          default: api_actor

        - `api_key_id: string`

        - `ip_address: string`

        - `user_agent: string`

      - `UserActor object`

        - `type: optional "user_actor"`

          default: user_actor

        - `email_address: string`

          format: email

        - `ip_address: string`

        - `user_agent: string`

        - `user_id: string`

      - `UnauthenticatedUserActor object`

        - `type: optional "unauthenticated_user_actor"`

          default: unauthenticated_user_actor

        - `ip_address: string`

        - `user_agent: string`

        - `unauthenticated_email_address: optional string or null`

          format: email

      - `AnthropicActor object`

        - `type: optional "anthropic_actor"`

          default: anthropic_actor

        - `email_address: optional string or null`

          format: email

      - `SystemActor object`

        Automated background processing performed by Anthropic systems, acting
        without a user or customer credential.

        - `type: optional "system_actor"`

          default: system_actor

        - `service: optional string or null`

          Name of the automated process that performed the action, when known.

      - `AgentActor object`

        An agent acting under its own identity rather than a user's.

        - `type: optional "agent_actor"`

          default: agent_actor

        - `agent_id: string`

          The agent's ID, such as "cagt_01HX...".

      - `AdminAPIKeyActor object`

        - `type: optional "admin_api_key_actor"`

          default: admin_api_key_actor

        - `admin_api_key_id: string`

        - `ip_address: string`

        - `user_agent: string`

      - `ServiceAccountActor object`

        - `type: optional "service_account_actor"`

          default: service_account_actor

        - `ip_address: string`

        - `service_account_id: string`

        - `user_agent: string`

      - `ScimDirectorySyncActor object`

        - `type: optional "scim_directory_sync_actor"`

          default: scim_directory_sync_actor

        - `directory_id: string`

        - `workos_event_id: string`

        - `idp_connection_type: optional string or null`

      - `FederatedIdentityActor object`

        A federated external workload authenticated via a verified OIDC token.

        Carries the verified issuer, subject, and audience claims from the
        presented JWT.

        - `type: optional "federated_identity_actor"`

          default: federated_identity_actor

        - `issuer: string`

        - `subject: string`

        - `audience: optional array of string`

        - `ip_address: optional string or null`

        - `user_agent: optional string or null`

      - `FederatedActor object`

        An external identity asserted by a trusted provider — a cloud-provider
        gateway or a customer-registered federation issuer — acting without an
        Anthropic-provisioned account or service account.

        - `type: optional "federated_actor"`

          default: federated_actor

        - `provider: Aws or Azure or Gcp or Oidc`

          - `Aws object`

            Asserting party: the AWS account the organization is bound to.

            - `type: optional "aws"`

              default: aws

            - `account_id: string`

            - `signed_principal: string`

              The AWS-signed ARN of the IAM principal that requested the token.

          - `Azure object`

            Asserting party: the Azure subscription the organization is bound to.

            - `type: optional "azure"`

              default: azure

            - `subscription_id: string`

          - `Gcp object`

            Asserting party: the GCP project the organization is bound to.

            - `type: optional "gcp"`

              default: gcp

            - `project_number: string`

          - `Oidc object`

            Asserting party: a customer-registered OIDC federation issuer.

            - `type: optional "oidc"`

              default: oidc

            - `issuer: optional string or null`

              The federation issuer's URL. Null when the presented credential failed verification.

        - `ip_address: optional string or null`

        - `subject: optional string or null`

          The provider's verified identifier for the caller; its form depends on the provider.

        - `user_agent: optional string or null`

      - `AttestedDeviceActor object`

        An attested mobile device authenticated via Apple App Attest.

        - `type: optional "attested_device_actor"`

          default: attested_device_actor

        - `external_client_id: string`

        - `kid_hash: string`

        - `ip_address: optional string or null`

        - `user_agent: optional string or null`

    - `id: optional string`

      Unique identifier for the activity e.g. 'activity_abcd1234'

    - `amount: optional number or null`

      The approved spend limit amount in minor units (e.g. cents).

    - `created_at: optional string`

      When this activity occurred.

      format: date-time

    - `organization_id: optional string or null`

      Organization ID this activity is associated with

    - `organization_uuid: optional string or null`

      Organization UUID where the activity occurred. Null when the activity is not tied to an organization (for example, login and logout events or calls to the Compliance API).

    - `requester_user_id: optional string or null`

      Tagged ID of the member who requested the increase, e.g. "user_01HX...".

    - `spend_limit_id: optional string or null`

      Tagged ID of the member's spend limit that the approval created or updated.

    - `spend_limit_increase_request_id: optional string or null`

      Tagged ID of the spend limit increase request that was approved.

  - `ExtraUsageSpendLimitIncreaseRequestDenied object`

    A usage credit spend limit increase request was denied.

    - `type: optional "extra_usage_spend_limit_increase_request_denied"`

      default: extra_usage_spend_limit_increase_request_denied

    - `actor: APIActor or UserActor or UnauthenticatedUserActor or 9 more`

      - `APIActor object`

        - `type: optional "api_actor"`

          default: api_actor

        - `api_key_id: string`

        - `ip_address: string`

        - `user_agent: string`

      - `UserActor object`

        - `type: optional "user_actor"`

          default: user_actor

        - `email_address: string`

          format: email

        - `ip_address: string`

        - `user_agent: string`

        - `user_id: string`

      - `UnauthenticatedUserActor object`

        - `type: optional "unauthenticated_user_actor"`

          default: unauthenticated_user_actor

        - `ip_address: string`

        - `user_agent: string`

        - `unauthenticated_email_address: optional string or null`

          format: email

      - `AnthropicActor object`

        - `type: optional "anthropic_actor"`

          default: anthropic_actor

        - `email_address: optional string or null`

          format: email

      - `SystemActor object`

        Automated background processing performed by Anthropic systems, acting
        without a user or customer credential.

        - `type: optional "system_actor"`

          default: system_actor

        - `service: optional string or null`

          Name of the automated process that performed the action, when known.

      - `AgentActor object`

        An agent acting under its own identity rather than a user's.

        - `type: optional "agent_actor"`

          default: agent_actor

        - `agent_id: string`

          The agent's ID, such as "cagt_01HX...".

      - `AdminAPIKeyActor object`

        - `type: optional "admin_api_key_actor"`

          default: admin_api_key_actor

        - `admin_api_key_id: string`

        - `ip_address: string`

        - `user_agent: string`

      - `ServiceAccountActor object`

        - `type: optional "service_account_actor"`

          default: service_account_actor

        - `ip_address: string`

        - `service_account_id: string`

        - `user_agent: string`

      - `ScimDirectorySyncActor object`

        - `type: optional "scim_directory_sync_actor"`

          default: scim_directory_sync_actor

        - `directory_id: string`

        - `workos_event_id: string`

        - `idp_connection_type: optional string or null`

      - `FederatedIdentityActor object`

        A federated external workload authenticated via a verified OIDC token.

        Carries the verified issuer, subject, and audience claims from the
        presented JWT.

        - `type: optional "federated_identity_actor"`

          default: federated_identity_actor

        - `issuer: string`

        - `subject: string`

        - `audience: optional array of string`

        - `ip_address: optional string or null`

        - `user_agent: optional string or null`

      - `FederatedActor object`

        An external identity asserted by a trusted provider — a cloud-provider
        gateway or a customer-registered federation issuer — acting without an
        Anthropic-provisioned account or service account.

        - `type: optional "federated_actor"`

          default: federated_actor

        - `provider: Aws or Azure or Gcp or Oidc`

          - `Aws object`

            Asserting party: the AWS account the organization is bound to.

            - `type: optional "aws"`

              default: aws

            - `account_id: string`

            - `signed_principal: string`

              The AWS-signed ARN of the IAM principal that requested the token.

          - `Azure object`

            Asserting party: the Azure subscription the organization is bound to.

            - `type: optional "azure"`

              default: azure

            - `subscription_id: string`

          - `Gcp object`

            Asserting party: the GCP project the organization is bound to.

            - `type: optional "gcp"`

              default: gcp

            - `project_number: string`

          - `Oidc object`

            Asserting party: a customer-registered OIDC federation issuer.

            - `type: optional "oidc"`

              default: oidc

            - `issuer: optional string or null`

              The federation issuer's URL. Null when the presented credential failed verification.

        - `ip_address: optional string or null`

        - `subject: optional string or null`

          The provider's verified identifier for the caller; its form depends on the provider.

        - `user_agent: optional string or null`

      - `AttestedDeviceActor object`

        An attested mobile device authenticated via Apple App Attest.

        - `type: optional "attested_device_actor"`

          default: attested_device_actor

        - `external_client_id: string`

        - `kid_hash: string`

        - `ip_address: optional string or null`

        - `user_agent: optional string or null`

    - `id: optional string`

      Unique identifier for the activity e.g. 'activity_abcd1234'

    - `created_at: optional string`

      When this activity occurred.

      format: date-time

    - `organization_id: optional string or null`

      Organization ID this activity is associated with

    - `organization_uuid: optional string or null`

      Organization UUID where the activity occurred. Null when the activity is not tied to an organization (for example, login and logout events or calls to the Compliance API).

    - `requester_user_id: optional string or null`

      Tagged ID of the member who requested the increase, e.g. "user_01HX...".

    - `spend_limit_increase_request_id: optional string or null`

      Tagged ID of the spend limit increase request that was denied.

  - `ExtraUsageSpendLimitUpdated object`

    Usage credit spend limit was updated.

    - `type: optional "extra_usage_spend_limit_updated"`

      default: extra_usage_spend_limit_updated

    - `actor: APIActor or UserActor or UnauthenticatedUserActor or 9 more`

      - `APIActor object`

        - `type: optional "api_actor"`

          default: api_actor

        - `api_key_id: string`

        - `ip_address: string`

        - `user_agent: string`

      - `UserActor object`

        - `type: optional "user_actor"`

          default: user_actor

        - `email_address: string`

          format: email

        - `ip_address: string`

        - `user_agent: string`

        - `user_id: string`

      - `UnauthenticatedUserActor object`

        - `type: optional "unauthenticated_user_actor"`

          default: unauthenticated_user_actor

        - `ip_address: string`

        - `user_agent: string`

        - `unauthenticated_email_address: optional string or null`

          format: email

      - `AnthropicActor object`

        - `type: optional "anthropic_actor"`

          default: anthropic_actor

        - `email_address: optional string or null`

          format: email

      - `SystemActor object`

        Automated background processing performed by Anthropic systems, acting
        without a user or customer credential.

        - `type: optional "system_actor"`

          default: system_actor

        - `service: optional string or null`

          Name of the automated process that performed the action, when known.

      - `AgentActor object`

        An agent acting under its own identity rather than a user's.

        - `type: optional "agent_actor"`

          default: agent_actor

        - `agent_id: string`

          The agent's ID, such as "cagt_01HX...".

      - `AdminAPIKeyActor object`

        - `type: optional "admin_api_key_actor"`

          default: admin_api_key_actor

        - `admin_api_key_id: string`

        - `ip_address: string`

        - `user_agent: string`

      - `ServiceAccountActor object`

        - `type: optional "service_account_actor"`

          default: service_account_actor

        - `ip_address: string`

        - `service_account_id: string`

        - `user_agent: string`

      - `ScimDirectorySyncActor object`

        - `type: optional "scim_directory_sync_actor"`

          default: scim_directory_sync_actor

        - `directory_id: string`

        - `workos_event_id: string`

        - `idp_connection_type: optional string or null`

      - `FederatedIdentityActor object`

        A federated external workload authenticated via a verified OIDC token.

        Carries the verified issuer, subject, and audience claims from the
        presented JWT.

        - `type: optional "federated_identity_actor"`

          default: federated_identity_actor

        - `issuer: string`

        - `subject: string`

        - `audience: optional array of string`

        - `ip_address: optional string or null`

        - `user_agent: optional string or null`

      - `FederatedActor object`

        An external identity asserted by a trusted provider — a cloud-provider
        gateway or a customer-registered federation issuer — acting without an
        Anthropic-provisioned account or service account.

        - `type: optional "federated_actor"`

          default: federated_actor

        - `provider: Aws or Azure or Gcp or Oidc`

          - `Aws object`

            Asserting party: the AWS account the organization is bound to.

            - `type: optional "aws"`

              default: aws

            - `account_id: string`

            - `signed_principal: string`

              The AWS-signed ARN of the IAM principal that requested the token.

          - `Azure object`

            Asserting party: the Azure subscription the organization is bound to.

            - `type: optional "azure"`

              default: azure

            - `subscription_id: string`

          - `Gcp object`

            Asserting party: the GCP project the organization is bound to.

            - `type: optional "gcp"`

              default: gcp

            - `project_number: string`

          - `Oidc object`

            Asserting party: a customer-registered OIDC federation issuer.

            - `type: optional "oidc"`

              default: oidc

            - `issuer: optional string or null`

              The federation issuer's URL. Null when the presented credential failed verification.

        - `ip_address: optional string or null`

        - `subject: optional string or null`

          The provider's verified identifier for the caller; its form depends on the provider.

        - `user_agent: optional string or null`

      - `AttestedDeviceActor object`

        An attested mobile device authenticated via Apple App Attest.

        - `type: optional "attested_device_actor"`

          default: attested_device_actor

        - `external_client_id: string`

        - `kid_hash: string`

        - `ip_address: optional string or null`

        - `user_agent: optional string or null`

    - `id: optional string`

      Unique identifier for the activity e.g. 'activity_abcd1234'

    - `amount: optional number or null`

      The new monthly credit limit amount in minor units (e.g. cents).

    - `created_at: optional string`

      When this activity occurred.

      format: date-time

    - `is_enabled: optional boolean or null`

      Whether the spend limit is enabled.

    - `limit_type: optional string or null`

      The type of spend limit updated (e.g. organization, seat_tier, member, service, group).

    - `organization_id: optional string or null`

      Organization ID this activity is associated with

    - `organization_uuid: optional string or null`

      Organization UUID where the activity occurred. Null when the activity is not tied to an organization (for example, login and logout events or calls to the Compliance API).

    - `spend_limit_id: optional string or null`

      Tagged ID of the spend limit.

    - `user_id: optional string or null`

      **Deprecated**

      Deprecated. Tagged ID of the admin who performed the action — not the target member. Use `spend_limit_id` to look up the target member.

  - `ClaudeFileDeleted object`

    A file was deleted.

    - `type: optional "claude_file_deleted"`

      default: claude_file_deleted

    - `actor: APIActor or UserActor or UnauthenticatedUserActor or 9 more`

      - `APIActor object`

        - `type: optional "api_actor"`

          default: api_actor

        - `api_key_id: string`

        - `ip_address: string`

        - `user_agent: string`

      - `UserActor object`

        - `type: optional "user_actor"`

          default: user_actor

        - `email_address: string`

          format: email

        - `ip_address: string`

        - `user_agent: string`

        - `user_id: string`

      - `UnauthenticatedUserActor object`

        - `type: optional "unauthenticated_user_actor"`

          default: unauthenticated_user_actor

        - `ip_address: string`

        - `user_agent: string`

        - `unauthenticated_email_address: optional string or null`

          format: email

      - `AnthropicActor object`

        - `type: optional "anthropic_actor"`

          default: anthropic_actor

        - `email_address: optional string or null`

          format: email

      - `SystemActor object`

        Automated background processing performed by Anthropic systems, acting
        without a user or customer credential.

        - `type: optional "system_actor"`

          default: system_actor

        - `service: optional string or null`

          Name of the automated process that performed the action, when known.

      - `AgentActor object`

        An agent acting under its own identity rather than a user's.

        - `type: optional "agent_actor"`

          default: agent_actor

        - `agent_id: string`

          The agent's ID, such as "cagt_01HX...".

      - `AdminAPIKeyActor object`

        - `type: optional "admin_api_key_actor"`

          default: admin_api_key_actor

        - `admin_api_key_id: string`

        - `ip_address: string`

        - `user_agent: string`

      - `ServiceAccountActor object`

        - `type: optional "service_account_actor"`

          default: service_account_actor

        - `ip_address: string`

        - `service_account_id: string`

        - `user_agent: string`

      - `ScimDirectorySyncActor object`

        - `type: optional "scim_directory_sync_actor"`

          default: scim_directory_sync_actor

        - `directory_id: string`

        - `workos_event_id: string`

        - `idp_connection_type: optional string or null`

      - `FederatedIdentityActor object`

        A federated external workload authenticated via a verified OIDC token.

        Carries the verified issuer, subject, and audience claims from the
        presented JWT.

        - `type: optional "federated_identity_actor"`

          default: federated_identity_actor

        - `issuer: string`

        - `subject: string`

        - `audience: optional array of string`

        - `ip_address: optional string or null`

        - `user_agent: optional string or null`

      - `FederatedActor object`

        An external identity asserted by a trusted provider — a cloud-provider
        gateway or a customer-registered federation issuer — acting without an
        Anthropic-provisioned account or service account.

        - `type: optional "federated_actor"`

          default: federated_actor

        - `provider: Aws or Azure or Gcp or Oidc`

          - `Aws object`

            Asserting party: the AWS account the organization is bound to.

            - `type: optional "aws"`

              default: aws

            - `account_id: string`

            - `signed_principal: string`

              The AWS-signed ARN of the IAM principal that requested the token.

          - `Azure object`

            Asserting party: the Azure subscription the organization is bound to.

            - `type: optional "azure"`

              default: azure

            - `subscription_id: string`

          - `Gcp object`

            Asserting party: the GCP project the organization is bound to.

            - `type: optional "gcp"`

              default: gcp

            - `project_number: string`

          - `Oidc object`

            Asserting party: a customer-registered OIDC federation issuer.

            - `type: optional "oidc"`

              default: oidc

            - `issuer: optional string or null`

              The federation issuer's URL. Null when the presented credential failed verification.

        - `ip_address: optional string or null`

        - `subject: optional string or null`

          The provider's verified identifier for the caller; its form depends on the provider.

        - `user_agent: optional string or null`

      - `AttestedDeviceActor object`

        An attested mobile device authenticated via Apple App Attest.

        - `type: optional "attested_device_actor"`

          default: attested_device_actor

        - `external_client_id: string`

        - `kid_hash: string`

        - `ip_address: optional string or null`

        - `user_agent: optional string or null`

    - `claude_file_id: string`

      Tagged ID of the file that was deleted, e.g. "claude_file_01HX...".

    - `id: optional string`

      Unique identifier for the activity e.g. 'activity_abcd1234'

    - `created_at: optional string`

      When this activity occurred.

      format: date-time

    - `organization_id: optional string or null`

      Organization ID this activity is associated with

    - `organization_uuid: optional string or null`

      Organization UUID where the activity occurred. Null when the activity is not tied to an organization (for example, login and logout events or calls to the Compliance API).

    - `filename: optional string or null`

      **Deprecated**

      No longer populated. The name can't be looked up once the file is deleted.

  - `ClaudeFileUploaded object`

    A file was uploaded.

    - `type: optional "claude_file_uploaded"`

      default: claude_file_uploaded

    - `actor: APIActor or UserActor or UnauthenticatedUserActor or 9 more`

      - `APIActor object`

        - `type: optional "api_actor"`

          default: api_actor

        - `api_key_id: string`

        - `ip_address: string`

        - `user_agent: string`

      - `UserActor object`

        - `type: optional "user_actor"`

          default: user_actor

        - `email_address: string`

          format: email

        - `ip_address: string`

        - `user_agent: string`

        - `user_id: string`

      - `UnauthenticatedUserActor object`

        - `type: optional "unauthenticated_user_actor"`

          default: unauthenticated_user_actor

        - `ip_address: string`

        - `user_agent: string`

        - `unauthenticated_email_address: optional string or null`

          format: email

      - `AnthropicActor object`

        - `type: optional "anthropic_actor"`

          default: anthropic_actor

        - `email_address: optional string or null`

          format: email

      - `SystemActor object`

        Automated background processing performed by Anthropic systems, acting
        without a user or customer credential.

        - `type: optional "system_actor"`

          default: system_actor

        - `service: optional string or null`

          Name of the automated process that performed the action, when known.

      - `AgentActor object`

        An agent acting under its own identity rather than a user's.

        - `type: optional "agent_actor"`

          default: agent_actor

        - `agent_id: string`

          The agent's ID, such as "cagt_01HX...".

      - `AdminAPIKeyActor object`

        - `type: optional "admin_api_key_actor"`

          default: admin_api_key_actor

        - `admin_api_key_id: string`

        - `ip_address: string`

        - `user_agent: string`

      - `ServiceAccountActor object`

        - `type: optional "service_account_actor"`

          default: service_account_actor

        - `ip_address: string`

        - `service_account_id: string`

        - `user_agent: string`

      - `ScimDirectorySyncActor object`

        - `type: optional "scim_directory_sync_actor"`

          default: scim_directory_sync_actor

        - `directory_id: string`

        - `workos_event_id: string`

        - `idp_connection_type: optional string or null`

      - `FederatedIdentityActor object`

        A federated external workload authenticated via a verified OIDC token.

        Carries the verified issuer, subject, and audience claims from the
        presented JWT.

        - `type: optional "federated_identity_actor"`

          default: federated_identity_actor

        - `issuer: string`

        - `subject: string`

        - `audience: optional array of string`

        - `ip_address: optional string or null`

        - `user_agent: optional string or null`

      - `FederatedActor object`

        An external identity asserted by a trusted provider — a cloud-provider
        gateway or a customer-registered federation issuer — acting without an
        Anthropic-provisioned account or service account.

        - `type: optional "federated_actor"`

          default: federated_actor

        - `provider: Aws or Azure or Gcp or Oidc`

          - `Aws object`

            Asserting party: the AWS account the organization is bound to.

            - `type: optional "aws"`

              default: aws

            - `account_id: string`

            - `signed_principal: string`

              The AWS-signed ARN of the IAM principal that requested the token.

          - `Azure object`

            Asserting party: the Azure subscription the organization is bound to.

            - `type: optional "azure"`

              default: azure

            - `subscription_id: string`

          - `Gcp object`

            Asserting party: the GCP project the organization is bound to.

            - `type: optional "gcp"`

              default: gcp

            - `project_number: string`

          - `Oidc object`

            Asserting party: a customer-registered OIDC federation issuer.

            - `type: optional "oidc"`

              default: oidc

            - `issuer: optional string or null`

              The federation issuer's URL. Null when the presented credential failed verification.

        - `ip_address: optional string or null`

        - `subject: optional string or null`

          The provider's verified identifier for the caller; its form depends on the provider.

        - `user_agent: optional string or null`

      - `AttestedDeviceActor object`

        An attested mobile device authenticated via Apple App Attest.

        - `type: optional "attested_device_actor"`

          default: attested_device_actor

        - `external_client_id: string`

        - `kid_hash: string`

        - `ip_address: optional string or null`

        - `user_agent: optional string or null`

    - `claude_file_id: string`

      Tagged ID of the file that was uploaded, e.g. "claude_file_01HX...".

    - `id: optional string`

      Unique identifier for the activity e.g. 'activity_abcd1234'

    - `claude_chat_id: optional string or null`

      Chat ID if known at upload time (null for the upload-then-attach flow). To find which chats a file was later attached to, use `GET /v1/compliance/apps/chats/files/{claude_file_id}`.

    - `claude_project_id: optional string or null`

      Project ID if file was uploaded to a project

    - `created_at: optional string`

      When this activity occurred.

      format: date-time

    - `inference_hooks_not_checked_reason: optional "circuit_breaker_tripped" or "failed_open" or "unspecified" or null`

      Why this file was stored with no verdict from the Inference hooks endpoint. Absent when the file was checked. Absence does not prove that a check ran. The field is also absent in shadow mode, when the Inference hooks rollout percentage left the file out, where no check applies to this upload, and on records from before this field existed.

      - `"circuit_breaker_tripped"`

      - `"failed_open"`

      - `"unspecified"`

    - `organization_id: optional string or null`

      Organization ID this activity is associated with

    - `organization_uuid: optional string or null`

      Organization UUID where the activity occurred. Null when the activity is not tied to an organization (for example, login and logout events or calls to the Compliance API).

    - `purview_sensitivity_labels: optional Found or NotApplicable or Unreadable or NotChecked or null`

      The Microsoft Purview sensitivity labels that the file had when it was uploaded. Null or absent when no answer was recorded, for example because Anthropic had not enabled this field for the organization when the file was uploaded. An absent value does not show that the field was off. Only `found` with an empty `labels` means that the file had no label. `found` alone does not mean that the file had one, so a rule that looks for labeled files must test the entries of `labels` and not only `type`. Treat a `type` that you do not recognize as an answer that is not known. The values come from unsigned text inside the file, so they are a signal to alert on and not proof of how the file is classified. They are not encrypted with the organization's customer-managed key, if it has one.

      - `Found object`

        The file's labels were read. If `labels` is empty, every place where a file of this type can store a label was read, and the file has no label other than ones marked disabled or removed.

        - `type: optional "found"`

          default: found

        - `labels: optional array of object`

          The labels that the file applies, in no particular order: at most 16, and no two with the same `label_id` and `entra_tenant_id`. If there is at least one, others may exist, because part of the file could not be read, the file names more than 16, or an ID in it is not a GUID.

          - `label_id: string`

            ID of the label in Microsoft Purview, a lowercase GUID.

          - `entra_tenant_id: optional string or null`

            Directory (tenant) ID of the Microsoft Entra tenant that the label belongs to, a lowercase GUID. Null or absent when the file does not name exactly one tenant for the label, or names something that is not a GUID.

          - `has_protection: optional boolean or null`

            Whether the file says that the label encrypts it. Null or absent when the file does not say.

          - `label_name: optional string or null`

            The name that the file gives the label, at most 256 characters. Returned only in file metadata and on the files of chat messages, not in the Activity Feed. It can differ from the label's display name in Microsoft Purview, so use `label_id` to look that up. Null or absent when no name was recorded, for example because the file stores no usable name or was uploaded before Anthropic began recording names.

          - `set_at: optional string or null`

            When the file says the label was applied, in UTC and whole seconds. Null or absent when it gives no time that can be read.

            format: date-time

      - `NotApplicable object`

        Labels are not read from files of this type, whether or not such a file could hold one.

        - `type: optional "not_applicable"`

          default: not_applicable

      - `Unreadable object`

        No label could be read because of the file itself, for example because it is damaged or in an older Office format such as .doc.

        - `type: optional "unreadable"`

          default: unreadable

      - `NotChecked object`

        The read was not made or not completed for a reason that has nothing to do with the file's content, such as a timeout.

        - `type: optional "not_checked"`

          default: not_checked

    - `filename: optional string or null`

      **Deprecated**

      No longer populated: the feed carries the object id; resolve the name via the Compliance API.

  - `GheConfigurationCreated object`

    Admin created a GHE configuration.

    - `type: optional "ghe_configuration_created"`

      default: ghe_configuration_created

    - `actor: APIActor or UserActor or UnauthenticatedUserActor or 9 more`

      - `APIActor object`

        - `type: optional "api_actor"`

          default: api_actor

        - `api_key_id: string`

        - `ip_address: string`

        - `user_agent: string`

      - `UserActor object`

        - `type: optional "user_actor"`

          default: user_actor

        - `email_address: string`

          format: email

        - `ip_address: string`

        - `user_agent: string`

        - `user_id: string`

      - `UnauthenticatedUserActor object`

        - `type: optional "unauthenticated_user_actor"`

          default: unauthenticated_user_actor

        - `ip_address: string`

        - `user_agent: string`

        - `unauthenticated_email_address: optional string or null`

          format: email

      - `AnthropicActor object`

        - `type: optional "anthropic_actor"`

          default: anthropic_actor

        - `email_address: optional string or null`

          format: email

      - `SystemActor object`

        Automated background processing performed by Anthropic systems, acting
        without a user or customer credential.

        - `type: optional "system_actor"`

          default: system_actor

        - `service: optional string or null`

          Name of the automated process that performed the action, when known.

      - `AgentActor object`

        An agent acting under its own identity rather than a user's.

        - `type: optional "agent_actor"`

          default: agent_actor

        - `agent_id: string`

          The agent's ID, such as "cagt_01HX...".

      - `AdminAPIKeyActor object`

        - `type: optional "admin_api_key_actor"`

          default: admin_api_key_actor

        - `admin_api_key_id: string`

        - `ip_address: string`

        - `user_agent: string`

      - `ServiceAccountActor object`

        - `type: optional "service_account_actor"`

          default: service_account_actor

        - `ip_address: string`

        - `service_account_id: string`

        - `user_agent: string`

      - `ScimDirectorySyncActor object`

        - `type: optional "scim_directory_sync_actor"`

          default: scim_directory_sync_actor

        - `directory_id: string`

        - `workos_event_id: string`

        - `idp_connection_type: optional string or null`

      - `FederatedIdentityActor object`

        A federated external workload authenticated via a verified OIDC token.

        Carries the verified issuer, subject, and audience claims from the
        presented JWT.

        - `type: optional "federated_identity_actor"`

          default: federated_identity_actor

        - `issuer: string`

        - `subject: string`

        - `audience: optional array of string`

        - `ip_address: optional string or null`

        - `user_agent: optional string or null`

      - `FederatedActor object`

        An external identity asserted by a trusted provider — a cloud-provider
        gateway or a customer-registered federation issuer — acting without an
        Anthropic-provisioned account or service account.

        - `type: optional "federated_actor"`

          default: federated_actor

        - `provider: Aws or Azure or Gcp or Oidc`

          - `Aws object`

            Asserting party: the AWS account the organization is bound to.

            - `type: optional "aws"`

              default: aws

            - `account_id: string`

            - `signed_principal: string`

              The AWS-signed ARN of the IAM principal that requested the token.

          - `Azure object`

            Asserting party: the Azure subscription the organization is bound to.

            - `type: optional "azure"`

              default: azure

            - `subscription_id: string`

          - `Gcp object`

            Asserting party: the GCP project the organization is bound to.

            - `type: optional "gcp"`

              default: gcp

            - `project_number: string`

          - `Oidc object`

            Asserting party: a customer-registered OIDC federation issuer.

            - `type: optional "oidc"`

              default: oidc

            - `issuer: optional string or null`

              The federation issuer's URL. Null when the presented credential failed verification.

        - `ip_address: optional string or null`

        - `subject: optional string or null`

          The provider's verified identifier for the caller; its form depends on the provider.

        - `user_agent: optional string or null`

      - `AttestedDeviceActor object`

        An attested mobile device authenticated via Apple App Attest.

        - `type: optional "attested_device_actor"`

          default: attested_device_actor

        - `external_client_id: string`

        - `kid_hash: string`

        - `ip_address: optional string or null`

        - `user_agent: optional string or null`

    - `ghe_configuration_id: string`

      ID of the GHE configuration

    - `id: optional string`

      Unique identifier for the activity e.g. 'activity_abcd1234'

    - `created_at: optional string`

      When this activity occurred.

      format: date-time

    - `display_name: optional string or null`

      Display name given to the configuration

    - `hostname: optional string or null`

      Hostname of the GitHub Enterprise instance

    - `organization_id: optional string or null`

      Organization ID this activity is associated with

    - `organization_uuid: optional string or null`

      Organization UUID where the activity occurred. Null when the activity is not tied to an organization (for example, login and logout events or calls to the Compliance API).

    - `port: optional number or null`

      Custom port, if not the HTTPS default

  - `GheConfigurationDeleted object`

    Admin deleted a GHE configuration.

    - `type: optional "ghe_configuration_deleted"`

      default: ghe_configuration_deleted

    - `actor: APIActor or UserActor or UnauthenticatedUserActor or 9 more`

      - `APIActor object`

        - `type: optional "api_actor"`

          default: api_actor

        - `api_key_id: string`

        - `ip_address: string`

        - `user_agent: string`

      - `UserActor object`

        - `type: optional "user_actor"`

          default: user_actor

        - `email_address: string`

          format: email

        - `ip_address: string`

        - `user_agent: string`

        - `user_id: string`

      - `UnauthenticatedUserActor object`

        - `type: optional "unauthenticated_user_actor"`

          default: unauthenticated_user_actor

        - `ip_address: string`

        - `user_agent: string`

        - `unauthenticated_email_address: optional string or null`

          format: email

      - `AnthropicActor object`

        - `type: optional "anthropic_actor"`

          default: anthropic_actor

        - `email_address: optional string or null`

          format: email

      - `SystemActor object`

        Automated background processing performed by Anthropic systems, acting
        without a user or customer credential.

        - `type: optional "system_actor"`

          default: system_actor

        - `service: optional string or null`

          Name of the automated process that performed the action, when known.

      - `AgentActor object`

        An agent acting under its own identity rather than a user's.

        - `type: optional "agent_actor"`

          default: agent_actor

        - `agent_id: string`

          The agent's ID, such as "cagt_01HX...".

      - `AdminAPIKeyActor object`

        - `type: optional "admin_api_key_actor"`

          default: admin_api_key_actor

        - `admin_api_key_id: string`

        - `ip_address: string`

        - `user_agent: string`

      - `ServiceAccountActor object`

        - `type: optional "service_account_actor"`

          default: service_account_actor

        - `ip_address: string`

        - `service_account_id: string`

        - `user_agent: string`

      - `ScimDirectorySyncActor object`

        - `type: optional "scim_directory_sync_actor"`

          default: scim_directory_sync_actor

        - `directory_id: string`

        - `workos_event_id: string`

        - `idp_connection_type: optional string or null`

      - `FederatedIdentityActor object`

        A federated external workload authenticated via a verified OIDC token.

        Carries the verified issuer, subject, and audience claims from the
        presented JWT.

        - `type: optional "federated_identity_actor"`

          default: federated_identity_actor

        - `issuer: string`

        - `subject: string`

        - `audience: optional array of string`

        - `ip_address: optional string or null`

        - `user_agent: optional string or null`

      - `FederatedActor object`

        An external identity asserted by a trusted provider — a cloud-provider
        gateway or a customer-registered federation issuer — acting without an
        Anthropic-provisioned account or service account.

        - `type: optional "federated_actor"`

          default: federated_actor

        - `provider: Aws or Azure or Gcp or Oidc`

          - `Aws object`

            Asserting party: the AWS account the organization is bound to.

            - `type: optional "aws"`

              default: aws

            - `account_id: string`

            - `signed_principal: string`

              The AWS-signed ARN of the IAM principal that requested the token.

          - `Azure object`

            Asserting party: the Azure subscription the organization is bound to.

            - `type: optional "azure"`

              default: azure

            - `subscription_id: string`

          - `Gcp object`

            Asserting party: the GCP project the organization is bound to.

            - `type: optional "gcp"`

              default: gcp

            - `project_number: string`

          - `Oidc object`

            Asserting party: a customer-registered OIDC federation issuer.

            - `type: optional "oidc"`

              default: oidc

            - `issuer: optional string or null`

              The federation issuer's URL. Null when the presented credential failed verification.

        - `ip_address: optional string or null`

        - `subject: optional string or null`

          The provider's verified identifier for the caller; its form depends on the provider.

        - `user_agent: optional string or null`

      - `AttestedDeviceActor object`

        An attested mobile device authenticated via Apple App Attest.

        - `type: optional "attested_device_actor"`

          default: attested_device_actor

        - `external_client_id: string`

        - `kid_hash: string`

        - `ip_address: optional string or null`

        - `user_agent: optional string or null`

    - `ghe_configuration_id: string`

      ID of the GHE configuration

    - `id: optional string`

      Unique identifier for the activity e.g. 'activity_abcd1234'

    - `created_at: optional string`

      When this activity occurred.

      format: date-time

    - `display_name: optional string or null`

      Display name the configuration had when deleted

    - `hostname: optional string or null`

      Hostname of the GitHub Enterprise instance

    - `organization_id: optional string or null`

      Organization ID this activity is associated with

    - `organization_uuid: optional string or null`

      Organization UUID where the activity occurred. Null when the activity is not tied to an organization (for example, login and logout events or calls to the Compliance API).

    - `port: optional number or null`

      Custom port, if not the HTTPS default

  - `GheConfigurationUpdated object`

    Admin updated a GHE configuration. Previous/new field pairs are recorded only for settings that changed in the update; secret credentials are never recorded, only whether they were replaced.

    - `type: optional "ghe_configuration_updated"`

      default: ghe_configuration_updated

    - `actor: APIActor or UserActor or UnauthenticatedUserActor or 9 more`

      - `APIActor object`

        - `type: optional "api_actor"`

          default: api_actor

        - `api_key_id: string`

        - `ip_address: string`

        - `user_agent: string`

      - `UserActor object`

        - `type: optional "user_actor"`

          default: user_actor

        - `email_address: string`

          format: email

        - `ip_address: string`

        - `user_agent: string`

        - `user_id: string`

      - `UnauthenticatedUserActor object`

        - `type: optional "unauthenticated_user_actor"`

          default: unauthenticated_user_actor

        - `ip_address: string`

        - `user_agent: string`

        - `unauthenticated_email_address: optional string or null`

          format: email

      - `AnthropicActor object`

        - `type: optional "anthropic_actor"`

          default: anthropic_actor

        - `email_address: optional string or null`

          format: email

      - `SystemActor object`

        Automated background processing performed by Anthropic systems, acting
        without a user or customer credential.

        - `type: optional "system_actor"`

          default: system_actor

        - `service: optional string or null`

          Name of the automated process that performed the action, when known.

      - `AgentActor object`

        An agent acting under its own identity rather than a user's.

        - `type: optional "agent_actor"`

          default: agent_actor

        - `agent_id: string`

          The agent's ID, such as "cagt_01HX...".

      - `AdminAPIKeyActor object`

        - `type: optional "admin_api_key_actor"`

          default: admin_api_key_actor

        - `admin_api_key_id: string`

        - `ip_address: string`

        - `user_agent: string`

      - `ServiceAccountActor object`

        - `type: optional "service_account_actor"`

          default: service_account_actor

        - `ip_address: string`

        - `service_account_id: string`

        - `user_agent: string`

      - `ScimDirectorySyncActor object`

        - `type: optional "scim_directory_sync_actor"`

          default: scim_directory_sync_actor

        - `directory_id: string`

        - `workos_event_id: string`

        - `idp_connection_type: optional string or null`

      - `FederatedIdentityActor object`

        A federated external workload authenticated via a verified OIDC token.

        Carries the verified issuer, subject, and audience claims from the
        presented JWT.

        - `type: optional "federated_identity_actor"`

          default: federated_identity_actor

        - `issuer: string`

        - `subject: string`

        - `audience: optional array of string`

        - `ip_address: optional string or null`

        - `user_agent: optional string or null`

      - `FederatedActor object`

        An external identity asserted by a trusted provider — a cloud-provider
        gateway or a customer-registered federation issuer — acting without an
        Anthropic-provisioned account or service account.

        - `type: optional "federated_actor"`

          default: federated_actor

        - `provider: Aws or Azure or Gcp or Oidc`

          - `Aws object`

            Asserting party: the AWS account the organization is bound to.

            - `type: optional "aws"`

              default: aws

            - `account_id: string`

            - `signed_principal: string`

              The AWS-signed ARN of the IAM principal that requested the token.

          - `Azure object`

            Asserting party: the Azure subscription the organization is bound to.

            - `type: optional "azure"`

              default: azure

            - `subscription_id: string`

          - `Gcp object`

            Asserting party: the GCP project the organization is bound to.

            - `type: optional "gcp"`

              default: gcp

            - `project_number: string`

          - `Oidc object`

            Asserting party: a customer-registered OIDC federation issuer.

            - `type: optional "oidc"`

              default: oidc

            - `issuer: optional string or null`

              The federation issuer's URL. Null when the presented credential failed verification.

        - `ip_address: optional string or null`

        - `subject: optional string or null`

          The provider's verified identifier for the caller; its form depends on the provider.

        - `user_agent: optional string or null`

      - `AttestedDeviceActor object`

        An attested mobile device authenticated via Apple App Attest.

        - `type: optional "attested_device_actor"`

          default: attested_device_actor

        - `external_client_id: string`

        - `kid_hash: string`

        - `ip_address: optional string or null`

        - `user_agent: optional string or null`

    - `ghe_configuration_id: string`

      ID of the GHE configuration

    - `id: optional string`

      Unique identifier for the activity e.g. 'activity_abcd1234'

    - `created_at: optional string`

      When this activity occurred.

      format: date-time

    - `custom_ca_certificate_updated: optional boolean or null`

      Whether the custom CA certificate was replaced in this update

    - `display_name: optional string or null`

      New display name, when it changed

    - `github_app_client_id: optional string or null`

      New GitHub App client ID, when it changed

    - `github_app_client_secret_updated: optional boolean or null`

      Whether the GitHub App client secret was replaced in this update

    - `github_app_id: optional number or null`

      New GitHub App ID, when it changed

    - `github_app_private_key_updated: optional boolean or null`

      Whether the GitHub App private key was replaced in this update

    - `hostname: optional string or null`

      Hostname of the GitHub Enterprise instance (immutable; included for context)

    - `is_active: optional boolean or null`

      New active state, when it changed

    - `organization_id: optional string or null`

      Organization ID this activity is associated with

    - `organization_uuid: optional string or null`

      Organization UUID where the activity occurred. Null when the activity is not tied to an organization (for example, login and logout events or calls to the Compliance API).

    - `port: optional number or null`

      New port, when it changed

    - `previous_display_name: optional string or null`

      Display name before the change, when it changed

    - `previous_github_app_client_id: optional string or null`

      GitHub App client ID before the change, when it changed

    - `previous_github_app_id: optional number or null`

      GitHub App ID before the change, when it changed

    - `previous_is_active: optional boolean or null`

      Active state before the change, when it changed

    - `previous_port: optional number or null`

      Port before the change, when it changed

    - `read_replica_hostnames_updated: optional boolean or null`

      Whether the read replica hostnames were replaced in this update

    - `webhook_secret_updated: optional boolean or null`

      Whether the webhook secret was replaced in this update

  - `GheUserConnected object`

    User connected to a GHE instance.

    - `type: optional "ghe_user_connected"`

      default: ghe_user_connected

    - `actor: APIActor or UserActor or UnauthenticatedUserActor or 9 more`

      - `APIActor object`

        - `type: optional "api_actor"`

          default: api_actor

        - `api_key_id: string`

        - `ip_address: string`

        - `user_agent: string`

      - `UserActor object`

        - `type: optional "user_actor"`

          default: user_actor

        - `email_address: string`

          format: email

        - `ip_address: string`

        - `user_agent: string`

        - `user_id: string`

      - `UnauthenticatedUserActor object`

        - `type: optional "unauthenticated_user_actor"`

          default: unauthenticated_user_actor

        - `ip_address: string`

        - `user_agent: string`

        - `unauthenticated_email_address: optional string or null`

          format: email

      - `AnthropicActor object`

        - `type: optional "anthropic_actor"`

          default: anthropic_actor

        - `email_address: optional string or null`

          format: email

      - `SystemActor object`

        Automated background processing performed by Anthropic systems, acting
        without a user or customer credential.

        - `type: optional "system_actor"`

          default: system_actor

        - `service: optional string or null`

          Name of the automated process that performed the action, when known.

      - `AgentActor object`

        An agent acting under its own identity rather than a user's.

        - `type: optional "agent_actor"`

          default: agent_actor

        - `agent_id: string`

          The agent's ID, such as "cagt_01HX...".

      - `AdminAPIKeyActor object`

        - `type: optional "admin_api_key_actor"`

          default: admin_api_key_actor

        - `admin_api_key_id: string`

        - `ip_address: string`

        - `user_agent: string`

      - `ServiceAccountActor object`

        - `type: optional "service_account_actor"`

          default: service_account_actor

        - `ip_address: string`

        - `service_account_id: string`

        - `user_agent: string`

      - `ScimDirectorySyncActor object`

        - `type: optional "scim_directory_sync_actor"`

          default: scim_directory_sync_actor

        - `directory_id: string`

        - `workos_event_id: string`

        - `idp_connection_type: optional string or null`

      - `FederatedIdentityActor object`

        A federated external workload authenticated via a verified OIDC token.

        Carries the verified issuer, subject, and audience claims from the
        presented JWT.

        - `type: optional "federated_identity_actor"`

          default: federated_identity_actor

        - `issuer: string`

        - `subject: string`

        - `audience: optional array of string`

        - `ip_address: optional string or null`

        - `user_agent: optional string or null`

      - `FederatedActor object`

        An external identity asserted by a trusted provider — a cloud-provider
        gateway or a customer-registered federation issuer — acting without an
        Anthropic-provisioned account or service account.

        - `type: optional "federated_actor"`

          default: federated_actor

        - `provider: Aws or Azure or Gcp or Oidc`

          - `Aws object`

            Asserting party: the AWS account the organization is bound to.

            - `type: optional "aws"`

              default: aws

            - `account_id: string`

            - `signed_principal: string`

              The AWS-signed ARN of the IAM principal that requested the token.

          - `Azure object`

            Asserting party: the Azure subscription the organization is bound to.

            - `type: optional "azure"`

              default: azure

            - `subscription_id: string`

          - `Gcp object`

            Asserting party: the GCP project the organization is bound to.

            - `type: optional "gcp"`

              default: gcp

            - `project_number: string`

          - `Oidc object`

            Asserting party: a customer-registered OIDC federation issuer.

            - `type: optional "oidc"`

              default: oidc

            - `issuer: optional string or null`

              The federation issuer's URL. Null when the presented credential failed verification.

        - `ip_address: optional string or null`

        - `subject: optional string or null`

          The provider's verified identifier for the caller; its form depends on the provider.

        - `user_agent: optional string or null`

      - `AttestedDeviceActor object`

        An attested mobile device authenticated via Apple App Attest.

        - `type: optional "attested_device_actor"`

          default: attested_device_actor

        - `external_client_id: string`

        - `kid_hash: string`

        - `ip_address: optional string or null`

        - `user_agent: optional string or null`

    - `id: optional string`

      Unique identifier for the activity e.g. 'activity_abcd1234'

    - `created_at: optional string`

      When this activity occurred.

      format: date-time

    - `ghe_configuration_id: optional string or null`

      ID of the GHE configuration

    - `organization_id: optional string or null`

      Organization ID this activity is associated with

    - `organization_uuid: optional string or null`

      Organization UUID where the activity occurred. Null when the activity is not tied to an organization (for example, login and logout events or calls to the Compliance API).

  - `GheUserDisconnected object`

    User disconnected from a GHE instance.

    - `type: optional "ghe_user_disconnected"`

      default: ghe_user_disconnected

    - `actor: APIActor or UserActor or UnauthenticatedUserActor or 9 more`

      - `APIActor object`

        - `type: optional "api_actor"`

          default: api_actor

        - `api_key_id: string`

        - `ip_address: string`

        - `user_agent: string`

      - `UserActor object`

        - `type: optional "user_actor"`

          default: user_actor

        - `email_address: string`

          format: email

        - `ip_address: string`

        - `user_agent: string`

        - `user_id: string`

      - `UnauthenticatedUserActor object`

        - `type: optional "unauthenticated_user_actor"`

          default: unauthenticated_user_actor

        - `ip_address: string`

        - `user_agent: string`

        - `unauthenticated_email_address: optional string or null`

          format: email

      - `AnthropicActor object`

        - `type: optional "anthropic_actor"`

          default: anthropic_actor

        - `email_address: optional string or null`

          format: email

      - `SystemActor object`

        Automated background processing performed by Anthropic systems, acting
        without a user or customer credential.

        - `type: optional "system_actor"`

          default: system_actor

        - `service: optional string or null`

          Name of the automated process that performed the action, when known.

      - `AgentActor object`

        An agent acting under its own identity rather than a user's.

        - `type: optional "agent_actor"`

          default: agent_actor

        - `agent_id: string`

          The agent's ID, such as "cagt_01HX...".

      - `AdminAPIKeyActor object`

        - `type: optional "admin_api_key_actor"`

          default: admin_api_key_actor

        - `admin_api_key_id: string`

        - `ip_address: string`

        - `user_agent: string`

      - `ServiceAccountActor object`

        - `type: optional "service_account_actor"`

          default: service_account_actor

        - `ip_address: string`

        - `service_account_id: string`

        - `user_agent: string`

      - `ScimDirectorySyncActor object`

        - `type: optional "scim_directory_sync_actor"`

          default: scim_directory_sync_actor

        - `directory_id: string`

        - `workos_event_id: string`

        - `idp_connection_type: optional string or null`

      - `FederatedIdentityActor object`

        A federated external workload authenticated via a verified OIDC token.

        Carries the verified issuer, subject, and audience claims from the
        presented JWT.

        - `type: optional "federated_identity_actor"`

          default: federated_identity_actor

        - `issuer: string`

        - `subject: string`

        - `audience: optional array of string`

        - `ip_address: optional string or null`

        - `user_agent: optional string or null`

      - `FederatedActor object`

        An external identity asserted by a trusted provider — a cloud-provider
        gateway or a customer-registered federation issuer — acting without an
        Anthropic-provisioned account or service account.

        - `type: optional "federated_actor"`

          default: federated_actor

        - `provider: Aws or Azure or Gcp or Oidc`

          - `Aws object`

            Asserting party: the AWS account the organization is bound to.

            - `type: optional "aws"`

              default: aws

            - `account_id: string`

            - `signed_principal: string`

              The AWS-signed ARN of the IAM principal that requested the token.

          - `Azure object`

            Asserting party: the Azure subscription the organization is bound to.

            - `type: optional "azure"`

              default: azure

            - `subscription_id: string`

          - `Gcp object`

            Asserting party: the GCP project the organization is bound to.

            - `type: optional "gcp"`

              default: gcp

            - `project_number: string`

          - `Oidc object`

            Asserting party: a customer-registered OIDC federation issuer.

            - `type: optional "oidc"`

              default: oidc

            - `issuer: optional string or null`

              The federation issuer's URL. Null when the presented credential failed verification.

        - `ip_address: optional string or null`

        - `subject: optional string or null`

          The provider's verified identifier for the caller; its form depends on the provider.

        - `user_agent: optional string or null`

      - `AttestedDeviceActor object`

        An attested mobile device authenticated via Apple App Attest.

        - `type: optional "attested_device_actor"`

          default: attested_device_actor

        - `external_client_id: string`

        - `kid_hash: string`

        - `ip_address: optional string or null`

        - `user_agent: optional string or null`

    - `id: optional string`

      Unique identifier for the activity e.g. 'activity_abcd1234'

    - `created_at: optional string`

      When this activity occurred.

      format: date-time

    - `ghe_configuration_id: optional string or null`

      ID of the GHE configuration

    - `organization_id: optional string or null`

      Organization ID this activity is associated with

    - `organization_uuid: optional string or null`

      Organization UUID where the activity occurred. Null when the activity is not tied to an organization (for example, login and logout events or calls to the Compliance API).

  - `GheWebhookSignatureInvalid object`

    Webhook signature validation failed.

    - `type: optional "ghe_webhook_signature_invalid"`

      default: ghe_webhook_signature_invalid

    - `actor: APIActor or UserActor or UnauthenticatedUserActor or 9 more`

      - `APIActor object`

        - `type: optional "api_actor"`

          default: api_actor

        - `api_key_id: string`

        - `ip_address: string`

        - `user_agent: string`

      - `UserActor object`

        - `type: optional "user_actor"`

          default: user_actor

        - `email_address: string`

          format: email

        - `ip_address: string`

        - `user_agent: string`

        - `user_id: string`

      - `UnauthenticatedUserActor object`

        - `type: optional "unauthenticated_user_actor"`

          default: unauthenticated_user_actor

        - `ip_address: string`

        - `user_agent: string`

        - `unauthenticated_email_address: optional string or null`

          format: email

      - `AnthropicActor object`

        - `type: optional "anthropic_actor"`

          default: anthropic_actor

        - `email_address: optional string or null`

          format: email

      - `SystemActor object`

        Automated background processing performed by Anthropic systems, acting
        without a user or customer credential.

        - `type: optional "system_actor"`

          default: system_actor

        - `service: optional string or null`

          Name of the automated process that performed the action, when known.

      - `AgentActor object`

        An agent acting under its own identity rather than a user's.

        - `type: optional "agent_actor"`

          default: agent_actor

        - `agent_id: string`

          The agent's ID, such as "cagt_01HX...".

      - `AdminAPIKeyActor object`

        - `type: optional "admin_api_key_actor"`

          default: admin_api_key_actor

        - `admin_api_key_id: string`

        - `ip_address: string`

        - `user_agent: string`

      - `ServiceAccountActor object`

        - `type: optional "service_account_actor"`

          default: service_account_actor

        - `ip_address: string`

        - `service_account_id: string`

        - `user_agent: string`

      - `ScimDirectorySyncActor object`

        - `type: optional "scim_directory_sync_actor"`

          default: scim_directory_sync_actor

        - `directory_id: string`

        - `workos_event_id: string`

        - `idp_connection_type: optional string or null`

      - `FederatedIdentityActor object`

        A federated external workload authenticated via a verified OIDC token.

        Carries the verified issuer, subject, and audience claims from the
        presented JWT.

        - `type: optional "federated_identity_actor"`

          default: federated_identity_actor

        - `issuer: string`

        - `subject: string`

        - `audience: optional array of string`

        - `ip_address: optional string or null`

        - `user_agent: optional string or null`

      - `FederatedActor object`

        An external identity asserted by a trusted provider — a cloud-provider
        gateway or a customer-registered federation issuer — acting without an
        Anthropic-provisioned account or service account.

        - `type: optional "federated_actor"`

          default: federated_actor

        - `provider: Aws or Azure or Gcp or Oidc`

          - `Aws object`

            Asserting party: the AWS account the organization is bound to.

            - `type: optional "aws"`

              default: aws

            - `account_id: string`

            - `signed_principal: string`

              The AWS-signed ARN of the IAM principal that requested the token.

          - `Azure object`

            Asserting party: the Azure subscription the organization is bound to.

            - `type: optional "azure"`

              default: azure

            - `subscription_id: string`

          - `Gcp object`

            Asserting party: the GCP project the organization is bound to.

            - `type: optional "gcp"`

              default: gcp

            - `project_number: string`

          - `Oidc object`

            Asserting party: a customer-registered OIDC federation issuer.

            - `type: optional "oidc"`

              default: oidc

            - `issuer: optional string or null`

              The federation issuer's URL. Null when the presented credential failed verification.

        - `ip_address: optional string or null`

        - `subject: optional string or null`

          The provider's verified identifier for the caller; its form depends on the provider.

        - `user_agent: optional string or null`

      - `AttestedDeviceActor object`

        An attested mobile device authenticated via Apple App Attest.

        - `type: optional "attested_device_actor"`

          default: attested_device_actor

        - `external_client_id: string`

        - `kid_hash: string`

        - `ip_address: optional string or null`

        - `user_agent: optional string or null`

    - `ghe_configuration_id: string`

      ID of the GHE configuration

    - `id: optional string`

      Unique identifier for the activity e.g. 'activity_abcd1234'

    - `created_at: optional string`

      When this activity occurred.

      format: date-time

    - `organization_id: optional string or null`

      Organization ID this activity is associated with

    - `organization_uuid: optional string or null`

      Organization UUID where the activity occurred. Null when the activity is not tied to an organization (for example, login and logout events or calls to the Compliance API).

  - `ClaudeGitHubIntegrationCreated object`

    A GitHub integration was enabled for the organization.

    - `type: optional "claude_github_integration_created"`

      default: claude_github_integration_created

    - `actor: APIActor or UserActor or UnauthenticatedUserActor or 9 more`

      - `APIActor object`

        - `type: optional "api_actor"`

          default: api_actor

        - `api_key_id: string`

        - `ip_address: string`

        - `user_agent: string`

      - `UserActor object`

        - `type: optional "user_actor"`

          default: user_actor

        - `email_address: string`

          format: email

        - `ip_address: string`

        - `user_agent: string`

        - `user_id: string`

      - `UnauthenticatedUserActor object`

        - `type: optional "unauthenticated_user_actor"`

          default: unauthenticated_user_actor

        - `ip_address: string`

        - `user_agent: string`

        - `unauthenticated_email_address: optional string or null`

          format: email

      - `AnthropicActor object`

        - `type: optional "anthropic_actor"`

          default: anthropic_actor

        - `email_address: optional string or null`

          format: email

      - `SystemActor object`

        Automated background processing performed by Anthropic systems, acting
        without a user or customer credential.

        - `type: optional "system_actor"`

          default: system_actor

        - `service: optional string or null`

          Name of the automated process that performed the action, when known.

      - `AgentActor object`

        An agent acting under its own identity rather than a user's.

        - `type: optional "agent_actor"`

          default: agent_actor

        - `agent_id: string`

          The agent's ID, such as "cagt_01HX...".

      - `AdminAPIKeyActor object`

        - `type: optional "admin_api_key_actor"`

          default: admin_api_key_actor

        - `admin_api_key_id: string`

        - `ip_address: string`

        - `user_agent: string`

      - `ServiceAccountActor object`

        - `type: optional "service_account_actor"`

          default: service_account_actor

        - `ip_address: string`

        - `service_account_id: string`

        - `user_agent: string`

      - `ScimDirectorySyncActor object`

        - `type: optional "scim_directory_sync_actor"`

          default: scim_directory_sync_actor

        - `directory_id: string`

        - `workos_event_id: string`

        - `idp_connection_type: optional string or null`

      - `FederatedIdentityActor object`

        A federated external workload authenticated via a verified OIDC token.

        Carries the verified issuer, subject, and audience claims from the
        presented JWT.

        - `type: optional "federated_identity_actor"`

          default: federated_identity_actor

        - `issuer: string`

        - `subject: string`

        - `audience: optional array of string`

        - `ip_address: optional string or null`

        - `user_agent: optional string or null`

      - `FederatedActor object`

        An external identity asserted by a trusted provider — a cloud-provider
        gateway or a customer-registered federation issuer — acting without an
        Anthropic-provisioned account or service account.

        - `type: optional "federated_actor"`

          default: federated_actor

        - `provider: Aws or Azure or Gcp or Oidc`

          - `Aws object`

            Asserting party: the AWS account the organization is bound to.

            - `type: optional "aws"`

              default: aws

            - `account_id: string`

            - `signed_principal: string`

              The AWS-signed ARN of the IAM principal that requested the token.

          - `Azure object`

            Asserting party: the Azure subscription the organization is bound to.

            - `type: optional "azure"`

              default: azure

            - `subscription_id: string`

          - `Gcp object`

            Asserting party: the GCP project the organization is bound to.

            - `type: optional "gcp"`

              default: gcp

            - `project_number: string`

          - `Oidc object`

            Asserting party: a customer-registered OIDC federation issuer.

            - `type: optional "oidc"`

              default: oidc

            - `issuer: optional string or null`

              The federation issuer's URL. Null when the presented credential failed verification.

        - `ip_address: optional string or null`

        - `subject: optional string or null`

          The provider's verified identifier for the caller; its form depends on the provider.

        - `user_agent: optional string or null`

      - `AttestedDeviceActor object`

        An attested mobile device authenticated via Apple App Attest.

        - `type: optional "attested_device_actor"`

          default: attested_device_actor

        - `external_client_id: string`

        - `kid_hash: string`

        - `ip_address: optional string or null`

        - `user_agent: optional string or null`

    - `integration_id: string`

      Tagged ID of the GitHub integration, e.g. "claude_sync_source_01HX...".

    - `id: optional string`

      Unique identifier for the activity e.g. 'activity_abcd1234'

    - `attestations: optional array of object`

      Legal attestations given with this change, such as "safe_for_phi"; empty when the request carried none.

      - `type: string`

        Attestation type, such as "safe_for_phi" (acceptance of the HIPAA notice shown for the change).

      - `content_hash: string`

        Digest of the legal text that was accepted, identifying its version, as the actor's client reported it (not verified against a known document).

    - `created_at: optional string`

      When this activity occurred.

      format: date-time

    - `enabled: optional boolean or null`

      Whether the integration is enabled after this change.

    - `organization_id: optional string or null`

      Organization ID this activity is associated with

    - `organization_name: optional string or null`

      Name of the GitHub organization the integration is connected to, when known.

    - `organization_uuid: optional string or null`

      Organization UUID where the activity occurred. Null when the activity is not tied to an organization (for example, login and logout events or calls to the Compliance API).

    - `previous_enabled: optional boolean or null`

      Whether the integration was enabled before this change; null when the integration had never been configured.

    - `repository_name: optional string or null`

      Name of the GitHub repository the integration is connected to, when known.

  - `ClaudeGitHubIntegrationDeleted object`

    A GitHub integration was disabled for the organization.

    - `type: optional "claude_github_integration_deleted"`

      default: claude_github_integration_deleted

    - `actor: APIActor or UserActor or UnauthenticatedUserActor or 9 more`

      - `APIActor object`

        - `type: optional "api_actor"`

          default: api_actor

        - `api_key_id: string`

        - `ip_address: string`

        - `user_agent: string`

      - `UserActor object`

        - `type: optional "user_actor"`

          default: user_actor

        - `email_address: string`

          format: email

        - `ip_address: string`

        - `user_agent: string`

        - `user_id: string`

      - `UnauthenticatedUserActor object`

        - `type: optional "unauthenticated_user_actor"`

          default: unauthenticated_user_actor

        - `ip_address: string`

        - `user_agent: string`

        - `unauthenticated_email_address: optional string or null`

          format: email

      - `AnthropicActor object`

        - `type: optional "anthropic_actor"`

          default: anthropic_actor

        - `email_address: optional string or null`

          format: email

      - `SystemActor object`

        Automated background processing performed by Anthropic systems, acting
        without a user or customer credential.

        - `type: optional "system_actor"`

          default: system_actor

        - `service: optional string or null`

          Name of the automated process that performed the action, when known.

      - `AgentActor object`

        An agent acting under its own identity rather than a user's.

        - `type: optional "agent_actor"`

          default: agent_actor

        - `agent_id: string`

          The agent's ID, such as "cagt_01HX...".

      - `AdminAPIKeyActor object`

        - `type: optional "admin_api_key_actor"`

          default: admin_api_key_actor

        - `admin_api_key_id: string`

        - `ip_address: string`

        - `user_agent: string`

      - `ServiceAccountActor object`

        - `type: optional "service_account_actor"`

          default: service_account_actor

        - `ip_address: string`

        - `service_account_id: string`

        - `user_agent: string`

      - `ScimDirectorySyncActor object`

        - `type: optional "scim_directory_sync_actor"`

          default: scim_directory_sync_actor

        - `directory_id: string`

        - `workos_event_id: string`

        - `idp_connection_type: optional string or null`

      - `FederatedIdentityActor object`

        A federated external workload authenticated via a verified OIDC token.

        Carries the verified issuer, subject, and audience claims from the
        presented JWT.

        - `type: optional "federated_identity_actor"`

          default: federated_identity_actor

        - `issuer: string`

        - `subject: string`

        - `audience: optional array of string`

        - `ip_address: optional string or null`

        - `user_agent: optional string or null`

      - `FederatedActor object`

        An external identity asserted by a trusted provider — a cloud-provider
        gateway or a customer-registered federation issuer — acting without an
        Anthropic-provisioned account or service account.

        - `type: optional "federated_actor"`

          default: federated_actor

        - `provider: Aws or Azure or Gcp or Oidc`

          - `Aws object`

            Asserting party: the AWS account the organization is bound to.

            - `type: optional "aws"`

              default: aws

            - `account_id: string`

            - `signed_principal: string`

              The AWS-signed ARN of the IAM principal that requested the token.

          - `Azure object`

            Asserting party: the Azure subscription the organization is bound to.

            - `type: optional "azure"`

              default: azure

            - `subscription_id: string`

          - `Gcp object`

            Asserting party: the GCP project the organization is bound to.

            - `type: optional "gcp"`

              default: gcp

            - `project_number: string`

          - `Oidc object`

            Asserting party: a customer-registered OIDC federation issuer.

            - `type: optional "oidc"`

              default: oidc

            - `issuer: optional string or null`

              The federation issuer's URL. Null when the presented credential failed verification.

        - `ip_address: optional string or null`

        - `subject: optional string or null`

          The provider's verified identifier for the caller; its form depends on the provider.

        - `user_agent: optional string or null`

      - `AttestedDeviceActor object`

        An attested mobile device authenticated via Apple App Attest.

        - `type: optional "attested_device_actor"`

          default: attested_device_actor

        - `external_client_id: string`

        - `kid_hash: string`

        - `ip_address: optional string or null`

        - `user_agent: optional string or null`

    - `integration_id: string`

      Tagged ID of the GitHub integration, e.g. "claude_sync_source_01HX...".

    - `id: optional string`

      Unique identifier for the activity e.g. 'activity_abcd1234'

    - `created_at: optional string`

      When this activity occurred.

      format: date-time

    - `enabled: optional boolean or null`

      Whether the integration is enabled after this change.

    - `organization_id: optional string or null`

      Organization ID this activity is associated with

    - `organization_name: optional string or null`

      Name of the GitHub organization the integration was connected to, when known.

    - `organization_uuid: optional string or null`

      Organization UUID where the activity occurred. Null when the activity is not tied to an organization (for example, login and logout events or calls to the Compliance API).

    - `previous_enabled: optional boolean or null`

      Whether the integration was enabled before this change; null when the integration had never been configured.

    - `repository_name: optional string or null`

      Name of the GitHub repository the integration was connected to, when known.

  - `ClaudeGitHubIntegrationUpdated object`

    A GitHub integration's configuration was updated.

    - `type: optional "claude_github_integration_updated"`

      default: claude_github_integration_updated

    - `actor: APIActor or UserActor or UnauthenticatedUserActor or 9 more`

      - `APIActor object`

        - `type: optional "api_actor"`

          default: api_actor

        - `api_key_id: string`

        - `ip_address: string`

        - `user_agent: string`

      - `UserActor object`

        - `type: optional "user_actor"`

          default: user_actor

        - `email_address: string`

          format: email

        - `ip_address: string`

        - `user_agent: string`

        - `user_id: string`

      - `UnauthenticatedUserActor object`

        - `type: optional "unauthenticated_user_actor"`

          default: unauthenticated_user_actor

        - `ip_address: string`

        - `user_agent: string`

        - `unauthenticated_email_address: optional string or null`

          format: email

      - `AnthropicActor object`

        - `type: optional "anthropic_actor"`

          default: anthropic_actor

        - `email_address: optional string or null`

          format: email

      - `SystemActor object`

        Automated background processing performed by Anthropic systems, acting
        without a user or customer credential.

        - `type: optional "system_actor"`

          default: system_actor

        - `service: optional string or null`

          Name of the automated process that performed the action, when known.

      - `AgentActor object`

        An agent acting under its own identity rather than a user's.

        - `type: optional "agent_actor"`

          default: agent_actor

        - `agent_id: string`

          The agent's ID, such as "cagt_01HX...".

      - `AdminAPIKeyActor object`

        - `type: optional "admin_api_key_actor"`

          default: admin_api_key_actor

        - `admin_api_key_id: string`

        - `ip_address: string`

        - `user_agent: string`

      - `ServiceAccountActor object`

        - `type: optional "service_account_actor"`

          default: service_account_actor

        - `ip_address: string`

        - `service_account_id: string`

        - `user_agent: string`

      - `ScimDirectorySyncActor object`

        - `type: optional "scim_directory_sync_actor"`

          default: scim_directory_sync_actor

        - `directory_id: string`

        - `workos_event_id: string`

        - `idp_connection_type: optional string or null`

      - `FederatedIdentityActor object`

        A federated external workload authenticated via a verified OIDC token.

        Carries the verified issuer, subject, and audience claims from the
        presented JWT.

        - `type: optional "federated_identity_actor"`

          default: federated_identity_actor

        - `issuer: string`

        - `subject: string`

        - `audience: optional array of string`

        - `ip_address: optional string or null`

        - `user_agent: optional string or null`

      - `FederatedActor object`

        An external identity asserted by a trusted provider — a cloud-provider
        gateway or a customer-registered federation issuer — acting without an
        Anthropic-provisioned account or service account.

        - `type: optional "federated_actor"`

          default: federated_actor

        - `provider: Aws or Azure or Gcp or Oidc`

          - `Aws object`

            Asserting party: the AWS account the organization is bound to.

            - `type: optional "aws"`

              default: aws

            - `account_id: string`

            - `signed_principal: string`

              The AWS-signed ARN of the IAM principal that requested the token.

          - `Azure object`

            Asserting party: the Azure subscription the organization is bound to.

            - `type: optional "azure"`

              default: azure

            - `subscription_id: string`

          - `Gcp object`

            Asserting party: the GCP project the organization is bound to.

            - `type: optional "gcp"`

              default: gcp

            - `project_number: string`

          - `Oidc object`

            Asserting party: a customer-registered OIDC federation issuer.

            - `type: optional "oidc"`

              default: oidc

            - `issuer: optional string or null`

              The federation issuer's URL. Null when the presented credential failed verification.

        - `ip_address: optional string or null`

        - `subject: optional string or null`

          The provider's verified identifier for the caller; its form depends on the provider.

        - `user_agent: optional string or null`

      - `AttestedDeviceActor object`

        An attested mobile device authenticated via Apple App Attest.

        - `type: optional "attested_device_actor"`

          default: attested_device_actor

        - `external_client_id: string`

        - `kid_hash: string`

        - `ip_address: optional string or null`

        - `user_agent: optional string or null`

    - `integration_id: string`

      Tagged ID of the GitHub integration, e.g. "claude_sync_source_01HX...".

    - `id: optional string`

      Unique identifier for the activity e.g. 'activity_abcd1234'

    - `created_at: optional string`

      When this activity occurred.

      format: date-time

    - `organization_id: optional string or null`

      Organization ID this activity is associated with

    - `organization_name: optional string or null`

      Name of the GitHub organization the integration is connected to, when known.

    - `organization_uuid: optional string or null`

      Organization UUID where the activity occurred. Null when the activity is not tied to an organization (for example, login and logout events or calls to the Compliance API).

    - `repository_name: optional string or null`

      Name of the GitHub repository the integration is connected to, when known.

  - `GitHubAppInstallationLinked object`

    An installation of the Claude GitHub App or the Claude Approvals GitHub App (a GitHub organization or user account where the App is installed) was linked to the organization, letting the organization's Claude Code features act on that GitHub account's repositories through it.

    - `type: optional "github_app_installation_linked"`

      default: github_app_installation_linked

    - `actor: APIActor or UserActor or UnauthenticatedUserActor or 9 more`

      - `APIActor object`

        - `type: optional "api_actor"`

          default: api_actor

        - `api_key_id: string`

        - `ip_address: string`

        - `user_agent: string`

      - `UserActor object`

        - `type: optional "user_actor"`

          default: user_actor

        - `email_address: string`

          format: email

        - `ip_address: string`

        - `user_agent: string`

        - `user_id: string`

      - `UnauthenticatedUserActor object`

        - `type: optional "unauthenticated_user_actor"`

          default: unauthenticated_user_actor

        - `ip_address: string`

        - `user_agent: string`

        - `unauthenticated_email_address: optional string or null`

          format: email

      - `AnthropicActor object`

        - `type: optional "anthropic_actor"`

          default: anthropic_actor

        - `email_address: optional string or null`

          format: email

      - `SystemActor object`

        Automated background processing performed by Anthropic systems, acting
        without a user or customer credential.

        - `type: optional "system_actor"`

          default: system_actor

        - `service: optional string or null`

          Name of the automated process that performed the action, when known.

      - `AgentActor object`

        An agent acting under its own identity rather than a user's.

        - `type: optional "agent_actor"`

          default: agent_actor

        - `agent_id: string`

          The agent's ID, such as "cagt_01HX...".

      - `AdminAPIKeyActor object`

        - `type: optional "admin_api_key_actor"`

          default: admin_api_key_actor

        - `admin_api_key_id: string`

        - `ip_address: string`

        - `user_agent: string`

      - `ServiceAccountActor object`

        - `type: optional "service_account_actor"`

          default: service_account_actor

        - `ip_address: string`

        - `service_account_id: string`

        - `user_agent: string`

      - `ScimDirectorySyncActor object`

        - `type: optional "scim_directory_sync_actor"`

          default: scim_directory_sync_actor

        - `directory_id: string`

        - `workos_event_id: string`

        - `idp_connection_type: optional string or null`

      - `FederatedIdentityActor object`

        A federated external workload authenticated via a verified OIDC token.

        Carries the verified issuer, subject, and audience claims from the
        presented JWT.

        - `type: optional "federated_identity_actor"`

          default: federated_identity_actor

        - `issuer: string`

        - `subject: string`

        - `audience: optional array of string`

        - `ip_address: optional string or null`

        - `user_agent: optional string or null`

      - `FederatedActor object`

        An external identity asserted by a trusted provider — a cloud-provider
        gateway or a customer-registered federation issuer — acting without an
        Anthropic-provisioned account or service account.

        - `type: optional "federated_actor"`

          default: federated_actor

        - `provider: Aws or Azure or Gcp or Oidc`

          - `Aws object`

            Asserting party: the AWS account the organization is bound to.

            - `type: optional "aws"`

              default: aws

            - `account_id: string`

            - `signed_principal: string`

              The AWS-signed ARN of the IAM principal that requested the token.

          - `Azure object`

            Asserting party: the Azure subscription the organization is bound to.

            - `type: optional "azure"`

              default: azure

            - `subscription_id: string`

          - `Gcp object`

            Asserting party: the GCP project the organization is bound to.

            - `type: optional "gcp"`

              default: gcp

            - `project_number: string`

          - `Oidc object`

            Asserting party: a customer-registered OIDC federation issuer.

            - `type: optional "oidc"`

              default: oidc

            - `issuer: optional string or null`

              The federation issuer's URL. Null when the presented credential failed verification.

        - `ip_address: optional string or null`

        - `subject: optional string or null`

          The provider's verified identifier for the caller; its form depends on the provider.

        - `user_agent: optional string or null`

      - `AttestedDeviceActor object`

        An attested mobile device authenticated via Apple App Attest.

        - `type: optional "attested_device_actor"`

          default: attested_device_actor

        - `external_client_id: string`

        - `kid_hash: string`

        - `ip_address: optional string or null`

        - `user_agent: optional string or null`

    - `github_installation_id: number`

      Numeric GitHub ID of the installation that was linked

    - `id: optional string`

      Unique identifier for the activity e.g. 'activity_abcd1234'

    - `created_at: optional string`

      When this activity occurred.

      format: date-time

    - `github_account_login: optional string or null`

      Login of the GitHub organization or user account the App is installed on

    - `github_account_type: optional string or null`

      Whether that GitHub account is an organization or a user account, as reported by GitHub ("Organization" or "User")

    - `github_app: optional "claude_approvals" or "unspecified" or null`

      Which GitHub App the installation belongs to. Set only for the Claude Approvals GitHub App (`claude_approvals`); when absent, the installation belongs to the Claude GitHub App.

      - `"claude_approvals"`

      - `"unspecified"`

    - `organization_id: optional string or null`

      Organization ID this activity is associated with

    - `organization_uuid: optional string or null`

      Organization UUID where the activity occurred. Null when the activity is not tied to an organization (for example, login and logout events or calls to the Compliance API).

  - `GitHubAppInstallationUnlinked object`

    An installation of the Claude GitHub App or the Claude Approvals GitHub App was unlinked from the organization, so the organization's Claude Code features can no longer act on that GitHub account's repositories through it.

    - `type: optional "github_app_installation_unlinked"`

      default: github_app_installation_unlinked

    - `actor: APIActor or UserActor or UnauthenticatedUserActor or 9 more`

      - `APIActor object`

        - `type: optional "api_actor"`

          default: api_actor

        - `api_key_id: string`

        - `ip_address: string`

        - `user_agent: string`

      - `UserActor object`

        - `type: optional "user_actor"`

          default: user_actor

        - `email_address: string`

          format: email

        - `ip_address: string`

        - `user_agent: string`

        - `user_id: string`

      - `UnauthenticatedUserActor object`

        - `type: optional "unauthenticated_user_actor"`

          default: unauthenticated_user_actor

        - `ip_address: string`

        - `user_agent: string`

        - `unauthenticated_email_address: optional string or null`

          format: email

      - `AnthropicActor object`

        - `type: optional "anthropic_actor"`

          default: anthropic_actor

        - `email_address: optional string or null`

          format: email

      - `SystemActor object`

        Automated background processing performed by Anthropic systems, acting
        without a user or customer credential.

        - `type: optional "system_actor"`

          default: system_actor

        - `service: optional string or null`

          Name of the automated process that performed the action, when known.

      - `AgentActor object`

        An agent acting under its own identity rather than a user's.

        - `type: optional "agent_actor"`

          default: agent_actor

        - `agent_id: string`

          The agent's ID, such as "cagt_01HX...".

      - `AdminAPIKeyActor object`

        - `type: optional "admin_api_key_actor"`

          default: admin_api_key_actor

        - `admin_api_key_id: string`

        - `ip_address: string`

        - `user_agent: string`

      - `ServiceAccountActor object`

        - `type: optional "service_account_actor"`

          default: service_account_actor

        - `ip_address: string`

        - `service_account_id: string`

        - `user_agent: string`

      - `ScimDirectorySyncActor object`

        - `type: optional "scim_directory_sync_actor"`

          default: scim_directory_sync_actor

        - `directory_id: string`

        - `workos_event_id: string`

        - `idp_connection_type: optional string or null`

      - `FederatedIdentityActor object`

        A federated external workload authenticated via a verified OIDC token.

        Carries the verified issuer, subject, and audience claims from the
        presented JWT.

        - `type: optional "federated_identity_actor"`

          default: federated_identity_actor

        - `issuer: string`

        - `subject: string`

        - `audience: optional array of string`

        - `ip_address: optional string or null`

        - `user_agent: optional string or null`

      - `FederatedActor object`

        An external identity asserted by a trusted provider — a cloud-provider
        gateway or a customer-registered federation issuer — acting without an
        Anthropic-provisioned account or service account.

        - `type: optional "federated_actor"`

          default: federated_actor

        - `provider: Aws or Azure or Gcp or Oidc`

          - `Aws object`

            Asserting party: the AWS account the organization is bound to.

            - `type: optional "aws"`

              default: aws

            - `account_id: string`

            - `signed_principal: string`

              The AWS-signed ARN of the IAM principal that requested the token.

          - `Azure object`

            Asserting party: the Azure subscription the organization is bound to.

            - `type: optional "azure"`

              default: azure

            - `subscription_id: string`

          - `Gcp object`

            Asserting party: the GCP project the organization is bound to.

            - `type: optional "gcp"`

              default: gcp

            - `project_number: string`

          - `Oidc object`

            Asserting party: a customer-registered OIDC federation issuer.

            - `type: optional "oidc"`

              default: oidc

            - `issuer: optional string or null`

              The federation issuer's URL. Null when the presented credential failed verification.

        - `ip_address: optional string or null`

        - `subject: optional string or null`

          The provider's verified identifier for the caller; its form depends on the provider.

        - `user_agent: optional string or null`

      - `AttestedDeviceActor object`

        An attested mobile device authenticated via Apple App Attest.

        - `type: optional "attested_device_actor"`

          default: attested_device_actor

        - `external_client_id: string`

        - `kid_hash: string`

        - `ip_address: optional string or null`

        - `user_agent: optional string or null`

    - `github_installation_id: number`

      Numeric GitHub ID of the installation that was unlinked

    - `id: optional string`

      Unique identifier for the activity e.g. 'activity_abcd1234'

    - `created_at: optional string`

      When this activity occurred.

      format: date-time

    - `github_account_login: optional string or null`

      Login of the GitHub organization or user account the App is installed on

    - `github_account_type: optional string or null`

      Whether that GitHub account is an organization or a user account, as reported by GitHub ("Organization" or "User")

    - `github_app: optional "claude_approvals" or "unspecified" or null`

      Which GitHub App the installation belongs to. Set only for the Claude Approvals GitHub App (`claude_approvals`); when absent, the installation belongs to the Claude GitHub App.

      - `"claude_approvals"`

      - `"unspecified"`

    - `organization_id: optional string or null`

      Organization ID this activity is associated with

    - `organization_uuid: optional string or null`

      Organization UUID where the activity occurred. Null when the activity is not tied to an organization (for example, login and logout events or calls to the Compliance API).

  - `GitHubAppLinkAllowlistUpdated object`

    The organization's allowlist of GitHub accounts for the Claude GitHub App was turned on or off, or the accounts on it were changed.

    - `type: optional "github_app_link_allowlist_updated"`

      default: github_app_link_allowlist_updated

    - `actor: APIActor or UserActor or UnauthenticatedUserActor or 9 more`

      - `APIActor object`

        - `type: optional "api_actor"`

          default: api_actor

        - `api_key_id: string`

        - `ip_address: string`

        - `user_agent: string`

      - `UserActor object`

        - `type: optional "user_actor"`

          default: user_actor

        - `email_address: string`

          format: email

        - `ip_address: string`

        - `user_agent: string`

        - `user_id: string`

      - `UnauthenticatedUserActor object`

        - `type: optional "unauthenticated_user_actor"`

          default: unauthenticated_user_actor

        - `ip_address: string`

        - `user_agent: string`

        - `unauthenticated_email_address: optional string or null`

          format: email

      - `AnthropicActor object`

        - `type: optional "anthropic_actor"`

          default: anthropic_actor

        - `email_address: optional string or null`

          format: email

      - `SystemActor object`

        Automated background processing performed by Anthropic systems, acting
        without a user or customer credential.

        - `type: optional "system_actor"`

          default: system_actor

        - `service: optional string or null`

          Name of the automated process that performed the action, when known.

      - `AgentActor object`

        An agent acting under its own identity rather than a user's.

        - `type: optional "agent_actor"`

          default: agent_actor

        - `agent_id: string`

          The agent's ID, such as "cagt_01HX...".

      - `AdminAPIKeyActor object`

        - `type: optional "admin_api_key_actor"`

          default: admin_api_key_actor

        - `admin_api_key_id: string`

        - `ip_address: string`

        - `user_agent: string`

      - `ServiceAccountActor object`

        - `type: optional "service_account_actor"`

          default: service_account_actor

        - `ip_address: string`

        - `service_account_id: string`

        - `user_agent: string`

      - `ScimDirectorySyncActor object`

        - `type: optional "scim_directory_sync_actor"`

          default: scim_directory_sync_actor

        - `directory_id: string`

        - `workos_event_id: string`

        - `idp_connection_type: optional string or null`

      - `FederatedIdentityActor object`

        A federated external workload authenticated via a verified OIDC token.

        Carries the verified issuer, subject, and audience claims from the
        presented JWT.

        - `type: optional "federated_identity_actor"`

          default: federated_identity_actor

        - `issuer: string`

        - `subject: string`

        - `audience: optional array of string`

        - `ip_address: optional string or null`

        - `user_agent: optional string or null`

      - `FederatedActor object`

        An external identity asserted by a trusted provider — a cloud-provider
        gateway or a customer-registered federation issuer — acting without an
        Anthropic-provisioned account or service account.

        - `type: optional "federated_actor"`

          default: federated_actor

        - `provider: Aws or Azure or Gcp or Oidc`

          - `Aws object`

            Asserting party: the AWS account the organization is bound to.

            - `type: optional "aws"`

              default: aws

            - `account_id: string`

            - `signed_principal: string`

              The AWS-signed ARN of the IAM principal that requested the token.

          - `Azure object`

            Asserting party: the Azure subscription the organization is bound to.

            - `type: optional "azure"`

              default: azure

            - `subscription_id: string`

          - `Gcp object`

            Asserting party: the GCP project the organization is bound to.

            - `type: optional "gcp"`

              default: gcp

            - `project_number: string`

          - `Oidc object`

            Asserting party: a customer-registered OIDC federation issuer.

            - `type: optional "oidc"`

              default: oidc

            - `issuer: optional string or null`

              The federation issuer's URL. Null when the presented credential failed verification.

        - `ip_address: optional string or null`

        - `subject: optional string or null`

          The provider's verified identifier for the caller; its form depends on the provider.

        - `user_agent: optional string or null`

      - `AttestedDeviceActor object`

        An attested mobile device authenticated via Apple App Attest.

        - `type: optional "attested_device_actor"`

          default: attested_device_actor

        - `external_client_id: string`

        - `kid_hash: string`

        - `ip_address: optional string or null`

        - `user_agent: optional string or null`

    - `enabled: boolean`

      Whether the allowlist is on after the update.

    - `id: optional string`

      Unique identifier for the activity e.g. 'activity_abcd1234'

    - `created_at: optional string`

      When this activity occurred.

      format: date-time

    - `github_account_ids_added: optional array of number`

      Numeric GitHub IDs of the organization or user accounts that the update added to the allowlist. At most 1,000 entries.

    - `github_account_ids_removed: optional array of number`

      Numeric GitHub IDs of the organization or user accounts that the update removed from the allowlist. At most 1,000 entries.

    - `organization_id: optional string or null`

      Organization ID this activity is associated with

    - `organization_uuid: optional string or null`

      Organization UUID where the activity occurred. Null when the activity is not tied to an organization (for example, login and logout events or calls to the Compliance API).

  - `GitHubTokenImport object`

    A user attempted to import a personal GitHub access token for use with Claude Code. The `result` field indicates the outcome of the import (imported, rejected, or failed).

    - `type: optional "github_token_import"`

      default: github_token_import

    - `actor: APIActor or UserActor or UnauthenticatedUserActor or 9 more`

      - `APIActor object`

        - `type: optional "api_actor"`

          default: api_actor

        - `api_key_id: string`

        - `ip_address: string`

        - `user_agent: string`

      - `UserActor object`

        - `type: optional "user_actor"`

          default: user_actor

        - `email_address: string`

          format: email

        - `ip_address: string`

        - `user_agent: string`

        - `user_id: string`

      - `UnauthenticatedUserActor object`

        - `type: optional "unauthenticated_user_actor"`

          default: unauthenticated_user_actor

        - `ip_address: string`

        - `user_agent: string`

        - `unauthenticated_email_address: optional string or null`

          format: email

      - `AnthropicActor object`

        - `type: optional "anthropic_actor"`

          default: anthropic_actor

        - `email_address: optional string or null`

          format: email

      - `SystemActor object`

        Automated background processing performed by Anthropic systems, acting
        without a user or customer credential.

        - `type: optional "system_actor"`

          default: system_actor

        - `service: optional string or null`

          Name of the automated process that performed the action, when known.

      - `AgentActor object`

        An agent acting under its own identity rather than a user's.

        - `type: optional "agent_actor"`

          default: agent_actor

        - `agent_id: string`

          The agent's ID, such as "cagt_01HX...".

      - `AdminAPIKeyActor object`

        - `type: optional "admin_api_key_actor"`

          default: admin_api_key_actor

        - `admin_api_key_id: string`

        - `ip_address: string`

        - `user_agent: string`

      - `ServiceAccountActor object`

        - `type: optional "service_account_actor"`

          default: service_account_actor

        - `ip_address: string`

        - `service_account_id: string`

        - `user_agent: string`

      - `ScimDirectorySyncActor object`

        - `type: optional "scim_directory_sync_actor"`

          default: scim_directory_sync_actor

        - `directory_id: string`

        - `workos_event_id: string`

        - `idp_connection_type: optional string or null`

      - `FederatedIdentityActor object`

        A federated external workload authenticated via a verified OIDC token.

        Carries the verified issuer, subject, and audience claims from the
        presented JWT.

        - `type: optional "federated_identity_actor"`

          default: federated_identity_actor

        - `issuer: string`

        - `subject: string`

        - `audience: optional array of string`

        - `ip_address: optional string or null`

        - `user_agent: optional string or null`

      - `FederatedActor object`

        An external identity asserted by a trusted provider — a cloud-provider
        gateway or a customer-registered federation issuer — acting without an
        Anthropic-provisioned account or service account.

        - `type: optional "federated_actor"`

          default: federated_actor

        - `provider: Aws or Azure or Gcp or Oidc`

          - `Aws object`

            Asserting party: the AWS account the organization is bound to.

            - `type: optional "aws"`

              default: aws

            - `account_id: string`

            - `signed_principal: string`

              The AWS-signed ARN of the IAM principal that requested the token.

          - `Azure object`

            Asserting party: the Azure subscription the organization is bound to.

            - `type: optional "azure"`

              default: azure

            - `subscription_id: string`

          - `Gcp object`

            Asserting party: the GCP project the organization is bound to.

            - `type: optional "gcp"`

              default: gcp

            - `project_number: string`

          - `Oidc object`

            Asserting party: a customer-registered OIDC federation issuer.

            - `type: optional "oidc"`

              default: oidc

            - `issuer: optional string or null`

              The federation issuer's URL. Null when the presented credential failed verification.

        - `ip_address: optional string or null`

        - `subject: optional string or null`

          The provider's verified identifier for the caller; its form depends on the provider.

        - `user_agent: optional string or null`

      - `AttestedDeviceActor object`

        An attested mobile device authenticated via Apple App Attest.

        - `type: optional "attested_device_actor"`

          default: attested_device_actor

        - `external_client_id: string`

        - `kid_hash: string`

        - `ip_address: optional string or null`

        - `user_agent: optional string or null`

    - `result: "failed_internal" or "imported" or "rejected_feature_disabled" or 5 more`

      The outcome of the import.

      - `"failed_internal"`

      - `"imported"`

      - `"rejected_feature_disabled"`

      - `"rejected_invalid_credential"`

      - `"rejected_missing_repo_scope"`

      - `"rejected_tenant_not_ready"`

      - `"rejected_zdr_policy"`

      - `"unspecified"`

    - `source: string`

      How the token was imported.

    - `id: optional string`

      Unique identifier for the activity e.g. 'activity_abcd1234'

    - `created_at: optional string`

      When this activity occurred.

      format: date-time

    - `github_username: optional string or null`

      The GitHub username the imported token authenticates as, when known.

    - `granted_scopes: optional string or null`

      The scopes granted to the imported token, when available.

    - `organization_id: optional string or null`

      Organization ID this activity is associated with

    - `organization_uuid: optional string or null`

      Organization UUID where the activity occurred. Null when the activity is not tied to an organization (for example, login and logout events or calls to the Compliance API).

    - `token_fingerprint_sha256: optional string or null`

      Not populated.

  - `GitlabConfigurationCreated object`

    An organization admin created a self-managed GitLab configuration for syncing plugin marketplaces.

    - `type: optional "gitlab_configuration_created"`

      default: gitlab_configuration_created

    - `actor: APIActor or UserActor or UnauthenticatedUserActor or 9 more`

      - `APIActor object`

        - `type: optional "api_actor"`

          default: api_actor

        - `api_key_id: string`

        - `ip_address: string`

        - `user_agent: string`

      - `UserActor object`

        - `type: optional "user_actor"`

          default: user_actor

        - `email_address: string`

          format: email

        - `ip_address: string`

        - `user_agent: string`

        - `user_id: string`

      - `UnauthenticatedUserActor object`

        - `type: optional "unauthenticated_user_actor"`

          default: unauthenticated_user_actor

        - `ip_address: string`

        - `user_agent: string`

        - `unauthenticated_email_address: optional string or null`

          format: email

      - `AnthropicActor object`

        - `type: optional "anthropic_actor"`

          default: anthropic_actor

        - `email_address: optional string or null`

          format: email

      - `SystemActor object`

        Automated background processing performed by Anthropic systems, acting
        without a user or customer credential.

        - `type: optional "system_actor"`

          default: system_actor

        - `service: optional string or null`

          Name of the automated process that performed the action, when known.

      - `AgentActor object`

        An agent acting under its own identity rather than a user's.

        - `type: optional "agent_actor"`

          default: agent_actor

        - `agent_id: string`

          The agent's ID, such as "cagt_01HX...".

      - `AdminAPIKeyActor object`

        - `type: optional "admin_api_key_actor"`

          default: admin_api_key_actor

        - `admin_api_key_id: string`

        - `ip_address: string`

        - `user_agent: string`

      - `ServiceAccountActor object`

        - `type: optional "service_account_actor"`

          default: service_account_actor

        - `ip_address: string`

        - `service_account_id: string`

        - `user_agent: string`

      - `ScimDirectorySyncActor object`

        - `type: optional "scim_directory_sync_actor"`

          default: scim_directory_sync_actor

        - `directory_id: string`

        - `workos_event_id: string`

        - `idp_connection_type: optional string or null`

      - `FederatedIdentityActor object`

        A federated external workload authenticated via a verified OIDC token.

        Carries the verified issuer, subject, and audience claims from the
        presented JWT.

        - `type: optional "federated_identity_actor"`

          default: federated_identity_actor

        - `issuer: string`

        - `subject: string`

        - `audience: optional array of string`

        - `ip_address: optional string or null`

        - `user_agent: optional string or null`

      - `FederatedActor object`

        An external identity asserted by a trusted provider — a cloud-provider
        gateway or a customer-registered federation issuer — acting without an
        Anthropic-provisioned account or service account.

        - `type: optional "federated_actor"`

          default: federated_actor

        - `provider: Aws or Azure or Gcp or Oidc`

          - `Aws object`

            Asserting party: the AWS account the organization is bound to.

            - `type: optional "aws"`

              default: aws

            - `account_id: string`

            - `signed_principal: string`

              The AWS-signed ARN of the IAM principal that requested the token.

          - `Azure object`

            Asserting party: the Azure subscription the organization is bound to.

            - `type: optional "azure"`

              default: azure

            - `subscription_id: string`

          - `Gcp object`

            Asserting party: the GCP project the organization is bound to.

            - `type: optional "gcp"`

              default: gcp

            - `project_number: string`

          - `Oidc object`

            Asserting party: a customer-registered OIDC federation issuer.

            - `type: optional "oidc"`

              default: oidc

            - `issuer: optional string or null`

              The federation issuer's URL. Null when the presented credential failed verification.

        - `ip_address: optional string or null`

        - `subject: optional string or null`

          The provider's verified identifier for the caller; its form depends on the provider.

        - `user_agent: optional string or null`

      - `AttestedDeviceActor object`

        An attested mobile device authenticated via Apple App Attest.

        - `type: optional "attested_device_actor"`

          default: attested_device_actor

        - `external_client_id: string`

        - `kid_hash: string`

        - `ip_address: optional string or null`

        - `user_agent: optional string or null`

    - `gitlab_configuration_id: string`

      ID of the GitLab configuration

    - `id: optional string`

      Unique identifier for the activity e.g. 'activity_abcd1234'

    - `created_at: optional string`

      When this activity occurred.

      format: date-time

    - `display_name: optional string or null`

      Display name given to the configuration

    - `hostname: optional string or null`

      Hostname of the GitLab instance

    - `organization_id: optional string or null`

      Organization ID this activity is associated with

    - `organization_uuid: optional string or null`

      Organization UUID where the activity occurred. Null when the activity is not tied to an organization (for example, login and logout events or calls to the Compliance API).

    - `port: optional number or null`

      Custom port, if not the HTTPS default

  - `GitlabConfigurationDeleted object`

    An organization admin deleted a self-managed GitLab configuration.

    - `type: optional "gitlab_configuration_deleted"`

      default: gitlab_configuration_deleted

    - `actor: APIActor or UserActor or UnauthenticatedUserActor or 9 more`

      - `APIActor object`

        - `type: optional "api_actor"`

          default: api_actor

        - `api_key_id: string`

        - `ip_address: string`

        - `user_agent: string`

      - `UserActor object`

        - `type: optional "user_actor"`

          default: user_actor

        - `email_address: string`

          format: email

        - `ip_address: string`

        - `user_agent: string`

        - `user_id: string`

      - `UnauthenticatedUserActor object`

        - `type: optional "unauthenticated_user_actor"`

          default: unauthenticated_user_actor

        - `ip_address: string`

        - `user_agent: string`

        - `unauthenticated_email_address: optional string or null`

          format: email

      - `AnthropicActor object`

        - `type: optional "anthropic_actor"`

          default: anthropic_actor

        - `email_address: optional string or null`

          format: email

      - `SystemActor object`

        Automated background processing performed by Anthropic systems, acting
        without a user or customer credential.

        - `type: optional "system_actor"`

          default: system_actor

        - `service: optional string or null`

          Name of the automated process that performed the action, when known.

      - `AgentActor object`

        An agent acting under its own identity rather than a user's.

        - `type: optional "agent_actor"`

          default: agent_actor

        - `agent_id: string`

          The agent's ID, such as "cagt_01HX...".

      - `AdminAPIKeyActor object`

        - `type: optional "admin_api_key_actor"`

          default: admin_api_key_actor

        - `admin_api_key_id: string`

        - `ip_address: string`

        - `user_agent: string`

      - `ServiceAccountActor object`

        - `type: optional "service_account_actor"`

          default: service_account_actor

        - `ip_address: string`

        - `service_account_id: string`

        - `user_agent: string`

      - `ScimDirectorySyncActor object`

        - `type: optional "scim_directory_sync_actor"`

          default: scim_directory_sync_actor

        - `directory_id: string`

        - `workos_event_id: string`

        - `idp_connection_type: optional string or null`

      - `FederatedIdentityActor object`

        A federated external workload authenticated via a verified OIDC token.

        Carries the verified issuer, subject, and audience claims from the
        presented JWT.

        - `type: optional "federated_identity_actor"`

          default: federated_identity_actor

        - `issuer: string`

        - `subject: string`

        - `audience: optional array of string`

        - `ip_address: optional string or null`

        - `user_agent: optional string or null`

      - `FederatedActor object`

        An external identity asserted by a trusted provider — a cloud-provider
        gateway or a customer-registered federation issuer — acting without an
        Anthropic-provisioned account or service account.

        - `type: optional "federated_actor"`

          default: federated_actor

        - `provider: Aws or Azure or Gcp or Oidc`

          - `Aws object`

            Asserting party: the AWS account the organization is bound to.

            - `type: optional "aws"`

              default: aws

            - `account_id: string`

            - `signed_principal: string`

              The AWS-signed ARN of the IAM principal that requested the token.

          - `Azure object`

            Asserting party: the Azure subscription the organization is bound to.

            - `type: optional "azure"`

              default: azure

            - `subscription_id: string`

          - `Gcp object`

            Asserting party: the GCP project the organization is bound to.

            - `type: optional "gcp"`

              default: gcp

            - `project_number: string`

          - `Oidc object`

            Asserting party: a customer-registered OIDC federation issuer.

            - `type: optional "oidc"`

              default: oidc

            - `issuer: optional string or null`

              The federation issuer's URL. Null when the presented credential failed verification.

        - `ip_address: optional string or null`

        - `subject: optional string or null`

          The provider's verified identifier for the caller; its form depends on the provider.

        - `user_agent: optional string or null`

      - `AttestedDeviceActor object`

        An attested mobile device authenticated via Apple App Attest.

        - `type: optional "attested_device_actor"`

          default: attested_device_actor

        - `external_client_id: string`

        - `kid_hash: string`

        - `ip_address: optional string or null`

        - `user_agent: optional string or null`

    - `gitlab_configuration_id: string`

      ID of the GitLab configuration

    - `id: optional string`

      Unique identifier for the activity e.g. 'activity_abcd1234'

    - `created_at: optional string`

      When this activity occurred.

      format: date-time

    - `display_name: optional string or null`

      Display name the configuration had when deleted

    - `hostname: optional string or null`

      Hostname of the GitLab instance

    - `organization_id: optional string or null`

      Organization ID this activity is associated with

    - `organization_uuid: optional string or null`

      Organization UUID where the activity occurred. Null when the activity is not tied to an organization (for example, login and logout events or calls to the Compliance API).

    - `port: optional number or null`

      Custom port, if not the HTTPS default

  - `GitlabConfigurationUpdated object`

    An organization admin updated a self-managed GitLab configuration. Previous/new field pairs are recorded only for settings that changed in the update; secret credentials are never recorded, only whether they were replaced.

    - `type: optional "gitlab_configuration_updated"`

      default: gitlab_configuration_updated

    - `actor: APIActor or UserActor or UnauthenticatedUserActor or 9 more`

      - `APIActor object`

        - `type: optional "api_actor"`

          default: api_actor

        - `api_key_id: string`

        - `ip_address: string`

        - `user_agent: string`

      - `UserActor object`

        - `type: optional "user_actor"`

          default: user_actor

        - `email_address: string`

          format: email

        - `ip_address: string`

        - `user_agent: string`

        - `user_id: string`

      - `UnauthenticatedUserActor object`

        - `type: optional "unauthenticated_user_actor"`

          default: unauthenticated_user_actor

        - `ip_address: string`

        - `user_agent: string`

        - `unauthenticated_email_address: optional string or null`

          format: email

      - `AnthropicActor object`

        - `type: optional "anthropic_actor"`

          default: anthropic_actor

        - `email_address: optional string or null`

          format: email

      - `SystemActor object`

        Automated background processing performed by Anthropic systems, acting
        without a user or customer credential.

        - `type: optional "system_actor"`

          default: system_actor

        - `service: optional string or null`

          Name of the automated process that performed the action, when known.

      - `AgentActor object`

        An agent acting under its own identity rather than a user's.

        - `type: optional "agent_actor"`

          default: agent_actor

        - `agent_id: string`

          The agent's ID, such as "cagt_01HX...".

      - `AdminAPIKeyActor object`

        - `type: optional "admin_api_key_actor"`

          default: admin_api_key_actor

        - `admin_api_key_id: string`

        - `ip_address: string`

        - `user_agent: string`

      - `ServiceAccountActor object`

        - `type: optional "service_account_actor"`

          default: service_account_actor

        - `ip_address: string`

        - `service_account_id: string`

        - `user_agent: string`

      - `ScimDirectorySyncActor object`

        - `type: optional "scim_directory_sync_actor"`

          default: scim_directory_sync_actor

        - `directory_id: string`

        - `workos_event_id: string`

        - `idp_connection_type: optional string or null`

      - `FederatedIdentityActor object`

        A federated external workload authenticated via a verified OIDC token.

        Carries the verified issuer, subject, and audience claims from the
        presented JWT.

        - `type: optional "federated_identity_actor"`

          default: federated_identity_actor

        - `issuer: string`

        - `subject: string`

        - `audience: optional array of string`

        - `ip_address: optional string or null`

        - `user_agent: optional string or null`

      - `FederatedActor object`

        An external identity asserted by a trusted provider — a cloud-provider
        gateway or a customer-registered federation issuer — acting without an
        Anthropic-provisioned account or service account.

        - `type: optional "federated_actor"`

          default: federated_actor

        - `provider: Aws or Azure or Gcp or Oidc`

          - `Aws object`

            Asserting party: the AWS account the organization is bound to.

            - `type: optional "aws"`

              default: aws

            - `account_id: string`

            - `signed_principal: string`

              The AWS-signed ARN of the IAM principal that requested the token.

          - `Azure object`

            Asserting party: the Azure subscription the organization is bound to.

            - `type: optional "azure"`

              default: azure

            - `subscription_id: string`

          - `Gcp object`

            Asserting party: the GCP project the organization is bound to.

            - `type: optional "gcp"`

              default: gcp

            - `project_number: string`

          - `Oidc object`

            Asserting party: a customer-registered OIDC federation issuer.

            - `type: optional "oidc"`

              default: oidc

            - `issuer: optional string or null`

              The federation issuer's URL. Null when the presented credential failed verification.

        - `ip_address: optional string or null`

        - `subject: optional string or null`

          The provider's verified identifier for the caller; its form depends on the provider.

        - `user_agent: optional string or null`

      - `AttestedDeviceActor object`

        An attested mobile device authenticated via Apple App Attest.

        - `type: optional "attested_device_actor"`

          default: attested_device_actor

        - `external_client_id: string`

        - `kid_hash: string`

        - `ip_address: optional string or null`

        - `user_agent: optional string or null`

    - `gitlab_configuration_id: string`

      ID of the GitLab configuration

    - `id: optional string`

      Unique identifier for the activity e.g. 'activity_abcd1234'

    - `access_token_updated: optional boolean or null`

      Whether the access token was replaced in this update

    - `created_at: optional string`

      When this activity occurred.

      format: date-time

    - `custom_ca_certificate_updated: optional boolean or null`

      Whether the custom CA certificate was replaced in this update

    - `display_name: optional string or null`

      New display name, when it changed

    - `hostname: optional string or null`

      Hostname of the GitLab instance (immutable; included for context)

    - `is_active: optional boolean or null`

      New active state, when it changed

    - `organization_id: optional string or null`

      Organization ID this activity is associated with

    - `organization_uuid: optional string or null`

      Organization UUID where the activity occurred. Null when the activity is not tied to an organization (for example, login and logout events or calls to the Compliance API).

    - `port: optional number or null`

      New port, when it changed

    - `previous_display_name: optional string or null`

      Display name before the change, when it changed

    - `previous_is_active: optional boolean or null`

      Active state before the change, when it changed

    - `previous_port: optional number or null`

      Port before the change, when it changed

  - `ClaudeGdriveIntegrationCreated object`

    A Google Drive integration was enabled for the organization.

    - `type: optional "claude_gdrive_integration_created"`

      default: claude_gdrive_integration_created

    - `actor: APIActor or UserActor or UnauthenticatedUserActor or 9 more`

      - `APIActor object`

        - `type: optional "api_actor"`

          default: api_actor

        - `api_key_id: string`

        - `ip_address: string`

        - `user_agent: string`

      - `UserActor object`

        - `type: optional "user_actor"`

          default: user_actor

        - `email_address: string`

          format: email

        - `ip_address: string`

        - `user_agent: string`

        - `user_id: string`

      - `UnauthenticatedUserActor object`

        - `type: optional "unauthenticated_user_actor"`

          default: unauthenticated_user_actor

        - `ip_address: string`

        - `user_agent: string`

        - `unauthenticated_email_address: optional string or null`

          format: email

      - `AnthropicActor object`

        - `type: optional "anthropic_actor"`

          default: anthropic_actor

        - `email_address: optional string or null`

          format: email

      - `SystemActor object`

        Automated background processing performed by Anthropic systems, acting
        without a user or customer credential.

        - `type: optional "system_actor"`

          default: system_actor

        - `service: optional string or null`

          Name of the automated process that performed the action, when known.

      - `AgentActor object`

        An agent acting under its own identity rather than a user's.

        - `type: optional "agent_actor"`

          default: agent_actor

        - `agent_id: string`

          The agent's ID, such as "cagt_01HX...".

      - `AdminAPIKeyActor object`

        - `type: optional "admin_api_key_actor"`

          default: admin_api_key_actor

        - `admin_api_key_id: string`

        - `ip_address: string`

        - `user_agent: string`

      - `ServiceAccountActor object`

        - `type: optional "service_account_actor"`

          default: service_account_actor

        - `ip_address: string`

        - `service_account_id: string`

        - `user_agent: string`

      - `ScimDirectorySyncActor object`

        - `type: optional "scim_directory_sync_actor"`

          default: scim_directory_sync_actor

        - `directory_id: string`

        - `workos_event_id: string`

        - `idp_connection_type: optional string or null`

      - `FederatedIdentityActor object`

        A federated external workload authenticated via a verified OIDC token.

        Carries the verified issuer, subject, and audience claims from the
        presented JWT.

        - `type: optional "federated_identity_actor"`

          default: federated_identity_actor

        - `issuer: string`

        - `subject: string`

        - `audience: optional array of string`

        - `ip_address: optional string or null`

        - `user_agent: optional string or null`

      - `FederatedActor object`

        An external identity asserted by a trusted provider — a cloud-provider
        gateway or a customer-registered federation issuer — acting without an
        Anthropic-provisioned account or service account.

        - `type: optional "federated_actor"`

          default: federated_actor

        - `provider: Aws or Azure or Gcp or Oidc`

          - `Aws object`

            Asserting party: the AWS account the organization is bound to.

            - `type: optional "aws"`

              default: aws

            - `account_id: string`

            - `signed_principal: string`

              The AWS-signed ARN of the IAM principal that requested the token.

          - `Azure object`

            Asserting party: the Azure subscription the organization is bound to.

            - `type: optional "azure"`

              default: azure

            - `subscription_id: string`

          - `Gcp object`

            Asserting party: the GCP project the organization is bound to.

            - `type: optional "gcp"`

              default: gcp

            - `project_number: string`

          - `Oidc object`

            Asserting party: a customer-registered OIDC federation issuer.

            - `type: optional "oidc"`

              default: oidc

            - `issuer: optional string or null`

              The federation issuer's URL. Null when the presented credential failed verification.

        - `ip_address: optional string or null`

        - `subject: optional string or null`

          The provider's verified identifier for the caller; its form depends on the provider.

        - `user_agent: optional string or null`

      - `AttestedDeviceActor object`

        An attested mobile device authenticated via Apple App Attest.

        - `type: optional "attested_device_actor"`

          default: attested_device_actor

        - `external_client_id: string`

        - `kid_hash: string`

        - `ip_address: optional string or null`

        - `user_agent: optional string or null`

    - `integration_id: string`

      Tagged ID of the Google Drive integration, e.g. "claude_sync_source_01HX...".

    - `id: optional string`

      Unique identifier for the activity e.g. 'activity_abcd1234'

    - `attestations: optional array of object`

      Legal attestations given with this change, such as "safe_for_phi"; empty when the request carried none.

      - `type: string`

        Attestation type, such as "safe_for_phi" (acceptance of the HIPAA notice shown for the change).

      - `content_hash: string`

        Digest of the legal text that was accepted, identifying its version, as the actor's client reported it (not verified against a known document).

    - `created_at: optional string`

      When this activity occurred.

      format: date-time

    - `folder_id: optional string or null`

      Identifier of the Google Drive folder the integration is connected to, when known.

    - `organization_id: optional string or null`

      Organization ID this activity is associated with

    - `organization_uuid: optional string or null`

      Organization UUID where the activity occurred. Null when the activity is not tied to an organization (for example, login and logout events or calls to the Compliance API).

  - `ClaudeGdriveIntegrationDeleted object`

    A Google Drive integration was disabled for the organization.

    - `type: optional "claude_gdrive_integration_deleted"`

      default: claude_gdrive_integration_deleted

    - `actor: APIActor or UserActor or UnauthenticatedUserActor or 9 more`

      - `APIActor object`

        - `type: optional "api_actor"`

          default: api_actor

        - `api_key_id: string`

        - `ip_address: string`

        - `user_agent: string`

      - `UserActor object`

        - `type: optional "user_actor"`

          default: user_actor

        - `email_address: string`

          format: email

        - `ip_address: string`

        - `user_agent: string`

        - `user_id: string`

      - `UnauthenticatedUserActor object`

        - `type: optional "unauthenticated_user_actor"`

          default: unauthenticated_user_actor

        - `ip_address: string`

        - `user_agent: string`

        - `unauthenticated_email_address: optional string or null`

          format: email

      - `AnthropicActor object`

        - `type: optional "anthropic_actor"`

          default: anthropic_actor

        - `email_address: optional string or null`

          format: email

      - `SystemActor object`

        Automated background processing performed by Anthropic systems, acting
        without a user or customer credential.

        - `type: optional "system_actor"`

          default: system_actor

        - `service: optional string or null`

          Name of the automated process that performed the action, when known.

      - `AgentActor object`

        An agent acting under its own identity rather than a user's.

        - `type: optional "agent_actor"`

          default: agent_actor

        - `agent_id: string`

          The agent's ID, such as "cagt_01HX...".

      - `AdminAPIKeyActor object`

        - `type: optional "admin_api_key_actor"`

          default: admin_api_key_actor

        - `admin_api_key_id: string`

        - `ip_address: string`

        - `user_agent: string`

      - `ServiceAccountActor object`

        - `type: optional "service_account_actor"`

          default: service_account_actor

        - `ip_address: string`

        - `service_account_id: string`

        - `user_agent: string`

      - `ScimDirectorySyncActor object`

        - `type: optional "scim_directory_sync_actor"`

          default: scim_directory_sync_actor

        - `directory_id: string`

        - `workos_event_id: string`

        - `idp_connection_type: optional string or null`

      - `FederatedIdentityActor object`

        A federated external workload authenticated via a verified OIDC token.

        Carries the verified issuer, subject, and audience claims from the
        presented JWT.

        - `type: optional "federated_identity_actor"`

          default: federated_identity_actor

        - `issuer: string`

        - `subject: string`

        - `audience: optional array of string`

        - `ip_address: optional string or null`

        - `user_agent: optional string or null`

      - `FederatedActor object`

        An external identity asserted by a trusted provider — a cloud-provider
        gateway or a customer-registered federation issuer — acting without an
        Anthropic-provisioned account or service account.

        - `type: optional "federated_actor"`

          default: federated_actor

        - `provider: Aws or Azure or Gcp or Oidc`

          - `Aws object`

            Asserting party: the AWS account the organization is bound to.

            - `type: optional "aws"`

              default: aws

            - `account_id: string`

            - `signed_principal: string`

              The AWS-signed ARN of the IAM principal that requested the token.

          - `Azure object`

            Asserting party: the Azure subscription the organization is bound to.

            - `type: optional "azure"`

              default: azure

            - `subscription_id: string`

          - `Gcp object`

            Asserting party: the GCP project the organization is bound to.

            - `type: optional "gcp"`

              default: gcp

            - `project_number: string`

          - `Oidc object`

            Asserting party: a customer-registered OIDC federation issuer.

            - `type: optional "oidc"`

              default: oidc

            - `issuer: optional string or null`

              The federation issuer's URL. Null when the presented credential failed verification.

        - `ip_address: optional string or null`

        - `subject: optional string or null`

          The provider's verified identifier for the caller; its form depends on the provider.

        - `user_agent: optional string or null`

      - `AttestedDeviceActor object`

        An attested mobile device authenticated via Apple App Attest.

        - `type: optional "attested_device_actor"`

          default: attested_device_actor

        - `external_client_id: string`

        - `kid_hash: string`

        - `ip_address: optional string or null`

        - `user_agent: optional string or null`

    - `integration_id: string`

      Tagged ID of the Google Drive integration, e.g. "claude_sync_source_01HX...".

    - `id: optional string`

      Unique identifier for the activity e.g. 'activity_abcd1234'

    - `created_at: optional string`

      When this activity occurred.

      format: date-time

    - `folder_id: optional string or null`

      Identifier of the Google Drive folder the integration was connected to, when known.

    - `organization_id: optional string or null`

      Organization ID this activity is associated with

    - `organization_uuid: optional string or null`

      Organization UUID where the activity occurred. Null when the activity is not tied to an organization (for example, login and logout events or calls to the Compliance API).

  - `ClaudeGdriveIntegrationUpdated object`

    A Google Drive integration's configuration was updated.

    - `type: optional "claude_gdrive_integration_updated"`

      default: claude_gdrive_integration_updated

    - `actor: APIActor or UserActor or UnauthenticatedUserActor or 9 more`

      - `APIActor object`

        - `type: optional "api_actor"`

          default: api_actor

        - `api_key_id: string`

        - `ip_address: string`

        - `user_agent: string`

      - `UserActor object`

        - `type: optional "user_actor"`

          default: user_actor

        - `email_address: string`

          format: email

        - `ip_address: string`

        - `user_agent: string`

        - `user_id: string`

      - `UnauthenticatedUserActor object`

        - `type: optional "unauthenticated_user_actor"`

          default: unauthenticated_user_actor

        - `ip_address: string`

        - `user_agent: string`

        - `unauthenticated_email_address: optional string or null`

          format: email

      - `AnthropicActor object`

        - `type: optional "anthropic_actor"`

          default: anthropic_actor

        - `email_address: optional string or null`

          format: email

      - `SystemActor object`

        Automated background processing performed by Anthropic systems, acting
        without a user or customer credential.

        - `type: optional "system_actor"`

          default: system_actor

        - `service: optional string or null`

          Name of the automated process that performed the action, when known.

      - `AgentActor object`

        An agent acting under its own identity rather than a user's.

        - `type: optional "agent_actor"`

          default: agent_actor

        - `agent_id: string`

          The agent's ID, such as "cagt_01HX...".

      - `AdminAPIKeyActor object`

        - `type: optional "admin_api_key_actor"`

          default: admin_api_key_actor

        - `admin_api_key_id: string`

        - `ip_address: string`

        - `user_agent: string`

      - `ServiceAccountActor object`

        - `type: optional "service_account_actor"`

          default: service_account_actor

        - `ip_address: string`

        - `service_account_id: string`

        - `user_agent: string`

      - `ScimDirectorySyncActor object`

        - `type: optional "scim_directory_sync_actor"`

          default: scim_directory_sync_actor

        - `directory_id: string`

        - `workos_event_id: string`

        - `idp_connection_type: optional string or null`

      - `FederatedIdentityActor object`

        A federated external workload authenticated via a verified OIDC token.

        Carries the verified issuer, subject, and audience claims from the
        presented JWT.

        - `type: optional "federated_identity_actor"`

          default: federated_identity_actor

        - `issuer: string`

        - `subject: string`

        - `audience: optional array of string`

        - `ip_address: optional string or null`

        - `user_agent: optional string or null`

      - `FederatedActor object`

        An external identity asserted by a trusted provider — a cloud-provider
        gateway or a customer-registered federation issuer — acting without an
        Anthropic-provisioned account or service account.

        - `type: optional "federated_actor"`

          default: federated_actor

        - `provider: Aws or Azure or Gcp or Oidc`

          - `Aws object`

            Asserting party: the AWS account the organization is bound to.

            - `type: optional "aws"`

              default: aws

            - `account_id: string`

            - `signed_principal: string`

              The AWS-signed ARN of the IAM principal that requested the token.

          - `Azure object`

            Asserting party: the Azure subscription the organization is bound to.

            - `type: optional "azure"`

              default: azure

            - `subscription_id: string`

          - `Gcp object`

            Asserting party: the GCP project the organization is bound to.

            - `type: optional "gcp"`

              default: gcp

            - `project_number: string`

          - `Oidc object`

            Asserting party: a customer-registered OIDC federation issuer.

            - `type: optional "oidc"`

              default: oidc

            - `issuer: optional string or null`

              The federation issuer's URL. Null when the presented credential failed verification.

        - `ip_address: optional string or null`

        - `subject: optional string or null`

          The provider's verified identifier for the caller; its form depends on the provider.

        - `user_agent: optional string or null`

      - `AttestedDeviceActor object`

        An attested mobile device authenticated via Apple App Attest.

        - `type: optional "attested_device_actor"`

          default: attested_device_actor

        - `external_client_id: string`

        - `kid_hash: string`

        - `ip_address: optional string or null`

        - `user_agent: optional string or null`

    - `integration_id: string`

      Tagged ID of the Google Drive integration, e.g. "claude_sync_source_01HX...".

    - `id: optional string`

      Unique identifier for the activity e.g. 'activity_abcd1234'

    - `created_at: optional string`

      When this activity occurred.

      format: date-time

    - `folder_id: optional string or null`

      Identifier of the Google Drive folder the integration is connected to, when known.

    - `organization_id: optional string or null`

      Organization ID this activity is associated with

    - `organization_uuid: optional string or null`

      Organization UUID where the activity occurred. Null when the activity is not tied to an organization (for example, login and logout events or calls to the Compliance API).

  - `GroupCreated object`

    A group was created (RBAC admin or SCIM provisioning).

    - `type: optional "group_created"`

      default: group_created

    - `actor: APIActor or UserActor or UnauthenticatedUserActor or 9 more`

      - `APIActor object`

        - `type: optional "api_actor"`

          default: api_actor

        - `api_key_id: string`

        - `ip_address: string`

        - `user_agent: string`

      - `UserActor object`

        - `type: optional "user_actor"`

          default: user_actor

        - `email_address: string`

          format: email

        - `ip_address: string`

        - `user_agent: string`

        - `user_id: string`

      - `UnauthenticatedUserActor object`

        - `type: optional "unauthenticated_user_actor"`

          default: unauthenticated_user_actor

        - `ip_address: string`

        - `user_agent: string`

        - `unauthenticated_email_address: optional string or null`

          format: email

      - `AnthropicActor object`

        - `type: optional "anthropic_actor"`

          default: anthropic_actor

        - `email_address: optional string or null`

          format: email

      - `SystemActor object`

        Automated background processing performed by Anthropic systems, acting
        without a user or customer credential.

        - `type: optional "system_actor"`

          default: system_actor

        - `service: optional string or null`

          Name of the automated process that performed the action, when known.

      - `AgentActor object`

        An agent acting under its own identity rather than a user's.

        - `type: optional "agent_actor"`

          default: agent_actor

        - `agent_id: string`

          The agent's ID, such as "cagt_01HX...".

      - `AdminAPIKeyActor object`

        - `type: optional "admin_api_key_actor"`

          default: admin_api_key_actor

        - `admin_api_key_id: string`

        - `ip_address: string`

        - `user_agent: string`

      - `ServiceAccountActor object`

        - `type: optional "service_account_actor"`

          default: service_account_actor

        - `ip_address: string`

        - `service_account_id: string`

        - `user_agent: string`

      - `ScimDirectorySyncActor object`

        - `type: optional "scim_directory_sync_actor"`

          default: scim_directory_sync_actor

        - `directory_id: string`

        - `workos_event_id: string`

        - `idp_connection_type: optional string or null`

      - `FederatedIdentityActor object`

        A federated external workload authenticated via a verified OIDC token.

        Carries the verified issuer, subject, and audience claims from the
        presented JWT.

        - `type: optional "federated_identity_actor"`

          default: federated_identity_actor

        - `issuer: string`

        - `subject: string`

        - `audience: optional array of string`

        - `ip_address: optional string or null`

        - `user_agent: optional string or null`

      - `FederatedActor object`

        An external identity asserted by a trusted provider — a cloud-provider
        gateway or a customer-registered federation issuer — acting without an
        Anthropic-provisioned account or service account.

        - `type: optional "federated_actor"`

          default: federated_actor

        - `provider: Aws or Azure or Gcp or Oidc`

          - `Aws object`

            Asserting party: the AWS account the organization is bound to.

            - `type: optional "aws"`

              default: aws

            - `account_id: string`

            - `signed_principal: string`

              The AWS-signed ARN of the IAM principal that requested the token.

          - `Azure object`

            Asserting party: the Azure subscription the organization is bound to.

            - `type: optional "azure"`

              default: azure

            - `subscription_id: string`

          - `Gcp object`

            Asserting party: the GCP project the organization is bound to.

            - `type: optional "gcp"`

              default: gcp

            - `project_number: string`

          - `Oidc object`

            Asserting party: a customer-registered OIDC federation issuer.

            - `type: optional "oidc"`

              default: oidc

            - `issuer: optional string or null`

              The federation issuer's URL. Null when the presented credential failed verification.

        - `ip_address: optional string or null`

        - `subject: optional string or null`

          The provider's verified identifier for the caller; its form depends on the provider.

        - `user_agent: optional string or null`

      - `AttestedDeviceActor object`

        An attested mobile device authenticated via Apple App Attest.

        - `type: optional "attested_device_actor"`

          default: attested_device_actor

        - `external_client_id: string`

        - `kid_hash: string`

        - `ip_address: optional string or null`

        - `user_agent: optional string or null`

    - `group_id: string`

      Tagged ID of the created group

    - `group_name: string`

      Name of the created group

    - `id: optional string`

      Unique identifier for the activity e.g. 'activity_abcd1234'

    - `created_at: optional string`

      When this activity occurred.

      format: date-time

    - `organization_id: optional string or null`

      Organization ID this activity is associated with

    - `organization_uuid: optional string or null`

      Organization UUID where the activity occurred. Null when the activity is not tied to an organization (for example, login and logout events or calls to the Compliance API).

  - `GroupDeleted object`

    A group was deleted (RBAC admin or SCIM provisioning).

    - `type: optional "group_deleted"`

      default: group_deleted

    - `actor: APIActor or UserActor or UnauthenticatedUserActor or 9 more`

      - `APIActor object`

        - `type: optional "api_actor"`

          default: api_actor

        - `api_key_id: string`

        - `ip_address: string`

        - `user_agent: string`

      - `UserActor object`

        - `type: optional "user_actor"`

          default: user_actor

        - `email_address: string`

          format: email

        - `ip_address: string`

        - `user_agent: string`

        - `user_id: string`

      - `UnauthenticatedUserActor object`

        - `type: optional "unauthenticated_user_actor"`

          default: unauthenticated_user_actor

        - `ip_address: string`

        - `user_agent: string`

        - `unauthenticated_email_address: optional string or null`

          format: email

      - `AnthropicActor object`

        - `type: optional "anthropic_actor"`

          default: anthropic_actor

        - `email_address: optional string or null`

          format: email

      - `SystemActor object`

        Automated background processing performed by Anthropic systems, acting
        without a user or customer credential.

        - `type: optional "system_actor"`

          default: system_actor

        - `service: optional string or null`

          Name of the automated process that performed the action, when known.

      - `AgentActor object`

        An agent acting under its own identity rather than a user's.

        - `type: optional "agent_actor"`

          default: agent_actor

        - `agent_id: string`

          The agent's ID, such as "cagt_01HX...".

      - `AdminAPIKeyActor object`

        - `type: optional "admin_api_key_actor"`

          default: admin_api_key_actor

        - `admin_api_key_id: string`

        - `ip_address: string`

        - `user_agent: string`

      - `ServiceAccountActor object`

        - `type: optional "service_account_actor"`

          default: service_account_actor

        - `ip_address: string`

        - `service_account_id: string`

        - `user_agent: string`

      - `ScimDirectorySyncActor object`

        - `type: optional "scim_directory_sync_actor"`

          default: scim_directory_sync_actor

        - `directory_id: string`

        - `workos_event_id: string`

        - `idp_connection_type: optional string or null`

      - `FederatedIdentityActor object`

        A federated external workload authenticated via a verified OIDC token.

        Carries the verified issuer, subject, and audience claims from the
        presented JWT.

        - `type: optional "federated_identity_actor"`

          default: federated_identity_actor

        - `issuer: string`

        - `subject: string`

        - `audience: optional array of string`

        - `ip_address: optional string or null`

        - `user_agent: optional string or null`

      - `FederatedActor object`

        An external identity asserted by a trusted provider — a cloud-provider
        gateway or a customer-registered federation issuer — acting without an
        Anthropic-provisioned account or service account.

        - `type: optional "federated_actor"`

          default: federated_actor

        - `provider: Aws or Azure or Gcp or Oidc`

          - `Aws object`

            Asserting party: the AWS account the organization is bound to.

            - `type: optional "aws"`

              default: aws

            - `account_id: string`

            - `signed_principal: string`

              The AWS-signed ARN of the IAM principal that requested the token.

          - `Azure object`

            Asserting party: the Azure subscription the organization is bound to.

            - `type: optional "azure"`

              default: azure

            - `subscription_id: string`

          - `Gcp object`

            Asserting party: the GCP project the organization is bound to.

            - `type: optional "gcp"`

              default: gcp

            - `project_number: string`

          - `Oidc object`

            Asserting party: a customer-registered OIDC federation issuer.

            - `type: optional "oidc"`

              default: oidc

            - `issuer: optional string or null`

              The federation issuer's URL. Null when the presented credential failed verification.

        - `ip_address: optional string or null`

        - `subject: optional string or null`

          The provider's verified identifier for the caller; its form depends on the provider.

        - `user_agent: optional string or null`

      - `AttestedDeviceActor object`

        An attested mobile device authenticated via Apple App Attest.

        - `type: optional "attested_device_actor"`

          default: attested_device_actor

        - `external_client_id: string`

        - `kid_hash: string`

        - `ip_address: optional string or null`

        - `user_agent: optional string or null`

    - `group_id: string`

      Tagged ID of the deleted group

    - `id: optional string`

      Unique identifier for the activity e.g. 'activity_abcd1234'

    - `created_at: optional string`

      When this activity occurred.

      format: date-time

    - `organization_id: optional string or null`

      Organization ID this activity is associated with

    - `organization_uuid: optional string or null`

      Organization UUID where the activity occurred. Null when the activity is not tied to an organization (for example, login and logout events or calls to the Compliance API).

  - `GroupListViewed object`

    Admin viewed the list of RBAC groups.

    - `type: optional "group_list_viewed"`

      default: group_list_viewed

    - `actor: APIActor or UserActor or UnauthenticatedUserActor or 9 more`

      - `APIActor object`

        - `type: optional "api_actor"`

          default: api_actor

        - `api_key_id: string`

        - `ip_address: string`

        - `user_agent: string`

      - `UserActor object`

        - `type: optional "user_actor"`

          default: user_actor

        - `email_address: string`

          format: email

        - `ip_address: string`

        - `user_agent: string`

        - `user_id: string`

      - `UnauthenticatedUserActor object`

        - `type: optional "unauthenticated_user_actor"`

          default: unauthenticated_user_actor

        - `ip_address: string`

        - `user_agent: string`

        - `unauthenticated_email_address: optional string or null`

          format: email

      - `AnthropicActor object`

        - `type: optional "anthropic_actor"`

          default: anthropic_actor

        - `email_address: optional string or null`

          format: email

      - `SystemActor object`

        Automated background processing performed by Anthropic systems, acting
        without a user or customer credential.

        - `type: optional "system_actor"`

          default: system_actor

        - `service: optional string or null`

          Name of the automated process that performed the action, when known.

      - `AgentActor object`

        An agent acting under its own identity rather than a user's.

        - `type: optional "agent_actor"`

          default: agent_actor

        - `agent_id: string`

          The agent's ID, such as "cagt_01HX...".

      - `AdminAPIKeyActor object`

        - `type: optional "admin_api_key_actor"`

          default: admin_api_key_actor

        - `admin_api_key_id: string`

        - `ip_address: string`

        - `user_agent: string`

      - `ServiceAccountActor object`

        - `type: optional "service_account_actor"`

          default: service_account_actor

        - `ip_address: string`

        - `service_account_id: string`

        - `user_agent: string`

      - `ScimDirectorySyncActor object`

        - `type: optional "scim_directory_sync_actor"`

          default: scim_directory_sync_actor

        - `directory_id: string`

        - `workos_event_id: string`

        - `idp_connection_type: optional string or null`

      - `FederatedIdentityActor object`

        A federated external workload authenticated via a verified OIDC token.

        Carries the verified issuer, subject, and audience claims from the
        presented JWT.

        - `type: optional "federated_identity_actor"`

          default: federated_identity_actor

        - `issuer: string`

        - `subject: string`

        - `audience: optional array of string`

        - `ip_address: optional string or null`

        - `user_agent: optional string or null`

      - `FederatedActor object`

        An external identity asserted by a trusted provider — a cloud-provider
        gateway or a customer-registered federation issuer — acting without an
        Anthropic-provisioned account or service account.

        - `type: optional "federated_actor"`

          default: federated_actor

        - `provider: Aws or Azure or Gcp or Oidc`

          - `Aws object`

            Asserting party: the AWS account the organization is bound to.

            - `type: optional "aws"`

              default: aws

            - `account_id: string`

            - `signed_principal: string`

              The AWS-signed ARN of the IAM principal that requested the token.

          - `Azure object`

            Asserting party: the Azure subscription the organization is bound to.

            - `type: optional "azure"`

              default: azure

            - `subscription_id: string`

          - `Gcp object`

            Asserting party: the GCP project the organization is bound to.

            - `type: optional "gcp"`

              default: gcp

            - `project_number: string`

          - `Oidc object`

            Asserting party: a customer-registered OIDC federation issuer.

            - `type: optional "oidc"`

              default: oidc

            - `issuer: optional string or null`

              The federation issuer's URL. Null when the presented credential failed verification.

        - `ip_address: optional string or null`

        - `subject: optional string or null`

          The provider's verified identifier for the caller; its form depends on the provider.

        - `user_agent: optional string or null`

      - `AttestedDeviceActor object`

        An attested mobile device authenticated via Apple App Attest.

        - `type: optional "attested_device_actor"`

          default: attested_device_actor

        - `external_client_id: string`

        - `kid_hash: string`

        - `ip_address: optional string or null`

        - `user_agent: optional string or null`

    - `id: optional string`

      Unique identifier for the activity e.g. 'activity_abcd1234'

    - `created_at: optional string`

      When this activity occurred.

      format: date-time

    - `organization_id: optional string or null`

      Organization ID this activity is associated with

    - `organization_uuid: optional string or null`

      Organization UUID where the activity occurred. Null when the activity is not tied to an organization (for example, login and logout events or calls to the Compliance API).

  - `GroupMemberAdded object`

    One or more members were added to a group.

    - `type: optional "group_member_added"`

      default: group_member_added

    - `actor: APIActor or UserActor or UnauthenticatedUserActor or 9 more`

      - `APIActor object`

        - `type: optional "api_actor"`

          default: api_actor

        - `api_key_id: string`

        - `ip_address: string`

        - `user_agent: string`

      - `UserActor object`

        - `type: optional "user_actor"`

          default: user_actor

        - `email_address: string`

          format: email

        - `ip_address: string`

        - `user_agent: string`

        - `user_id: string`

      - `UnauthenticatedUserActor object`

        - `type: optional "unauthenticated_user_actor"`

          default: unauthenticated_user_actor

        - `ip_address: string`

        - `user_agent: string`

        - `unauthenticated_email_address: optional string or null`

          format: email

      - `AnthropicActor object`

        - `type: optional "anthropic_actor"`

          default: anthropic_actor

        - `email_address: optional string or null`

          format: email

      - `SystemActor object`

        Automated background processing performed by Anthropic systems, acting
        without a user or customer credential.

        - `type: optional "system_actor"`

          default: system_actor

        - `service: optional string or null`

          Name of the automated process that performed the action, when known.

      - `AgentActor object`

        An agent acting under its own identity rather than a user's.

        - `type: optional "agent_actor"`

          default: agent_actor

        - `agent_id: string`

          The agent's ID, such as "cagt_01HX...".

      - `AdminAPIKeyActor object`

        - `type: optional "admin_api_key_actor"`

          default: admin_api_key_actor

        - `admin_api_key_id: string`

        - `ip_address: string`

        - `user_agent: string`

      - `ServiceAccountActor object`

        - `type: optional "service_account_actor"`

          default: service_account_actor

        - `ip_address: string`

        - `service_account_id: string`

        - `user_agent: string`

      - `ScimDirectorySyncActor object`

        - `type: optional "scim_directory_sync_actor"`

          default: scim_directory_sync_actor

        - `directory_id: string`

        - `workos_event_id: string`

        - `idp_connection_type: optional string or null`

      - `FederatedIdentityActor object`

        A federated external workload authenticated via a verified OIDC token.

        Carries the verified issuer, subject, and audience claims from the
        presented JWT.

        - `type: optional "federated_identity_actor"`

          default: federated_identity_actor

        - `issuer: string`

        - `subject: string`

        - `audience: optional array of string`

        - `ip_address: optional string or null`

        - `user_agent: optional string or null`

      - `FederatedActor object`

        An external identity asserted by a trusted provider — a cloud-provider
        gateway or a customer-registered federation issuer — acting without an
        Anthropic-provisioned account or service account.

        - `type: optional "federated_actor"`

          default: federated_actor

        - `provider: Aws or Azure or Gcp or Oidc`

          - `Aws object`

            Asserting party: the AWS account the organization is bound to.

            - `type: optional "aws"`

              default: aws

            - `account_id: string`

            - `signed_principal: string`

              The AWS-signed ARN of the IAM principal that requested the token.

          - `Azure object`

            Asserting party: the Azure subscription the organization is bound to.

            - `type: optional "azure"`

              default: azure

            - `subscription_id: string`

          - `Gcp object`

            Asserting party: the GCP project the organization is bound to.

            - `type: optional "gcp"`

              default: gcp

            - `project_number: string`

          - `Oidc object`

            Asserting party: a customer-registered OIDC federation issuer.

            - `type: optional "oidc"`

              default: oidc

            - `issuer: optional string or null`

              The federation issuer's URL. Null when the presented credential failed verification.

        - `ip_address: optional string or null`

        - `subject: optional string or null`

          The provider's verified identifier for the caller; its form depends on the provider.

        - `user_agent: optional string or null`

      - `AttestedDeviceActor object`

        An attested mobile device authenticated via Apple App Attest.

        - `type: optional "attested_device_actor"`

          default: attested_device_actor

        - `external_client_id: string`

        - `kid_hash: string`

        - `ip_address: optional string or null`

        - `user_agent: optional string or null`

    - `group_id: string`

      Tagged ID of the group

    - `id: optional string`

      Unique identifier for the activity e.g. 'activity_abcd1234'

    - `created_at: optional string`

      When this activity occurred.

      format: date-time

    - `member_ids: optional array of string`

      Tagged IDs of the members added: user IDs, or service account IDs (svac_...) when a service account was added

    - `organization_id: optional string or null`

      Organization ID this activity is associated with

    - `organization_uuid: optional string or null`

      Organization UUID where the activity occurred. Null when the activity is not tied to an organization (for example, login and logout events or calls to the Compliance API).

  - `GroupMemberAdditionFailed object`

    A request to add members to a group failed. Some of the requested members may have been added before the failure.

    - `type: optional "group_member_addition_failed"`

      default: group_member_addition_failed

    - `actor: APIActor or UserActor or UnauthenticatedUserActor or 9 more`

      - `APIActor object`

        - `type: optional "api_actor"`

          default: api_actor

        - `api_key_id: string`

        - `ip_address: string`

        - `user_agent: string`

      - `UserActor object`

        - `type: optional "user_actor"`

          default: user_actor

        - `email_address: string`

          format: email

        - `ip_address: string`

        - `user_agent: string`

        - `user_id: string`

      - `UnauthenticatedUserActor object`

        - `type: optional "unauthenticated_user_actor"`

          default: unauthenticated_user_actor

        - `ip_address: string`

        - `user_agent: string`

        - `unauthenticated_email_address: optional string or null`

          format: email

      - `AnthropicActor object`

        - `type: optional "anthropic_actor"`

          default: anthropic_actor

        - `email_address: optional string or null`

          format: email

      - `SystemActor object`

        Automated background processing performed by Anthropic systems, acting
        without a user or customer credential.

        - `type: optional "system_actor"`

          default: system_actor

        - `service: optional string or null`

          Name of the automated process that performed the action, when known.

      - `AgentActor object`

        An agent acting under its own identity rather than a user's.

        - `type: optional "agent_actor"`

          default: agent_actor

        - `agent_id: string`

          The agent's ID, such as "cagt_01HX...".

      - `AdminAPIKeyActor object`

        - `type: optional "admin_api_key_actor"`

          default: admin_api_key_actor

        - `admin_api_key_id: string`

        - `ip_address: string`

        - `user_agent: string`

      - `ServiceAccountActor object`

        - `type: optional "service_account_actor"`

          default: service_account_actor

        - `ip_address: string`

        - `service_account_id: string`

        - `user_agent: string`

      - `ScimDirectorySyncActor object`

        - `type: optional "scim_directory_sync_actor"`

          default: scim_directory_sync_actor

        - `directory_id: string`

        - `workos_event_id: string`

        - `idp_connection_type: optional string or null`

      - `FederatedIdentityActor object`

        A federated external workload authenticated via a verified OIDC token.

        Carries the verified issuer, subject, and audience claims from the
        presented JWT.

        - `type: optional "federated_identity_actor"`

          default: federated_identity_actor

        - `issuer: string`

        - `subject: string`

        - `audience: optional array of string`

        - `ip_address: optional string or null`

        - `user_agent: optional string or null`

      - `FederatedActor object`

        An external identity asserted by a trusted provider — a cloud-provider
        gateway or a customer-registered federation issuer — acting without an
        Anthropic-provisioned account or service account.

        - `type: optional "federated_actor"`

          default: federated_actor

        - `provider: Aws or Azure or Gcp or Oidc`

          - `Aws object`

            Asserting party: the AWS account the organization is bound to.

            - `type: optional "aws"`

              default: aws

            - `account_id: string`

            - `signed_principal: string`

              The AWS-signed ARN of the IAM principal that requested the token.

          - `Azure object`

            Asserting party: the Azure subscription the organization is bound to.

            - `type: optional "azure"`

              default: azure

            - `subscription_id: string`

          - `Gcp object`

            Asserting party: the GCP project the organization is bound to.

            - `type: optional "gcp"`

              default: gcp

            - `project_number: string`

          - `Oidc object`

            Asserting party: a customer-registered OIDC federation issuer.

            - `type: optional "oidc"`

              default: oidc

            - `issuer: optional string or null`

              The federation issuer's URL. Null when the presented credential failed verification.

        - `ip_address: optional string or null`

        - `subject: optional string or null`

          The provider's verified identifier for the caller; its form depends on the provider.

        - `user_agent: optional string or null`

      - `AttestedDeviceActor object`

        An attested mobile device authenticated via Apple App Attest.

        - `type: optional "attested_device_actor"`

          default: attested_device_actor

        - `external_client_id: string`

        - `kid_hash: string`

        - `ip_address: optional string or null`

        - `user_agent: optional string or null`

    - `group_id: string`

      Tagged ID of the group

    - `id: optional string`

      Unique identifier for the activity e.g. 'activity_abcd1234'

    - `created_at: optional string`

      When this activity occurred.

      format: date-time

    - `member_ids: optional array of string`

      Tagged IDs of the members the request attempted to add

    - `organization_id: optional string or null`

      Organization ID this activity is associated with

    - `organization_uuid: optional string or null`

      Organization UUID where the activity occurred. Null when the activity is not tied to an organization (for example, login and logout events or calls to the Compliance API).

  - `GroupMemberListViewed object`

    Admin viewed the members of an RBAC group.

    - `type: optional "group_member_list_viewed"`

      default: group_member_list_viewed

    - `actor: APIActor or UserActor or UnauthenticatedUserActor or 9 more`

      - `APIActor object`

        - `type: optional "api_actor"`

          default: api_actor

        - `api_key_id: string`

        - `ip_address: string`

        - `user_agent: string`

      - `UserActor object`

        - `type: optional "user_actor"`

          default: user_actor

        - `email_address: string`

          format: email

        - `ip_address: string`

        - `user_agent: string`

        - `user_id: string`

      - `UnauthenticatedUserActor object`

        - `type: optional "unauthenticated_user_actor"`

          default: unauthenticated_user_actor

        - `ip_address: string`

        - `user_agent: string`

        - `unauthenticated_email_address: optional string or null`

          format: email

      - `AnthropicActor object`

        - `type: optional "anthropic_actor"`

          default: anthropic_actor

        - `email_address: optional string or null`

          format: email

      - `SystemActor object`

        Automated background processing performed by Anthropic systems, acting
        without a user or customer credential.

        - `type: optional "system_actor"`

          default: system_actor

        - `service: optional string or null`

          Name of the automated process that performed the action, when known.

      - `AgentActor object`

        An agent acting under its own identity rather than a user's.

        - `type: optional "agent_actor"`

          default: agent_actor

        - `agent_id: string`

          The agent's ID, such as "cagt_01HX...".

      - `AdminAPIKeyActor object`

        - `type: optional "admin_api_key_actor"`

          default: admin_api_key_actor

        - `admin_api_key_id: string`

        - `ip_address: string`

        - `user_agent: string`

      - `ServiceAccountActor object`

        - `type: optional "service_account_actor"`

          default: service_account_actor

        - `ip_address: string`

        - `service_account_id: string`

        - `user_agent: string`

      - `ScimDirectorySyncActor object`

        - `type: optional "scim_directory_sync_actor"`

          default: scim_directory_sync_actor

        - `directory_id: string`

        - `workos_event_id: string`

        - `idp_connection_type: optional string or null`

      - `FederatedIdentityActor object`

        A federated external workload authenticated via a verified OIDC token.

        Carries the verified issuer, subject, and audience claims from the
        presented JWT.

        - `type: optional "federated_identity_actor"`

          default: federated_identity_actor

        - `issuer: string`

        - `subject: string`

        - `audience: optional array of string`

        - `ip_address: optional string or null`

        - `user_agent: optional string or null`

      - `FederatedActor object`

        An external identity asserted by a trusted provider — a cloud-provider
        gateway or a customer-registered federation issuer — acting without an
        Anthropic-provisioned account or service account.

        - `type: optional "federated_actor"`

          default: federated_actor

        - `provider: Aws or Azure or Gcp or Oidc`

          - `Aws object`

            Asserting party: the AWS account the organization is bound to.

            - `type: optional "aws"`

              default: aws

            - `account_id: string`

            - `signed_principal: string`

              The AWS-signed ARN of the IAM principal that requested the token.

          - `Azure object`

            Asserting party: the Azure subscription the organization is bound to.

            - `type: optional "azure"`

              default: azure

            - `subscription_id: string`

          - `Gcp object`

            Asserting party: the GCP project the organization is bound to.

            - `type: optional "gcp"`

              default: gcp

            - `project_number: string`

          - `Oidc object`

            Asserting party: a customer-registered OIDC federation issuer.

            - `type: optional "oidc"`

              default: oidc

            - `issuer: optional string or null`

              The federation issuer's URL. Null when the presented credential failed verification.

        - `ip_address: optional string or null`

        - `subject: optional string or null`

          The provider's verified identifier for the caller; its form depends on the provider.

        - `user_agent: optional string or null`

      - `AttestedDeviceActor object`

        An attested mobile device authenticated via Apple App Attest.

        - `type: optional "attested_device_actor"`

          default: attested_device_actor

        - `external_client_id: string`

        - `kid_hash: string`

        - `ip_address: optional string or null`

        - `user_agent: optional string or null`

    - `group_id: string`

      Tagged ID of the group

    - `id: optional string`

      Unique identifier for the activity e.g. 'activity_abcd1234'

    - `created_at: optional string`

      When this activity occurred.

      format: date-time

    - `organization_id: optional string or null`

      Organization ID this activity is associated with

    - `organization_uuid: optional string or null`

      Organization UUID where the activity occurred. Null when the activity is not tied to an organization (for example, login and logout events or calls to the Compliance API).

  - `GroupMemberRemovalFailed object`

    A request to remove members from a group failed. Some of the requested members may have been removed before the failure.

    - `type: optional "group_member_removal_failed"`

      default: group_member_removal_failed

    - `actor: APIActor or UserActor or UnauthenticatedUserActor or 9 more`

      - `APIActor object`

        - `type: optional "api_actor"`

          default: api_actor

        - `api_key_id: string`

        - `ip_address: string`

        - `user_agent: string`

      - `UserActor object`

        - `type: optional "user_actor"`

          default: user_actor

        - `email_address: string`

          format: email

        - `ip_address: string`

        - `user_agent: string`

        - `user_id: string`

      - `UnauthenticatedUserActor object`

        - `type: optional "unauthenticated_user_actor"`

          default: unauthenticated_user_actor

        - `ip_address: string`

        - `user_agent: string`

        - `unauthenticated_email_address: optional string or null`

          format: email

      - `AnthropicActor object`

        - `type: optional "anthropic_actor"`

          default: anthropic_actor

        - `email_address: optional string or null`

          format: email

      - `SystemActor object`

        Automated background processing performed by Anthropic systems, acting
        without a user or customer credential.

        - `type: optional "system_actor"`

          default: system_actor

        - `service: optional string or null`

          Name of the automated process that performed the action, when known.

      - `AgentActor object`

        An agent acting under its own identity rather than a user's.

        - `type: optional "agent_actor"`

          default: agent_actor

        - `agent_id: string`

          The agent's ID, such as "cagt_01HX...".

      - `AdminAPIKeyActor object`

        - `type: optional "admin_api_key_actor"`

          default: admin_api_key_actor

        - `admin_api_key_id: string`

        - `ip_address: string`

        - `user_agent: string`

      - `ServiceAccountActor object`

        - `type: optional "service_account_actor"`

          default: service_account_actor

        - `ip_address: string`

        - `service_account_id: string`

        - `user_agent: string`

      - `ScimDirectorySyncActor object`

        - `type: optional "scim_directory_sync_actor"`

          default: scim_directory_sync_actor

        - `directory_id: string`

        - `workos_event_id: string`

        - `idp_connection_type: optional string or null`

      - `FederatedIdentityActor object`

        A federated external workload authenticated via a verified OIDC token.

        Carries the verified issuer, subject, and audience claims from the
        presented JWT.

        - `type: optional "federated_identity_actor"`

          default: federated_identity_actor

        - `issuer: string`

        - `subject: string`

        - `audience: optional array of string`

        - `ip_address: optional string or null`

        - `user_agent: optional string or null`

      - `FederatedActor object`

        An external identity asserted by a trusted provider — a cloud-provider
        gateway or a customer-registered federation issuer — acting without an
        Anthropic-provisioned account or service account.

        - `type: optional "federated_actor"`

          default: federated_actor

        - `provider: Aws or Azure or Gcp or Oidc`

          - `Aws object`

            Asserting party: the AWS account the organization is bound to.

            - `type: optional "aws"`

              default: aws

            - `account_id: string`

            - `signed_principal: string`

              The AWS-signed ARN of the IAM principal that requested the token.

          - `Azure object`

            Asserting party: the Azure subscription the organization is bound to.

            - `type: optional "azure"`

              default: azure

            - `subscription_id: string`

          - `Gcp object`

            Asserting party: the GCP project the organization is bound to.

            - `type: optional "gcp"`

              default: gcp

            - `project_number: string`

          - `Oidc object`

            Asserting party: a customer-registered OIDC federation issuer.

            - `type: optional "oidc"`

              default: oidc

            - `issuer: optional string or null`

              The federation issuer's URL. Null when the presented credential failed verification.

        - `ip_address: optional string or null`

        - `subject: optional string or null`

          The provider's verified identifier for the caller; its form depends on the provider.

        - `user_agent: optional string or null`

      - `AttestedDeviceActor object`

        An attested mobile device authenticated via Apple App Attest.

        - `type: optional "attested_device_actor"`

          default: attested_device_actor

        - `external_client_id: string`

        - `kid_hash: string`

        - `ip_address: optional string or null`

        - `user_agent: optional string or null`

    - `group_id: string`

      Tagged ID of the group

    - `id: optional string`

      Unique identifier for the activity e.g. 'activity_abcd1234'

    - `created_at: optional string`

      When this activity occurred.

      format: date-time

    - `member_ids: optional array of string`

      Tagged IDs of the members the request attempted to remove. These are always recorded as user IDs, since whether a member was a service account is only established once its removal succeeds

    - `organization_id: optional string or null`

      Organization ID this activity is associated with

    - `organization_uuid: optional string or null`

      Organization UUID where the activity occurred. Null when the activity is not tied to an organization (for example, login and logout events or calls to the Compliance API).

  - `GroupMemberRemoved object`

    One or more members were removed from a group.

    - `type: optional "group_member_removed"`

      default: group_member_removed

    - `actor: APIActor or UserActor or UnauthenticatedUserActor or 9 more`

      - `APIActor object`

        - `type: optional "api_actor"`

          default: api_actor

        - `api_key_id: string`

        - `ip_address: string`

        - `user_agent: string`

      - `UserActor object`

        - `type: optional "user_actor"`

          default: user_actor

        - `email_address: string`

          format: email

        - `ip_address: string`

        - `user_agent: string`

        - `user_id: string`

      - `UnauthenticatedUserActor object`

        - `type: optional "unauthenticated_user_actor"`

          default: unauthenticated_user_actor

        - `ip_address: string`

        - `user_agent: string`

        - `unauthenticated_email_address: optional string or null`

          format: email

      - `AnthropicActor object`

        - `type: optional "anthropic_actor"`

          default: anthropic_actor

        - `email_address: optional string or null`

          format: email

      - `SystemActor object`

        Automated background processing performed by Anthropic systems, acting
        without a user or customer credential.

        - `type: optional "system_actor"`

          default: system_actor

        - `service: optional string or null`

          Name of the automated process that performed the action, when known.

      - `AgentActor object`

        An agent acting under its own identity rather than a user's.

        - `type: optional "agent_actor"`

          default: agent_actor

        - `agent_id: string`

          The agent's ID, such as "cagt_01HX...".

      - `AdminAPIKeyActor object`

        - `type: optional "admin_api_key_actor"`

          default: admin_api_key_actor

        - `admin_api_key_id: string`

        - `ip_address: string`

        - `user_agent: string`

      - `ServiceAccountActor object`

        - `type: optional "service_account_actor"`

          default: service_account_actor

        - `ip_address: string`

        - `service_account_id: string`

        - `user_agent: string`

      - `ScimDirectorySyncActor object`

        - `type: optional "scim_directory_sync_actor"`

          default: scim_directory_sync_actor

        - `directory_id: string`

        - `workos_event_id: string`

        - `idp_connection_type: optional string or null`

      - `FederatedIdentityActor object`

        A federated external workload authenticated via a verified OIDC token.

        Carries the verified issuer, subject, and audience claims from the
        presented JWT.

        - `type: optional "federated_identity_actor"`

          default: federated_identity_actor

        - `issuer: string`

        - `subject: string`

        - `audience: optional array of string`

        - `ip_address: optional string or null`

        - `user_agent: optional string or null`

      - `FederatedActor object`

        An external identity asserted by a trusted provider — a cloud-provider
        gateway or a customer-registered federation issuer — acting without an
        Anthropic-provisioned account or service account.

        - `type: optional "federated_actor"`

          default: federated_actor

        - `provider: Aws or Azure or Gcp or Oidc`

          - `Aws object`

            Asserting party: the AWS account the organization is bound to.

            - `type: optional "aws"`

              default: aws

            - `account_id: string`

            - `signed_principal: string`

              The AWS-signed ARN of the IAM principal that requested the token.

          - `Azure object`

            Asserting party: the Azure subscription the organization is bound to.

            - `type: optional "azure"`

              default: azure

            - `subscription_id: string`

          - `Gcp object`

            Asserting party: the GCP project the organization is bound to.

            - `type: optional "gcp"`

              default: gcp

            - `project_number: string`

          - `Oidc object`

            Asserting party: a customer-registered OIDC federation issuer.

            - `type: optional "oidc"`

              default: oidc

            - `issuer: optional string or null`

              The federation issuer's URL. Null when the presented credential failed verification.

        - `ip_address: optional string or null`

        - `subject: optional string or null`

          The provider's verified identifier for the caller; its form depends on the provider.

        - `user_agent: optional string or null`

      - `AttestedDeviceActor object`

        An attested mobile device authenticated via Apple App Attest.

        - `type: optional "attested_device_actor"`

          default: attested_device_actor

        - `external_client_id: string`

        - `kid_hash: string`

        - `ip_address: optional string or null`

        - `user_agent: optional string or null`

    - `group_id: string`

      Tagged ID of the group

    - `id: optional string`

      Unique identifier for the activity e.g. 'activity_abcd1234'

    - `created_at: optional string`

      When this activity occurred.

      format: date-time

    - `member_ids: optional array of string`

      Tagged IDs of the members removed: user IDs, or service account IDs (svac_...) when a service account was removed. A requested member that was not in the group is listed as a user ID

    - `organization_id: optional string or null`

      Organization ID this activity is associated with

    - `organization_uuid: optional string or null`

      Organization UUID where the activity occurred. Null when the activity is not tied to an organization (for example, login and logout events or calls to the Compliance API).

  - `GroupProjectSharesRevoked object`

    An RBAC group's project shares in one organization were revoked in bulk.

    - `type: optional "group_project_shares_revoked"`

      default: group_project_shares_revoked

    - `actor: APIActor or UserActor or UnauthenticatedUserActor or 9 more`

      - `APIActor object`

        - `type: optional "api_actor"`

          default: api_actor

        - `api_key_id: string`

        - `ip_address: string`

        - `user_agent: string`

      - `UserActor object`

        - `type: optional "user_actor"`

          default: user_actor

        - `email_address: string`

          format: email

        - `ip_address: string`

        - `user_agent: string`

        - `user_id: string`

      - `UnauthenticatedUserActor object`

        - `type: optional "unauthenticated_user_actor"`

          default: unauthenticated_user_actor

        - `ip_address: string`

        - `user_agent: string`

        - `unauthenticated_email_address: optional string or null`

          format: email

      - `AnthropicActor object`

        - `type: optional "anthropic_actor"`

          default: anthropic_actor

        - `email_address: optional string or null`

          format: email

      - `SystemActor object`

        Automated background processing performed by Anthropic systems, acting
        without a user or customer credential.

        - `type: optional "system_actor"`

          default: system_actor

        - `service: optional string or null`

          Name of the automated process that performed the action, when known.

      - `AgentActor object`

        An agent acting under its own identity rather than a user's.

        - `type: optional "agent_actor"`

          default: agent_actor

        - `agent_id: string`

          The agent's ID, such as "cagt_01HX...".

      - `AdminAPIKeyActor object`

        - `type: optional "admin_api_key_actor"`

          default: admin_api_key_actor

        - `admin_api_key_id: string`

        - `ip_address: string`

        - `user_agent: string`

      - `ServiceAccountActor object`

        - `type: optional "service_account_actor"`

          default: service_account_actor

        - `ip_address: string`

        - `service_account_id: string`

        - `user_agent: string`

      - `ScimDirectorySyncActor object`

        - `type: optional "scim_directory_sync_actor"`

          default: scim_directory_sync_actor

        - `directory_id: string`

        - `workos_event_id: string`

        - `idp_connection_type: optional string or null`

      - `FederatedIdentityActor object`

        A federated external workload authenticated via a verified OIDC token.

        Carries the verified issuer, subject, and audience claims from the
        presented JWT.

        - `type: optional "federated_identity_actor"`

          default: federated_identity_actor

        - `issuer: string`

        - `subject: string`

        - `audience: optional array of string`

        - `ip_address: optional string or null`

        - `user_agent: optional string or null`

      - `FederatedActor object`

        An external identity asserted by a trusted provider — a cloud-provider
        gateway or a customer-registered federation issuer — acting without an
        Anthropic-provisioned account or service account.

        - `type: optional "federated_actor"`

          default: federated_actor

        - `provider: Aws or Azure or Gcp or Oidc`

          - `Aws object`

            Asserting party: the AWS account the organization is bound to.

            - `type: optional "aws"`

              default: aws

            - `account_id: string`

            - `signed_principal: string`

              The AWS-signed ARN of the IAM principal that requested the token.

          - `Azure object`

            Asserting party: the Azure subscription the organization is bound to.

            - `type: optional "azure"`

              default: azure

            - `subscription_id: string`

          - `Gcp object`

            Asserting party: the GCP project the organization is bound to.

            - `type: optional "gcp"`

              default: gcp

            - `project_number: string`

          - `Oidc object`

            Asserting party: a customer-registered OIDC federation issuer.

            - `type: optional "oidc"`

              default: oidc

            - `issuer: optional string or null`

              The federation issuer's URL. Null when the presented credential failed verification.

        - `ip_address: optional string or null`

        - `subject: optional string or null`

          The provider's verified identifier for the caller; its form depends on the provider.

        - `user_agent: optional string or null`

      - `AttestedDeviceActor object`

        An attested mobile device authenticated via Apple App Attest.

        - `type: optional "attested_device_actor"`

          default: attested_device_actor

        - `external_client_id: string`

        - `kid_hash: string`

        - `ip_address: optional string or null`

        - `user_agent: optional string or null`

    - `group_id: string`

      Tagged ID of the group whose project shares were revoked.

    - `revoked_count: number`

      Number of distinct projects whose share with this group was revoked.

    - `id: optional string`

      Unique identifier for the activity e.g. 'activity_abcd1234'

    - `claude_project_ids: optional array of string`

      Tagged IDs of the projects whose share with this group was revoked.

    - `created_at: optional string`

      When this activity occurred.

      format: date-time

    - `organization_id: optional string or null`

      Organization ID this activity is associated with

    - `organization_uuid: optional string or null`

      Organization UUID where the activity occurred. Null when the activity is not tied to an organization (for example, login and logout events or calls to the Compliance API).

  - `GroupSkillSharesRevoked object`

    An RBAC group's skill shares in one organization were revoked in bulk.

    - `type: optional "group_skill_shares_revoked"`

      default: group_skill_shares_revoked

    - `actor: APIActor or UserActor or UnauthenticatedUserActor or 9 more`

      - `APIActor object`

        - `type: optional "api_actor"`

          default: api_actor

        - `api_key_id: string`

        - `ip_address: string`

        - `user_agent: string`

      - `UserActor object`

        - `type: optional "user_actor"`

          default: user_actor

        - `email_address: string`

          format: email

        - `ip_address: string`

        - `user_agent: string`

        - `user_id: string`

      - `UnauthenticatedUserActor object`

        - `type: optional "unauthenticated_user_actor"`

          default: unauthenticated_user_actor

        - `ip_address: string`

        - `user_agent: string`

        - `unauthenticated_email_address: optional string or null`

          format: email

      - `AnthropicActor object`

        - `type: optional "anthropic_actor"`

          default: anthropic_actor

        - `email_address: optional string or null`

          format: email

      - `SystemActor object`

        Automated background processing performed by Anthropic systems, acting
        without a user or customer credential.

        - `type: optional "system_actor"`

          default: system_actor

        - `service: optional string or null`

          Name of the automated process that performed the action, when known.

      - `AgentActor object`

        An agent acting under its own identity rather than a user's.

        - `type: optional "agent_actor"`

          default: agent_actor

        - `agent_id: string`

          The agent's ID, such as "cagt_01HX...".

      - `AdminAPIKeyActor object`

        - `type: optional "admin_api_key_actor"`

          default: admin_api_key_actor

        - `admin_api_key_id: string`

        - `ip_address: string`

        - `user_agent: string`

      - `ServiceAccountActor object`

        - `type: optional "service_account_actor"`

          default: service_account_actor

        - `ip_address: string`

        - `service_account_id: string`

        - `user_agent: string`

      - `ScimDirectorySyncActor object`

        - `type: optional "scim_directory_sync_actor"`

          default: scim_directory_sync_actor

        - `directory_id: string`

        - `workos_event_id: string`

        - `idp_connection_type: optional string or null`

      - `FederatedIdentityActor object`

        A federated external workload authenticated via a verified OIDC token.

        Carries the verified issuer, subject, and audience claims from the
        presented JWT.

        - `type: optional "federated_identity_actor"`

          default: federated_identity_actor

        - `issuer: string`

        - `subject: string`

        - `audience: optional array of string`

        - `ip_address: optional string or null`

        - `user_agent: optional string or null`

      - `FederatedActor object`

        An external identity asserted by a trusted provider — a cloud-provider
        gateway or a customer-registered federation issuer — acting without an
        Anthropic-provisioned account or service account.

        - `type: optional "federated_actor"`

          default: federated_actor

        - `provider: Aws or Azure or Gcp or Oidc`

          - `Aws object`

            Asserting party: the AWS account the organization is bound to.

            - `type: optional "aws"`

              default: aws

            - `account_id: string`

            - `signed_principal: string`

              The AWS-signed ARN of the IAM principal that requested the token.

          - `Azure object`

            Asserting party: the Azure subscription the organization is bound to.

            - `type: optional "azure"`

              default: azure

            - `subscription_id: string`

          - `Gcp object`

            Asserting party: the GCP project the organization is bound to.

            - `type: optional "gcp"`

              default: gcp

            - `project_number: string`

          - `Oidc object`

            Asserting party: a customer-registered OIDC federation issuer.

            - `type: optional "oidc"`

              default: oidc

            - `issuer: optional string or null`

              The federation issuer's URL. Null when the presented credential failed verification.

        - `ip_address: optional string or null`

        - `subject: optional string or null`

          The provider's verified identifier for the caller; its form depends on the provider.

        - `user_agent: optional string or null`

      - `AttestedDeviceActor object`

        An attested mobile device authenticated via Apple App Attest.

        - `type: optional "attested_device_actor"`

          default: attested_device_actor

        - `external_client_id: string`

        - `kid_hash: string`

        - `ip_address: optional string or null`

        - `user_agent: optional string or null`

    - `group_id: string`

      Tagged ID of the group whose skill shares were revoked.

    - `revoked_count: number`

      Number of distinct skills and plugins whose share with this group was revoked: the combined size of `skill_ids` and `plugin_ids`.

    - `id: optional string`

      Unique identifier for the activity e.g. 'activity_abcd1234'

    - `created_at: optional string`

      When this activity occurred.

      format: date-time

    - `organization_id: optional string or null`

      Organization ID this activity is associated with

    - `organization_uuid: optional string or null`

      Organization UUID where the activity occurred. Null when the activity is not tied to an organization (for example, login and logout events or calls to the Compliance API).

    - `plugin_ids: optional array of string`

      Tagged IDs of the plugins whose share with this group was revoked.

    - `skill_ids: optional array of string`

      Tagged IDs of the skills whose share with this group was revoked.

  - `GroupUpdated object`

    A group was updated (RBAC admin or SCIM provisioning).

    - `type: optional "group_updated"`

      default: group_updated

    - `actor: APIActor or UserActor or UnauthenticatedUserActor or 9 more`

      - `APIActor object`

        - `type: optional "api_actor"`

          default: api_actor

        - `api_key_id: string`

        - `ip_address: string`

        - `user_agent: string`

      - `UserActor object`

        - `type: optional "user_actor"`

          default: user_actor

        - `email_address: string`

          format: email

        - `ip_address: string`

        - `user_agent: string`

        - `user_id: string`

      - `UnauthenticatedUserActor object`

        - `type: optional "unauthenticated_user_actor"`

          default: unauthenticated_user_actor

        - `ip_address: string`

        - `user_agent: string`

        - `unauthenticated_email_address: optional string or null`

          format: email

      - `AnthropicActor object`

        - `type: optional "anthropic_actor"`

          default: anthropic_actor

        - `email_address: optional string or null`

          format: email

      - `SystemActor object`

        Automated background processing performed by Anthropic systems, acting
        without a user or customer credential.

        - `type: optional "system_actor"`

          default: system_actor

        - `service: optional string or null`

          Name of the automated process that performed the action, when known.

      - `AgentActor object`

        An agent acting under its own identity rather than a user's.

        - `type: optional "agent_actor"`

          default: agent_actor

        - `agent_id: string`

          The agent's ID, such as "cagt_01HX...".

      - `AdminAPIKeyActor object`

        - `type: optional "admin_api_key_actor"`

          default: admin_api_key_actor

        - `admin_api_key_id: string`

        - `ip_address: string`

        - `user_agent: string`

      - `ServiceAccountActor object`

        - `type: optional "service_account_actor"`

          default: service_account_actor

        - `ip_address: string`

        - `service_account_id: string`

        - `user_agent: string`

      - `ScimDirectorySyncActor object`

        - `type: optional "scim_directory_sync_actor"`

          default: scim_directory_sync_actor

        - `directory_id: string`

        - `workos_event_id: string`

        - `idp_connection_type: optional string or null`

      - `FederatedIdentityActor object`

        A federated external workload authenticated via a verified OIDC token.

        Carries the verified issuer, subject, and audience claims from the
        presented JWT.

        - `type: optional "federated_identity_actor"`

          default: federated_identity_actor

        - `issuer: string`

        - `subject: string`

        - `audience: optional array of string`

        - `ip_address: optional string or null`

        - `user_agent: optional string or null`

      - `FederatedActor object`

        An external identity asserted by a trusted provider — a cloud-provider
        gateway or a customer-registered federation issuer — acting without an
        Anthropic-provisioned account or service account.

        - `type: optional "federated_actor"`

          default: federated_actor

        - `provider: Aws or Azure or Gcp or Oidc`

          - `Aws object`

            Asserting party: the AWS account the organization is bound to.

            - `type: optional "aws"`

              default: aws

            - `account_id: string`

            - `signed_principal: string`

              The AWS-signed ARN of the IAM principal that requested the token.

          - `Azure object`

            Asserting party: the Azure subscription the organization is bound to.

            - `type: optional "azure"`

              default: azure

            - `subscription_id: string`

          - `Gcp object`

            Asserting party: the GCP project the organization is bound to.

            - `type: optional "gcp"`

              default: gcp

            - `project_number: string`

          - `Oidc object`

            Asserting party: a customer-registered OIDC federation issuer.

            - `type: optional "oidc"`

              default: oidc

            - `issuer: optional string or null`

              The federation issuer's URL. Null when the presented credential failed verification.

        - `ip_address: optional string or null`

        - `subject: optional string or null`

          The provider's verified identifier for the caller; its form depends on the provider.

        - `user_agent: optional string or null`

      - `AttestedDeviceActor object`

        An attested mobile device authenticated via Apple App Attest.

        - `type: optional "attested_device_actor"`

          default: attested_device_actor

        - `external_client_id: string`

        - `kid_hash: string`

        - `ip_address: optional string or null`

        - `user_agent: optional string or null`

    - `group_id: string`

      Tagged ID of the updated group

    - `id: optional string`

      Unique identifier for the activity e.g. 'activity_abcd1234'

    - `created_at: optional string`

      When this activity occurred.

      format: date-time

    - `organization_id: optional string or null`

      Organization ID this activity is associated with

    - `organization_uuid: optional string or null`

      Organization UUID where the activity occurred. Null when the activity is not tied to an organization (for example, login and logout events or calls to the Compliance API).

  - `GroupViewed object`

    A group was viewed.

    - `type: optional "group_viewed"`

      default: group_viewed

    - `actor: APIActor or UserActor or UnauthenticatedUserActor or 9 more`

      - `APIActor object`

        - `type: optional "api_actor"`

          default: api_actor

        - `api_key_id: string`

        - `ip_address: string`

        - `user_agent: string`

      - `UserActor object`

        - `type: optional "user_actor"`

          default: user_actor

        - `email_address: string`

          format: email

        - `ip_address: string`

        - `user_agent: string`

        - `user_id: string`

      - `UnauthenticatedUserActor object`

        - `type: optional "unauthenticated_user_actor"`

          default: unauthenticated_user_actor

        - `ip_address: string`

        - `user_agent: string`

        - `unauthenticated_email_address: optional string or null`

          format: email

      - `AnthropicActor object`

        - `type: optional "anthropic_actor"`

          default: anthropic_actor

        - `email_address: optional string or null`

          format: email

      - `SystemActor object`

        Automated background processing performed by Anthropic systems, acting
        without a user or customer credential.

        - `type: optional "system_actor"`

          default: system_actor

        - `service: optional string or null`

          Name of the automated process that performed the action, when known.

      - `AgentActor object`

        An agent acting under its own identity rather than a user's.

        - `type: optional "agent_actor"`

          default: agent_actor

        - `agent_id: string`

          The agent's ID, such as "cagt_01HX...".

      - `AdminAPIKeyActor object`

        - `type: optional "admin_api_key_actor"`

          default: admin_api_key_actor

        - `admin_api_key_id: string`

        - `ip_address: string`

        - `user_agent: string`

      - `ServiceAccountActor object`

        - `type: optional "service_account_actor"`

          default: service_account_actor

        - `ip_address: string`

        - `service_account_id: string`

        - `user_agent: string`

      - `ScimDirectorySyncActor object`

        - `type: optional "scim_directory_sync_actor"`

          default: scim_directory_sync_actor

        - `directory_id: string`

        - `workos_event_id: string`

        - `idp_connection_type: optional string or null`

      - `FederatedIdentityActor object`

        A federated external workload authenticated via a verified OIDC token.

        Carries the verified issuer, subject, and audience claims from the
        presented JWT.

        - `type: optional "federated_identity_actor"`

          default: federated_identity_actor

        - `issuer: string`

        - `subject: string`

        - `audience: optional array of string`

        - `ip_address: optional string or null`

        - `user_agent: optional string or null`

      - `FederatedActor object`

        An external identity asserted by a trusted provider — a cloud-provider
        gateway or a customer-registered federation issuer — acting without an
        Anthropic-provisioned account or service account.

        - `type: optional "federated_actor"`

          default: federated_actor

        - `provider: Aws or Azure or Gcp or Oidc`

          - `Aws object`

            Asserting party: the AWS account the organization is bound to.

            - `type: optional "aws"`

              default: aws

            - `account_id: string`

            - `signed_principal: string`

              The AWS-signed ARN of the IAM principal that requested the token.

          - `Azure object`

            Asserting party: the Azure subscription the organization is bound to.

            - `type: optional "azure"`

              default: azure

            - `subscription_id: string`

          - `Gcp object`

            Asserting party: the GCP project the organization is bound to.

            - `type: optional "gcp"`

              default: gcp

            - `project_number: string`

          - `Oidc object`

            Asserting party: a customer-registered OIDC federation issuer.

            - `type: optional "oidc"`

              default: oidc

            - `issuer: optional string or null`

              The federation issuer's URL. Null when the presented credential failed verification.

        - `ip_address: optional string or null`

        - `subject: optional string or null`

          The provider's verified identifier for the caller; its form depends on the provider.

        - `user_agent: optional string or null`

      - `AttestedDeviceActor object`

        An attested mobile device authenticated via Apple App Attest.

        - `type: optional "attested_device_actor"`

          default: attested_device_actor

        - `external_client_id: string`

        - `kid_hash: string`

        - `ip_address: optional string or null`

        - `user_agent: optional string or null`

    - `group_id: string`

      Tagged ID of the viewed group

    - `id: optional string`

      Unique identifier for the activity e.g. 'activity_abcd1234'

    - `created_at: optional string`

      When this activity occurred.

      format: date-time

    - `organization_id: optional string or null`

      Organization ID this activity is associated with

    - `organization_uuid: optional string or null`

      Organization UUID where the activity occurred. Null when the activity is not tied to an organization (for example, login and logout events or calls to the Compliance API).

  - `GroupVisibilityUpdated object`

    An RBAC group's visibility policy was updated.

    - `type: optional "group_visibility_updated"`

      default: group_visibility_updated

    - `actor: APIActor or UserActor or UnauthenticatedUserActor or 9 more`

      - `APIActor object`

        - `type: optional "api_actor"`

          default: api_actor

        - `api_key_id: string`

        - `ip_address: string`

        - `user_agent: string`

      - `UserActor object`

        - `type: optional "user_actor"`

          default: user_actor

        - `email_address: string`

          format: email

        - `ip_address: string`

        - `user_agent: string`

        - `user_id: string`

      - `UnauthenticatedUserActor object`

        - `type: optional "unauthenticated_user_actor"`

          default: unauthenticated_user_actor

        - `ip_address: string`

        - `user_agent: string`

        - `unauthenticated_email_address: optional string or null`

          format: email

      - `AnthropicActor object`

        - `type: optional "anthropic_actor"`

          default: anthropic_actor

        - `email_address: optional string or null`

          format: email

      - `SystemActor object`

        Automated background processing performed by Anthropic systems, acting
        without a user or customer credential.

        - `type: optional "system_actor"`

          default: system_actor

        - `service: optional string or null`

          Name of the automated process that performed the action, when known.

      - `AgentActor object`

        An agent acting under its own identity rather than a user's.

        - `type: optional "agent_actor"`

          default: agent_actor

        - `agent_id: string`

          The agent's ID, such as "cagt_01HX...".

      - `AdminAPIKeyActor object`

        - `type: optional "admin_api_key_actor"`

          default: admin_api_key_actor

        - `admin_api_key_id: string`

        - `ip_address: string`

        - `user_agent: string`

      - `ServiceAccountActor object`

        - `type: optional "service_account_actor"`

          default: service_account_actor

        - `ip_address: string`

        - `service_account_id: string`

        - `user_agent: string`

      - `ScimDirectorySyncActor object`

        - `type: optional "scim_directory_sync_actor"`

          default: scim_directory_sync_actor

        - `directory_id: string`

        - `workos_event_id: string`

        - `idp_connection_type: optional string or null`

      - `FederatedIdentityActor object`

        A federated external workload authenticated via a verified OIDC token.

        Carries the verified issuer, subject, and audience claims from the
        presented JWT.

        - `type: optional "federated_identity_actor"`

          default: federated_identity_actor

        - `issuer: string`

        - `subject: string`

        - `audience: optional array of string`

        - `ip_address: optional string or null`

        - `user_agent: optional string or null`

      - `FederatedActor object`

        An external identity asserted by a trusted provider — a cloud-provider
        gateway or a customer-registered federation issuer — acting without an
        Anthropic-provisioned account or service account.

        - `type: optional "federated_actor"`

          default: federated_actor

        - `provider: Aws or Azure or Gcp or Oidc`

          - `Aws object`

            Asserting party: the AWS account the organization is bound to.

            - `type: optional "aws"`

              default: aws

            - `account_id: string`

            - `signed_principal: string`

              The AWS-signed ARN of the IAM principal that requested the token.

          - `Azure object`

            Asserting party: the Azure subscription the organization is bound to.

            - `type: optional "azure"`

              default: azure

            - `subscription_id: string`

          - `Gcp object`

            Asserting party: the GCP project the organization is bound to.

            - `type: optional "gcp"`

              default: gcp

            - `project_number: string`

          - `Oidc object`

            Asserting party: a customer-registered OIDC federation issuer.

            - `type: optional "oidc"`

              default: oidc

            - `issuer: optional string or null`

              The federation issuer's URL. Null when the presented credential failed verification.

        - `ip_address: optional string or null`

        - `subject: optional string or null`

          The provider's verified identifier for the caller; its form depends on the provider.

        - `user_agent: optional string or null`

      - `AttestedDeviceActor object`

        An attested mobile device authenticated via Apple App Attest.

        - `type: optional "attested_device_actor"`

          default: attested_device_actor

        - `external_client_id: string`

        - `kid_hash: string`

        - `ip_address: optional string or null`

        - `user_agent: optional string or null`

    - `group_id: string`

      Tagged ID of the group whose visibility policy was updated.

    - `id: optional string`

      Unique identifier for the activity e.g. 'activity_abcd1234'

    - `created_at: optional string`

      When this activity occurred.

      format: date-time

    - `organization_id: optional string or null`

      Organization ID this activity is associated with

    - `organization_uuid: optional string or null`

      Organization UUID where the activity occurred. Null when the activity is not tied to an organization (for example, login and logout events or calls to the Compliance API).

    - `policies: optional array of object`

      The group's visibility policy after this update.

      - `audience: "everyone" or "members" or "none" or "unspecified"`

        The audience granted this visibility facet.

        - `"everyone"`

        - `"members"`

        - `"none"`

        - `"unspecified"`

      - `visibility_type: "discover" or "share_with" or "unspecified" or "view_members"`

        The visibility facet this entry grants.

        - `"discover"`

        - `"share_with"`

        - `"unspecified"`

        - `"view_members"`

    - `previous_policies: optional array of object`

      The group's visibility policy before this update.

      - `audience: "everyone" or "members" or "none" or "unspecified"`

        The audience granted this visibility facet.

        - `"everyone"`

        - `"members"`

        - `"none"`

        - `"unspecified"`

      - `visibility_type: "discover" or "share_with" or "unspecified" or "view_members"`

        The visibility facet this entry grants.

        - `"discover"`

        - `"share_with"`

        - `"unspecified"`

        - `"view_members"`

  - `InferenceHooksCircuitBreakerTripped object`

    The organization's Inference hooks circuit breaker tripped automatically: calls to the organization's Inference hooks endpoint crossed a failure threshold, and inspection was suspended to protect live traffic. While tripped, requests are handled according to the organization's failure handling setting — allowed through uninspected (fail open) or rejected (fail closed) — and no per-request Inference hooks activities are recorded. Inspection turns back on by itself once the organization's Inference hooks endpoint returns a valid allow or deny answer to Anthropic's test request again, at least 3 minutes after the trip. An administrator can also end the tripped state by re-enabling Inference hooks inspection. If an administrator saves the Inference hooks settings after the trip (even without changing anything) or generates a new signing secret, inspection no longer turns back on by itself and stays off until an administrator re-enables it.

    - `type: optional "inference_hooks_circuit_breaker_tripped"`

      default: inference_hooks_circuit_breaker_tripped

    - `actor: APIActor or UserActor or UnauthenticatedUserActor or 9 more`

      - `APIActor object`

        - `type: optional "api_actor"`

          default: api_actor

        - `api_key_id: string`

        - `ip_address: string`

        - `user_agent: string`

      - `UserActor object`

        - `type: optional "user_actor"`

          default: user_actor

        - `email_address: string`

          format: email

        - `ip_address: string`

        - `user_agent: string`

        - `user_id: string`

      - `UnauthenticatedUserActor object`

        - `type: optional "unauthenticated_user_actor"`

          default: unauthenticated_user_actor

        - `ip_address: string`

        - `user_agent: string`

        - `unauthenticated_email_address: optional string or null`

          format: email

      - `AnthropicActor object`

        - `type: optional "anthropic_actor"`

          default: anthropic_actor

        - `email_address: optional string or null`

          format: email

      - `SystemActor object`

        Automated background processing performed by Anthropic systems, acting
        without a user or customer credential.

        - `type: optional "system_actor"`

          default: system_actor

        - `service: optional string or null`

          Name of the automated process that performed the action, when known.

      - `AgentActor object`

        An agent acting under its own identity rather than a user's.

        - `type: optional "agent_actor"`

          default: agent_actor

        - `agent_id: string`

          The agent's ID, such as "cagt_01HX...".

      - `AdminAPIKeyActor object`

        - `type: optional "admin_api_key_actor"`

          default: admin_api_key_actor

        - `admin_api_key_id: string`

        - `ip_address: string`

        - `user_agent: string`

      - `ServiceAccountActor object`

        - `type: optional "service_account_actor"`

          default: service_account_actor

        - `ip_address: string`

        - `service_account_id: string`

        - `user_agent: string`

      - `ScimDirectorySyncActor object`

        - `type: optional "scim_directory_sync_actor"`

          default: scim_directory_sync_actor

        - `directory_id: string`

        - `workos_event_id: string`

        - `idp_connection_type: optional string or null`

      - `FederatedIdentityActor object`

        A federated external workload authenticated via a verified OIDC token.

        Carries the verified issuer, subject, and audience claims from the
        presented JWT.

        - `type: optional "federated_identity_actor"`

          default: federated_identity_actor

        - `issuer: string`

        - `subject: string`

        - `audience: optional array of string`

        - `ip_address: optional string or null`

        - `user_agent: optional string or null`

      - `FederatedActor object`

        An external identity asserted by a trusted provider — a cloud-provider
        gateway or a customer-registered federation issuer — acting without an
        Anthropic-provisioned account or service account.

        - `type: optional "federated_actor"`

          default: federated_actor

        - `provider: Aws or Azure or Gcp or Oidc`

          - `Aws object`

            Asserting party: the AWS account the organization is bound to.

            - `type: optional "aws"`

              default: aws

            - `account_id: string`

            - `signed_principal: string`

              The AWS-signed ARN of the IAM principal that requested the token.

          - `Azure object`

            Asserting party: the Azure subscription the organization is bound to.

            - `type: optional "azure"`

              default: azure

            - `subscription_id: string`

          - `Gcp object`

            Asserting party: the GCP project the organization is bound to.

            - `type: optional "gcp"`

              default: gcp

            - `project_number: string`

          - `Oidc object`

            Asserting party: a customer-registered OIDC federation issuer.

            - `type: optional "oidc"`

              default: oidc

            - `issuer: optional string or null`

              The federation issuer's URL. Null when the presented credential failed verification.

        - `ip_address: optional string or null`

        - `subject: optional string or null`

          The provider's verified identifier for the caller; its form depends on the provider.

        - `user_agent: optional string or null`

      - `AttestedDeviceActor object`

        An attested mobile device authenticated via Apple App Attest.

        - `type: optional "attested_device_actor"`

          default: attested_device_actor

        - `external_client_id: string`

        - `kid_hash: string`

        - `ip_address: optional string or null`

        - `user_agent: optional string or null`

    - `fail_mode: string`

      The failure handling in effect when the breaker tripped: "fail_open" (requests proceed uninspected) or "fail_closed" (requests are rejected).

    - `trigger_reason: string`

      The kind of failure that crossed the threshold. Currently always "webhook_error": repeated failures of calls to the organization's Inference hooks endpoint.

    - `id: optional string`

      Unique identifier for the activity e.g. 'activity_abcd1234'

    - `created_at: optional string`

      When this activity occurred.

      format: date-time

    - `organization_id: optional string or null`

      Organization ID this activity is associated with

    - `organization_uuid: optional string or null`

      Organization UUID where the activity occurred. Null when the activity is not tied to an organization (for example, login and logout events or calls to the Compliance API).

    - `surface: optional string or null`

      The product surface of the request whose failure tripped the breaker, e.g. "claude-ai" or "claude-code".

  - `InferenceHooksRequestDenied object`

    Inference hooks inspection denied a request. The request was blocked.

    - `type: optional "inference_hooks_request_denied"`

      default: inference_hooks_request_denied

    - `actor: APIActor or UserActor or UnauthenticatedUserActor or 9 more`

      - `APIActor object`

        - `type: optional "api_actor"`

          default: api_actor

        - `api_key_id: string`

        - `ip_address: string`

        - `user_agent: string`

      - `UserActor object`

        - `type: optional "user_actor"`

          default: user_actor

        - `email_address: string`

          format: email

        - `ip_address: string`

        - `user_agent: string`

        - `user_id: string`

      - `UnauthenticatedUserActor object`

        - `type: optional "unauthenticated_user_actor"`

          default: unauthenticated_user_actor

        - `ip_address: string`

        - `user_agent: string`

        - `unauthenticated_email_address: optional string or null`

          format: email

      - `AnthropicActor object`

        - `type: optional "anthropic_actor"`

          default: anthropic_actor

        - `email_address: optional string or null`

          format: email

      - `SystemActor object`

        Automated background processing performed by Anthropic systems, acting
        without a user or customer credential.

        - `type: optional "system_actor"`

          default: system_actor

        - `service: optional string or null`

          Name of the automated process that performed the action, when known.

      - `AgentActor object`

        An agent acting under its own identity rather than a user's.

        - `type: optional "agent_actor"`

          default: agent_actor

        - `agent_id: string`

          The agent's ID, such as "cagt_01HX...".

      - `AdminAPIKeyActor object`

        - `type: optional "admin_api_key_actor"`

          default: admin_api_key_actor

        - `admin_api_key_id: string`

        - `ip_address: string`

        - `user_agent: string`

      - `ServiceAccountActor object`

        - `type: optional "service_account_actor"`

          default: service_account_actor

        - `ip_address: string`

        - `service_account_id: string`

        - `user_agent: string`

      - `ScimDirectorySyncActor object`

        - `type: optional "scim_directory_sync_actor"`

          default: scim_directory_sync_actor

        - `directory_id: string`

        - `workos_event_id: string`

        - `idp_connection_type: optional string or null`

      - `FederatedIdentityActor object`

        A federated external workload authenticated via a verified OIDC token.

        Carries the verified issuer, subject, and audience claims from the
        presented JWT.

        - `type: optional "federated_identity_actor"`

          default: federated_identity_actor

        - `issuer: string`

        - `subject: string`

        - `audience: optional array of string`

        - `ip_address: optional string or null`

        - `user_agent: optional string or null`

      - `FederatedActor object`

        An external identity asserted by a trusted provider — a cloud-provider
        gateway or a customer-registered federation issuer — acting without an
        Anthropic-provisioned account or service account.

        - `type: optional "federated_actor"`

          default: federated_actor

        - `provider: Aws or Azure or Gcp or Oidc`

          - `Aws object`

            Asserting party: the AWS account the organization is bound to.

            - `type: optional "aws"`

              default: aws

            - `account_id: string`

            - `signed_principal: string`

              The AWS-signed ARN of the IAM principal that requested the token.

          - `Azure object`

            Asserting party: the Azure subscription the organization is bound to.

            - `type: optional "azure"`

              default: azure

            - `subscription_id: string`

          - `Gcp object`

            Asserting party: the GCP project the organization is bound to.

            - `type: optional "gcp"`

              default: gcp

            - `project_number: string`

          - `Oidc object`

            Asserting party: a customer-registered OIDC federation issuer.

            - `type: optional "oidc"`

              default: oidc

            - `issuer: optional string or null`

              The federation issuer's URL. Null when the presented credential failed verification.

        - `ip_address: optional string or null`

        - `subject: optional string or null`

          The provider's verified identifier for the caller; its form depends on the provider.

        - `user_agent: optional string or null`

      - `AttestedDeviceActor object`

        An attested mobile device authenticated via Apple App Attest.

        - `type: optional "attested_device_actor"`

          default: attested_device_actor

        - `external_client_id: string`

        - `kid_hash: string`

        - `ip_address: optional string or null`

        - `user_agent: optional string or null`

    - `id: optional string`

      Unique identifier for the activity e.g. 'activity_abcd1234'

    - `conversation_id: optional string or null`

      The conversation the denied request belonged to, when available. The identifier format depends on `surface`.

    - `created_at: optional string`

      When this activity occurred.

      format: date-time

    - `event: optional string or null`

      Which hook event the Inference hooks endpoint denied, the same value it received as `type`: "prompt" (the request's prompt, inspected before the model ran), "tool_call" (the tool calls in a model response, inspected before any of them ran) or "file" (an uploaded file, inspected before it was stored). Absent means "prompt".

    - `organization_id: optional string or null`

      Organization ID this activity is associated with

    - `organization_uuid: optional string or null`

      Organization UUID where the activity occurred. Null when the activity is not tied to an organization (for example, login and logout events or calls to the Compliance API).

    - `reference_id: optional string or null`

      The Inference hooks endpoint's own identifier for this scan, when it returned one — lets this denial be matched to the corresponding record in the inspection provider's console.

    - `request_id: optional string or null`

      Anthropic's identifier for the denied request — the same value sent to the Inference hooks endpoint as `request_id`.

    - `surface: optional string or null`

      The product surface the request came from, e.g. "claude-ai" or "claude-code".

  - `InferenceHooksRequestFailedOpen object`

    A request proceeded without Inference hooks inspection because a verdict could not be obtained and the organization's Inference hooks configuration is set to fail open.

    - `type: optional "inference_hooks_request_failed_open"`

      default: inference_hooks_request_failed_open

    - `actor: APIActor or UserActor or UnauthenticatedUserActor or 9 more`

      - `APIActor object`

        - `type: optional "api_actor"`

          default: api_actor

        - `api_key_id: string`

        - `ip_address: string`

        - `user_agent: string`

      - `UserActor object`

        - `type: optional "user_actor"`

          default: user_actor

        - `email_address: string`

          format: email

        - `ip_address: string`

        - `user_agent: string`

        - `user_id: string`

      - `UnauthenticatedUserActor object`

        - `type: optional "unauthenticated_user_actor"`

          default: unauthenticated_user_actor

        - `ip_address: string`

        - `user_agent: string`

        - `unauthenticated_email_address: optional string or null`

          format: email

      - `AnthropicActor object`

        - `type: optional "anthropic_actor"`

          default: anthropic_actor

        - `email_address: optional string or null`

          format: email

      - `SystemActor object`

        Automated background processing performed by Anthropic systems, acting
        without a user or customer credential.

        - `type: optional "system_actor"`

          default: system_actor

        - `service: optional string or null`

          Name of the automated process that performed the action, when known.

      - `AgentActor object`

        An agent acting under its own identity rather than a user's.

        - `type: optional "agent_actor"`

          default: agent_actor

        - `agent_id: string`

          The agent's ID, such as "cagt_01HX...".

      - `AdminAPIKeyActor object`

        - `type: optional "admin_api_key_actor"`

          default: admin_api_key_actor

        - `admin_api_key_id: string`

        - `ip_address: string`

        - `user_agent: string`

      - `ServiceAccountActor object`

        - `type: optional "service_account_actor"`

          default: service_account_actor

        - `ip_address: string`

        - `service_account_id: string`

        - `user_agent: string`

      - `ScimDirectorySyncActor object`

        - `type: optional "scim_directory_sync_actor"`

          default: scim_directory_sync_actor

        - `directory_id: string`

        - `workos_event_id: string`

        - `idp_connection_type: optional string or null`

      - `FederatedIdentityActor object`

        A federated external workload authenticated via a verified OIDC token.

        Carries the verified issuer, subject, and audience claims from the
        presented JWT.

        - `type: optional "federated_identity_actor"`

          default: federated_identity_actor

        - `issuer: string`

        - `subject: string`

        - `audience: optional array of string`

        - `ip_address: optional string or null`

        - `user_agent: optional string or null`

      - `FederatedActor object`

        An external identity asserted by a trusted provider — a cloud-provider
        gateway or a customer-registered federation issuer — acting without an
        Anthropic-provisioned account or service account.

        - `type: optional "federated_actor"`

          default: federated_actor

        - `provider: Aws or Azure or Gcp or Oidc`

          - `Aws object`

            Asserting party: the AWS account the organization is bound to.

            - `type: optional "aws"`

              default: aws

            - `account_id: string`

            - `signed_principal: string`

              The AWS-signed ARN of the IAM principal that requested the token.

          - `Azure object`

            Asserting party: the Azure subscription the organization is bound to.

            - `type: optional "azure"`

              default: azure

            - `subscription_id: string`

          - `Gcp object`

            Asserting party: the GCP project the organization is bound to.

            - `type: optional "gcp"`

              default: gcp

            - `project_number: string`

          - `Oidc object`

            Asserting party: a customer-registered OIDC federation issuer.

            - `type: optional "oidc"`

              default: oidc

            - `issuer: optional string or null`

              The federation issuer's URL. Null when the presented credential failed verification.

        - `ip_address: optional string or null`

        - `subject: optional string or null`

          The provider's verified identifier for the caller; its form depends on the provider.

        - `user_agent: optional string or null`

      - `AttestedDeviceActor object`

        An attested mobile device authenticated via Apple App Attest.

        - `type: optional "attested_device_actor"`

          default: attested_device_actor

        - `external_client_id: string`

        - `kid_hash: string`

        - `ip_address: optional string or null`

        - `user_agent: optional string or null`

    - `reason: "endpoint_error" or "endpoint_timeout" or "internal_error" or "unspecified"`

      Why Inference hooks inspection did not return a verdict.

      - `"endpoint_error"`

      - `"endpoint_timeout"`

      - `"internal_error"`

      - `"unspecified"`

    - `id: optional string`

      Unique identifier for the activity e.g. 'activity_abcd1234'

    - `conversation_id: optional string or null`

      The conversation the request belonged to, when available. The identifier format depends on `surface`.

    - `created_at: optional string`

      When this activity occurred.

      format: date-time

    - `event: optional string or null`

      Set to "file" for an uploaded file that went ahead without a verdict, the value a call to the Inference hooks endpoint carries as `type` for a file. Absent means the request's prompt or its tool calls.

    - `organization_id: optional string or null`

      Organization ID this activity is associated with

    - `organization_uuid: optional string or null`

      Organization UUID where the activity occurred. Null when the activity is not tied to an organization (for example, login and logout events or calls to the Compliance API).

    - `request_id: optional string or null`

      Anthropic's identifier for the request that proceeded uninspected. When a call to the Inference hooks endpoint was made for this request, it carried this value as `request_id`.

    - `surface: optional string or null`

      The product surface the request came from, e.g. "claude-ai" or "claude-code".

  - `IntegrationUserConnected object`

    User connected to an integration.

    - `type: optional "integration_user_connected"`

      default: integration_user_connected

    - `actor: APIActor or UserActor or UnauthenticatedUserActor or 9 more`

      - `APIActor object`

        - `type: optional "api_actor"`

          default: api_actor

        - `api_key_id: string`

        - `ip_address: string`

        - `user_agent: string`

      - `UserActor object`

        - `type: optional "user_actor"`

          default: user_actor

        - `email_address: string`

          format: email

        - `ip_address: string`

        - `user_agent: string`

        - `user_id: string`

      - `UnauthenticatedUserActor object`

        - `type: optional "unauthenticated_user_actor"`

          default: unauthenticated_user_actor

        - `ip_address: string`

        - `user_agent: string`

        - `unauthenticated_email_address: optional string or null`

          format: email

      - `AnthropicActor object`

        - `type: optional "anthropic_actor"`

          default: anthropic_actor

        - `email_address: optional string or null`

          format: email

      - `SystemActor object`

        Automated background processing performed by Anthropic systems, acting
        without a user or customer credential.

        - `type: optional "system_actor"`

          default: system_actor

        - `service: optional string or null`

          Name of the automated process that performed the action, when known.

      - `AgentActor object`

        An agent acting under its own identity rather than a user's.

        - `type: optional "agent_actor"`

          default: agent_actor

        - `agent_id: string`

          The agent's ID, such as "cagt_01HX...".

      - `AdminAPIKeyActor object`

        - `type: optional "admin_api_key_actor"`

          default: admin_api_key_actor

        - `admin_api_key_id: string`

        - `ip_address: string`

        - `user_agent: string`

      - `ServiceAccountActor object`

        - `type: optional "service_account_actor"`

          default: service_account_actor

        - `ip_address: string`

        - `service_account_id: string`

        - `user_agent: string`

      - `ScimDirectorySyncActor object`

        - `type: optional "scim_directory_sync_actor"`

          default: scim_directory_sync_actor

        - `directory_id: string`

        - `workos_event_id: string`

        - `idp_connection_type: optional string or null`

      - `FederatedIdentityActor object`

        A federated external workload authenticated via a verified OIDC token.

        Carries the verified issuer, subject, and audience claims from the
        presented JWT.

        - `type: optional "federated_identity_actor"`

          default: federated_identity_actor

        - `issuer: string`

        - `subject: string`

        - `audience: optional array of string`

        - `ip_address: optional string or null`

        - `user_agent: optional string or null`

      - `FederatedActor object`

        An external identity asserted by a trusted provider — a cloud-provider
        gateway or a customer-registered federation issuer — acting without an
        Anthropic-provisioned account or service account.

        - `type: optional "federated_actor"`

          default: federated_actor

        - `provider: Aws or Azure or Gcp or Oidc`

          - `Aws object`

            Asserting party: the AWS account the organization is bound to.

            - `type: optional "aws"`

              default: aws

            - `account_id: string`

            - `signed_principal: string`

              The AWS-signed ARN of the IAM principal that requested the token.

          - `Azure object`

            Asserting party: the Azure subscription the organization is bound to.

            - `type: optional "azure"`

              default: azure

            - `subscription_id: string`

          - `Gcp object`

            Asserting party: the GCP project the organization is bound to.

            - `type: optional "gcp"`

              default: gcp

            - `project_number: string`

          - `Oidc object`

            Asserting party: a customer-registered OIDC federation issuer.

            - `type: optional "oidc"`

              default: oidc

            - `issuer: optional string or null`

              The federation issuer's URL. Null when the presented credential failed verification.

        - `ip_address: optional string or null`

        - `subject: optional string or null`

          The provider's verified identifier for the caller; its form depends on the provider.

        - `user_agent: optional string or null`

      - `AttestedDeviceActor object`

        An attested mobile device authenticated via Apple App Attest.

        - `type: optional "attested_device_actor"`

          default: attested_device_actor

        - `external_client_id: string`

        - `kid_hash: string`

        - `ip_address: optional string or null`

        - `user_agent: optional string or null`

    - `id: optional string`

      Unique identifier for the activity e.g. 'activity_abcd1234'

    - `created_at: optional string`

      When this activity occurred.

      format: date-time

    - `integration_type: optional string or null`

      The kind of integration the user connected, e.g. "github", "gdrive", "slack", or "mcp" for a remote MCP server.

    - `mcp_server_id: optional string or null`

      ID of the connected remote MCP server, when the integration is a remote MCP server.

    - `mcp_server_name: optional string or null`

      Display name of the connected remote MCP server, when the integration is a remote MCP server.

    - `organization_id: optional string or null`

      Organization ID this activity is associated with

    - `organization_uuid: optional string or null`

      Organization UUID where the activity occurred. Null when the activity is not tied to an organization (for example, login and logout events or calls to the Compliance API).

    - `token_vault_connect_mode: optional string or null`

      How a token vault credential sign-in was completed: "authorization_server" for a sign-in at an administrator-provided authorization server, or "mcp_server" for a sign-in at a tool server the organization has not registered as a connector.

  - `IntegrationUserDisconnected object`

    User disconnected from an integration.

    - `type: optional "integration_user_disconnected"`

      default: integration_user_disconnected

    - `actor: APIActor or UserActor or UnauthenticatedUserActor or 9 more`

      - `APIActor object`

        - `type: optional "api_actor"`

          default: api_actor

        - `api_key_id: string`

        - `ip_address: string`

        - `user_agent: string`

      - `UserActor object`

        - `type: optional "user_actor"`

          default: user_actor

        - `email_address: string`

          format: email

        - `ip_address: string`

        - `user_agent: string`

        - `user_id: string`

      - `UnauthenticatedUserActor object`

        - `type: optional "unauthenticated_user_actor"`

          default: unauthenticated_user_actor

        - `ip_address: string`

        - `user_agent: string`

        - `unauthenticated_email_address: optional string or null`

          format: email

      - `AnthropicActor object`

        - `type: optional "anthropic_actor"`

          default: anthropic_actor

        - `email_address: optional string or null`

          format: email

      - `SystemActor object`

        Automated background processing performed by Anthropic systems, acting
        without a user or customer credential.

        - `type: optional "system_actor"`

          default: system_actor

        - `service: optional string or null`

          Name of the automated process that performed the action, when known.

      - `AgentActor object`

        An agent acting under its own identity rather than a user's.

        - `type: optional "agent_actor"`

          default: agent_actor

        - `agent_id: string`

          The agent's ID, such as "cagt_01HX...".

      - `AdminAPIKeyActor object`

        - `type: optional "admin_api_key_actor"`

          default: admin_api_key_actor

        - `admin_api_key_id: string`

        - `ip_address: string`

        - `user_agent: string`

      - `ServiceAccountActor object`

        - `type: optional "service_account_actor"`

          default: service_account_actor

        - `ip_address: string`

        - `service_account_id: string`

        - `user_agent: string`

      - `ScimDirectorySyncActor object`

        - `type: optional "scim_directory_sync_actor"`

          default: scim_directory_sync_actor

        - `directory_id: string`

        - `workos_event_id: string`

        - `idp_connection_type: optional string or null`

      - `FederatedIdentityActor object`

        A federated external workload authenticated via a verified OIDC token.

        Carries the verified issuer, subject, and audience claims from the
        presented JWT.

        - `type: optional "federated_identity_actor"`

          default: federated_identity_actor

        - `issuer: string`

        - `subject: string`

        - `audience: optional array of string`

        - `ip_address: optional string or null`

        - `user_agent: optional string or null`

      - `FederatedActor object`

        An external identity asserted by a trusted provider — a cloud-provider
        gateway or a customer-registered federation issuer — acting without an
        Anthropic-provisioned account or service account.

        - `type: optional "federated_actor"`

          default: federated_actor

        - `provider: Aws or Azure or Gcp or Oidc`

          - `Aws object`

            Asserting party: the AWS account the organization is bound to.

            - `type: optional "aws"`

              default: aws

            - `account_id: string`

            - `signed_principal: string`

              The AWS-signed ARN of the IAM principal that requested the token.

          - `Azure object`

            Asserting party: the Azure subscription the organization is bound to.

            - `type: optional "azure"`

              default: azure

            - `subscription_id: string`

          - `Gcp object`

            Asserting party: the GCP project the organization is bound to.

            - `type: optional "gcp"`

              default: gcp

            - `project_number: string`

          - `Oidc object`

            Asserting party: a customer-registered OIDC federation issuer.

            - `type: optional "oidc"`

              default: oidc

            - `issuer: optional string or null`

              The federation issuer's URL. Null when the presented credential failed verification.

        - `ip_address: optional string or null`

        - `subject: optional string or null`

          The provider's verified identifier for the caller; its form depends on the provider.

        - `user_agent: optional string or null`

      - `AttestedDeviceActor object`

        An attested mobile device authenticated via Apple App Attest.

        - `type: optional "attested_device_actor"`

          default: attested_device_actor

        - `external_client_id: string`

        - `kid_hash: string`

        - `ip_address: optional string or null`

        - `user_agent: optional string or null`

    - `id: optional string`

      Unique identifier for the activity e.g. 'activity_abcd1234'

    - `created_at: optional string`

      When this activity occurred.

      format: date-time

    - `integration_type: optional string or null`

      The kind of integration the user disconnected, e.g. "github", "gdrive", "slack", or "mcp" for a remote MCP server.

    - `mcp_server_id: optional string or null`

      ID of the disconnected remote MCP server, when the integration is a remote MCP server.

    - `mcp_server_name: optional string or null`

      Display name of the disconnected remote MCP server, when the integration is a remote MCP server.

    - `organization_id: optional string or null`

      Organization ID this activity is associated with

    - `organization_uuid: optional string or null`

      Organization UUID where the activity occurred. Null when the activity is not tied to an organization (for example, login and logout events or calls to the Compliance API).

  - `InvoiceCollectionMethodUpdated object`

    Invoice collection method was changed.

    - `type: optional "invoice_collection_method_updated"`

      default: invoice_collection_method_updated

    - `actor: APIActor or UserActor or UnauthenticatedUserActor or 9 more`

      - `APIActor object`

        - `type: optional "api_actor"`

          default: api_actor

        - `api_key_id: string`

        - `ip_address: string`

        - `user_agent: string`

      - `UserActor object`

        - `type: optional "user_actor"`

          default: user_actor

        - `email_address: string`

          format: email

        - `ip_address: string`

        - `user_agent: string`

        - `user_id: string`

      - `UnauthenticatedUserActor object`

        - `type: optional "unauthenticated_user_actor"`

          default: unauthenticated_user_actor

        - `ip_address: string`

        - `user_agent: string`

        - `unauthenticated_email_address: optional string or null`

          format: email

      - `AnthropicActor object`

        - `type: optional "anthropic_actor"`

          default: anthropic_actor

        - `email_address: optional string or null`

          format: email

      - `SystemActor object`

        Automated background processing performed by Anthropic systems, acting
        without a user or customer credential.

        - `type: optional "system_actor"`

          default: system_actor

        - `service: optional string or null`

          Name of the automated process that performed the action, when known.

      - `AgentActor object`

        An agent acting under its own identity rather than a user's.

        - `type: optional "agent_actor"`

          default: agent_actor

        - `agent_id: string`

          The agent's ID, such as "cagt_01HX...".

      - `AdminAPIKeyActor object`

        - `type: optional "admin_api_key_actor"`

          default: admin_api_key_actor

        - `admin_api_key_id: string`

        - `ip_address: string`

        - `user_agent: string`

      - `ServiceAccountActor object`

        - `type: optional "service_account_actor"`

          default: service_account_actor

        - `ip_address: string`

        - `service_account_id: string`

        - `user_agent: string`

      - `ScimDirectorySyncActor object`

        - `type: optional "scim_directory_sync_actor"`

          default: scim_directory_sync_actor

        - `directory_id: string`

        - `workos_event_id: string`

        - `idp_connection_type: optional string or null`

      - `FederatedIdentityActor object`

        A federated external workload authenticated via a verified OIDC token.

        Carries the verified issuer, subject, and audience claims from the
        presented JWT.

        - `type: optional "federated_identity_actor"`

          default: federated_identity_actor

        - `issuer: string`

        - `subject: string`

        - `audience: optional array of string`

        - `ip_address: optional string or null`

        - `user_agent: optional string or null`

      - `FederatedActor object`

        An external identity asserted by a trusted provider — a cloud-provider
        gateway or a customer-registered federation issuer — acting without an
        Anthropic-provisioned account or service account.

        - `type: optional "federated_actor"`

          default: federated_actor

        - `provider: Aws or Azure or Gcp or Oidc`

          - `Aws object`

            Asserting party: the AWS account the organization is bound to.

            - `type: optional "aws"`

              default: aws

            - `account_id: string`

            - `signed_principal: string`

              The AWS-signed ARN of the IAM principal that requested the token.

          - `Azure object`

            Asserting party: the Azure subscription the organization is bound to.

            - `type: optional "azure"`

              default: azure

            - `subscription_id: string`

          - `Gcp object`

            Asserting party: the GCP project the organization is bound to.

            - `type: optional "gcp"`

              default: gcp

            - `project_number: string`

          - `Oidc object`

            Asserting party: a customer-registered OIDC federation issuer.

            - `type: optional "oidc"`

              default: oidc

            - `issuer: optional string or null`

              The federation issuer's URL. Null when the presented credential failed verification.

        - `ip_address: optional string or null`

        - `subject: optional string or null`

          The provider's verified identifier for the caller; its form depends on the provider.

        - `user_agent: optional string or null`

      - `AttestedDeviceActor object`

        An attested mobile device authenticated via Apple App Attest.

        - `type: optional "attested_device_actor"`

          default: attested_device_actor

        - `external_client_id: string`

        - `kid_hash: string`

        - `ip_address: optional string or null`

        - `user_agent: optional string or null`

    - `id: optional string`

      Unique identifier for the activity e.g. 'activity_abcd1234'

    - `created_at: optional string`

      When this activity occurred.

      format: date-time

    - `new_collection_method: optional string or null`

      New collection method (e.g. charge_automatically, send_invoice).

    - `organization_id: optional string or null`

      Organization ID this activity is associated with

    - `organization_uuid: optional string or null`

      Organization UUID where the activity occurred. Null when the activity is not tied to an organization (for example, login and logout events or calls to the Compliance API).

  - `UserLoggedOut object`

    A user signed out of one or all sessions.

    - `type: optional "user_logged_out"`

      default: user_logged_out

    - `actor: APIActor or UserActor or UnauthenticatedUserActor or 9 more`

      - `APIActor object`

        - `type: optional "api_actor"`

          default: api_actor

        - `api_key_id: string`

        - `ip_address: string`

        - `user_agent: string`

      - `UserActor object`

        - `type: optional "user_actor"`

          default: user_actor

        - `email_address: string`

          format: email

        - `ip_address: string`

        - `user_agent: string`

        - `user_id: string`

      - `UnauthenticatedUserActor object`

        - `type: optional "unauthenticated_user_actor"`

          default: unauthenticated_user_actor

        - `ip_address: string`

        - `user_agent: string`

        - `unauthenticated_email_address: optional string or null`

          format: email

      - `AnthropicActor object`

        - `type: optional "anthropic_actor"`

          default: anthropic_actor

        - `email_address: optional string or null`

          format: email

      - `SystemActor object`

        Automated background processing performed by Anthropic systems, acting
        without a user or customer credential.

        - `type: optional "system_actor"`

          default: system_actor

        - `service: optional string or null`

          Name of the automated process that performed the action, when known.

      - `AgentActor object`

        An agent acting under its own identity rather than a user's.

        - `type: optional "agent_actor"`

          default: agent_actor

        - `agent_id: string`

          The agent's ID, such as "cagt_01HX...".

      - `AdminAPIKeyActor object`

        - `type: optional "admin_api_key_actor"`

          default: admin_api_key_actor

        - `admin_api_key_id: string`

        - `ip_address: string`

        - `user_agent: string`

      - `ServiceAccountActor object`

        - `type: optional "service_account_actor"`

          default: service_account_actor

        - `ip_address: string`

        - `service_account_id: string`

        - `user_agent: string`

      - `ScimDirectorySyncActor object`

        - `type: optional "scim_directory_sync_actor"`

          default: scim_directory_sync_actor

        - `directory_id: string`

        - `workos_event_id: string`

        - `idp_connection_type: optional string or null`

      - `FederatedIdentityActor object`

        A federated external workload authenticated via a verified OIDC token.

        Carries the verified issuer, subject, and audience claims from the
        presented JWT.

        - `type: optional "federated_identity_actor"`

          default: federated_identity_actor

        - `issuer: string`

        - `subject: string`

        - `audience: optional array of string`

        - `ip_address: optional string or null`

        - `user_agent: optional string or null`

      - `FederatedActor object`

        An external identity asserted by a trusted provider — a cloud-provider
        gateway or a customer-registered federation issuer — acting without an
        Anthropic-provisioned account or service account.

        - `type: optional "federated_actor"`

          default: federated_actor

        - `provider: Aws or Azure or Gcp or Oidc`

          - `Aws object`

            Asserting party: the AWS account the organization is bound to.

            - `type: optional "aws"`

              default: aws

            - `account_id: string`

            - `signed_principal: string`

              The AWS-signed ARN of the IAM principal that requested the token.

          - `Azure object`

            Asserting party: the Azure subscription the organization is bound to.

            - `type: optional "azure"`

              default: azure

            - `subscription_id: string`

          - `Gcp object`

            Asserting party: the GCP project the organization is bound to.

            - `type: optional "gcp"`

              default: gcp

            - `project_number: string`

          - `Oidc object`

            Asserting party: a customer-registered OIDC federation issuer.

            - `type: optional "oidc"`

              default: oidc

            - `issuer: optional string or null`

              The federation issuer's URL. Null when the presented credential failed verification.

        - `ip_address: optional string or null`

        - `subject: optional string or null`

          The provider's verified identifier for the caller; its form depends on the provider.

        - `user_agent: optional string or null`

      - `AttestedDeviceActor object`

        An attested mobile device authenticated via Apple App Attest.

        - `type: optional "attested_device_actor"`

          default: attested_device_actor

        - `external_client_id: string`

        - `kid_hash: string`

        - `ip_address: optional string or null`

        - `user_agent: optional string or null`

    - `id: optional string`

      Unique identifier for the activity e.g. 'activity_abcd1234'

    - `created_at: optional string`

      When this activity occurred.

      format: date-time

    - `organization_id: optional string or null`

      Organization ID this activity is associated with

    - `organization_uuid: optional string or null`

      Organization UUID where the activity occurred. Null when the activity is not tied to an organization (for example, login and logout events or calls to the Compliance API).

  - `LtiLaunchInitiated object`

    LTI launch was initiated.

    - `type: optional "lti_launch_initiated"`

      default: lti_launch_initiated

    - `actor: APIActor or UserActor or UnauthenticatedUserActor or 9 more`

      - `APIActor object`

        - `type: optional "api_actor"`

          default: api_actor

        - `api_key_id: string`

        - `ip_address: string`

        - `user_agent: string`

      - `UserActor object`

        - `type: optional "user_actor"`

          default: user_actor

        - `email_address: string`

          format: email

        - `ip_address: string`

        - `user_agent: string`

        - `user_id: string`

      - `UnauthenticatedUserActor object`

        - `type: optional "unauthenticated_user_actor"`

          default: unauthenticated_user_actor

        - `ip_address: string`

        - `user_agent: string`

        - `unauthenticated_email_address: optional string or null`

          format: email

      - `AnthropicActor object`

        - `type: optional "anthropic_actor"`

          default: anthropic_actor

        - `email_address: optional string or null`

          format: email

      - `SystemActor object`

        Automated background processing performed by Anthropic systems, acting
        without a user or customer credential.

        - `type: optional "system_actor"`

          default: system_actor

        - `service: optional string or null`

          Name of the automated process that performed the action, when known.

      - `AgentActor object`

        An agent acting under its own identity rather than a user's.

        - `type: optional "agent_actor"`

          default: agent_actor

        - `agent_id: string`

          The agent's ID, such as "cagt_01HX...".

      - `AdminAPIKeyActor object`

        - `type: optional "admin_api_key_actor"`

          default: admin_api_key_actor

        - `admin_api_key_id: string`

        - `ip_address: string`

        - `user_agent: string`

      - `ServiceAccountActor object`

        - `type: optional "service_account_actor"`

          default: service_account_actor

        - `ip_address: string`

        - `service_account_id: string`

        - `user_agent: string`

      - `ScimDirectorySyncActor object`

        - `type: optional "scim_directory_sync_actor"`

          default: scim_directory_sync_actor

        - `directory_id: string`

        - `workos_event_id: string`

        - `idp_connection_type: optional string or null`

      - `FederatedIdentityActor object`

        A federated external workload authenticated via a verified OIDC token.

        Carries the verified issuer, subject, and audience claims from the
        presented JWT.

        - `type: optional "federated_identity_actor"`

          default: federated_identity_actor

        - `issuer: string`

        - `subject: string`

        - `audience: optional array of string`

        - `ip_address: optional string or null`

        - `user_agent: optional string or null`

      - `FederatedActor object`

        An external identity asserted by a trusted provider — a cloud-provider
        gateway or a customer-registered federation issuer — acting without an
        Anthropic-provisioned account or service account.

        - `type: optional "federated_actor"`

          default: federated_actor

        - `provider: Aws or Azure or Gcp or Oidc`

          - `Aws object`

            Asserting party: the AWS account the organization is bound to.

            - `type: optional "aws"`

              default: aws

            - `account_id: string`

            - `signed_principal: string`

              The AWS-signed ARN of the IAM principal that requested the token.

          - `Azure object`

            Asserting party: the Azure subscription the organization is bound to.

            - `type: optional "azure"`

              default: azure

            - `subscription_id: string`

          - `Gcp object`

            Asserting party: the GCP project the organization is bound to.

            - `type: optional "gcp"`

              default: gcp

            - `project_number: string`

          - `Oidc object`

            Asserting party: a customer-registered OIDC federation issuer.

            - `type: optional "oidc"`

              default: oidc

            - `issuer: optional string or null`

              The federation issuer's URL. Null when the presented credential failed verification.

        - `ip_address: optional string or null`

        - `subject: optional string or null`

          The provider's verified identifier for the caller; its form depends on the provider.

        - `user_agent: optional string or null`

      - `AttestedDeviceActor object`

        An attested mobile device authenticated via Apple App Attest.

        - `type: optional "attested_device_actor"`

          default: attested_device_actor

        - `external_client_id: string`

        - `kid_hash: string`

        - `ip_address: optional string or null`

        - `user_agent: optional string or null`

    - `id: optional string`

      Unique identifier for the activity e.g. 'activity_abcd1234'

    - `created_at: optional string`

      When this activity occurred.

      format: date-time

    - `organization_id: optional string or null`

      Organization ID this activity is associated with

    - `organization_uuid: optional string or null`

      Organization UUID where the activity occurred. Null when the activity is not tied to an organization (for example, login and logout events or calls to the Compliance API).

  - `LtiLaunchSuccess object`

    LTI launch completed successfully.

    - `type: optional "lti_launch_success"`

      default: lti_launch_success

    - `actor: APIActor or UserActor or UnauthenticatedUserActor or 9 more`

      - `APIActor object`

        - `type: optional "api_actor"`

          default: api_actor

        - `api_key_id: string`

        - `ip_address: string`

        - `user_agent: string`

      - `UserActor object`

        - `type: optional "user_actor"`

          default: user_actor

        - `email_address: string`

          format: email

        - `ip_address: string`

        - `user_agent: string`

        - `user_id: string`

      - `UnauthenticatedUserActor object`

        - `type: optional "unauthenticated_user_actor"`

          default: unauthenticated_user_actor

        - `ip_address: string`

        - `user_agent: string`

        - `unauthenticated_email_address: optional string or null`

          format: email

      - `AnthropicActor object`

        - `type: optional "anthropic_actor"`

          default: anthropic_actor

        - `email_address: optional string or null`

          format: email

      - `SystemActor object`

        Automated background processing performed by Anthropic systems, acting
        without a user or customer credential.

        - `type: optional "system_actor"`

          default: system_actor

        - `service: optional string or null`

          Name of the automated process that performed the action, when known.

      - `AgentActor object`

        An agent acting under its own identity rather than a user's.

        - `type: optional "agent_actor"`

          default: agent_actor

        - `agent_id: string`

          The agent's ID, such as "cagt_01HX...".

      - `AdminAPIKeyActor object`

        - `type: optional "admin_api_key_actor"`

          default: admin_api_key_actor

        - `admin_api_key_id: string`

        - `ip_address: string`

        - `user_agent: string`

      - `ServiceAccountActor object`

        - `type: optional "service_account_actor"`

          default: service_account_actor

        - `ip_address: string`

        - `service_account_id: string`

        - `user_agent: string`

      - `ScimDirectorySyncActor object`

        - `type: optional "scim_directory_sync_actor"`

          default: scim_directory_sync_actor

        - `directory_id: string`

        - `workos_event_id: string`

        - `idp_connection_type: optional string or null`

      - `FederatedIdentityActor object`

        A federated external workload authenticated via a verified OIDC token.

        Carries the verified issuer, subject, and audience claims from the
        presented JWT.

        - `type: optional "federated_identity_actor"`

          default: federated_identity_actor

        - `issuer: string`

        - `subject: string`

        - `audience: optional array of string`

        - `ip_address: optional string or null`

        - `user_agent: optional string or null`

      - `FederatedActor object`

        An external identity asserted by a trusted provider — a cloud-provider
        gateway or a customer-registered federation issuer — acting without an
        Anthropic-provisioned account or service account.

        - `type: optional "federated_actor"`

          default: federated_actor

        - `provider: Aws or Azure or Gcp or Oidc`

          - `Aws object`

            Asserting party: the AWS account the organization is bound to.

            - `type: optional "aws"`

              default: aws

            - `account_id: string`

            - `signed_principal: string`

              The AWS-signed ARN of the IAM principal that requested the token.

          - `Azure object`

            Asserting party: the Azure subscription the organization is bound to.

            - `type: optional "azure"`

              default: azure

            - `subscription_id: string`

          - `Gcp object`

            Asserting party: the GCP project the organization is bound to.

            - `type: optional "gcp"`

              default: gcp

            - `project_number: string`

          - `Oidc object`

            Asserting party: a customer-registered OIDC federation issuer.

            - `type: optional "oidc"`

              default: oidc

            - `issuer: optional string or null`

              The federation issuer's URL. Null when the presented credential failed verification.

        - `ip_address: optional string or null`

        - `subject: optional string or null`

          The provider's verified identifier for the caller; its form depends on the provider.

        - `user_agent: optional string or null`

      - `AttestedDeviceActor object`

        An attested mobile device authenticated via Apple App Attest.

        - `type: optional "attested_device_actor"`

          default: attested_device_actor

        - `external_client_id: string`

        - `kid_hash: string`

        - `ip_address: optional string or null`

        - `user_agent: optional string or null`

    - `id: optional string`

      Unique identifier for the activity e.g. 'activity_abcd1234'

    - `created_at: optional string`

      When this activity occurred.

      format: date-time

    - `organization_id: optional string or null`

      Organization ID this activity is associated with

    - `organization_uuid: optional string or null`

      Organization UUID where the activity occurred. Null when the activity is not tied to an organization (for example, login and logout events or calls to the Compliance API).

  - `LtiPlatformCreated object`

    Anthropic staff created an LTI platform integration on behalf of an org.

    - `type: optional "lti_platform_created"`

      default: lti_platform_created

    - `actor: APIActor or UserActor or UnauthenticatedUserActor or 9 more`

      - `APIActor object`

        - `type: optional "api_actor"`

          default: api_actor

        - `api_key_id: string`

        - `ip_address: string`

        - `user_agent: string`

      - `UserActor object`

        - `type: optional "user_actor"`

          default: user_actor

        - `email_address: string`

          format: email

        - `ip_address: string`

        - `user_agent: string`

        - `user_id: string`

      - `UnauthenticatedUserActor object`

        - `type: optional "unauthenticated_user_actor"`

          default: unauthenticated_user_actor

        - `ip_address: string`

        - `user_agent: string`

        - `unauthenticated_email_address: optional string or null`

          format: email

      - `AnthropicActor object`

        - `type: optional "anthropic_actor"`

          default: anthropic_actor

        - `email_address: optional string or null`

          format: email

      - `SystemActor object`

        Automated background processing performed by Anthropic systems, acting
        without a user or customer credential.

        - `type: optional "system_actor"`

          default: system_actor

        - `service: optional string or null`

          Name of the automated process that performed the action, when known.

      - `AgentActor object`

        An agent acting under its own identity rather than a user's.

        - `type: optional "agent_actor"`

          default: agent_actor

        - `agent_id: string`

          The agent's ID, such as "cagt_01HX...".

      - `AdminAPIKeyActor object`

        - `type: optional "admin_api_key_actor"`

          default: admin_api_key_actor

        - `admin_api_key_id: string`

        - `ip_address: string`

        - `user_agent: string`

      - `ServiceAccountActor object`

        - `type: optional "service_account_actor"`

          default: service_account_actor

        - `ip_address: string`

        - `service_account_id: string`

        - `user_agent: string`

      - `ScimDirectorySyncActor object`

        - `type: optional "scim_directory_sync_actor"`

          default: scim_directory_sync_actor

        - `directory_id: string`

        - `workos_event_id: string`

        - `idp_connection_type: optional string or null`

      - `FederatedIdentityActor object`

        A federated external workload authenticated via a verified OIDC token.

        Carries the verified issuer, subject, and audience claims from the
        presented JWT.

        - `type: optional "federated_identity_actor"`

          default: federated_identity_actor

        - `issuer: string`

        - `subject: string`

        - `audience: optional array of string`

        - `ip_address: optional string or null`

        - `user_agent: optional string or null`

      - `FederatedActor object`

        An external identity asserted by a trusted provider — a cloud-provider
        gateway or a customer-registered federation issuer — acting without an
        Anthropic-provisioned account or service account.

        - `type: optional "federated_actor"`

          default: federated_actor

        - `provider: Aws or Azure or Gcp or Oidc`

          - `Aws object`

            Asserting party: the AWS account the organization is bound to.

            - `type: optional "aws"`

              default: aws

            - `account_id: string`

            - `signed_principal: string`

              The AWS-signed ARN of the IAM principal that requested the token.

          - `Azure object`

            Asserting party: the Azure subscription the organization is bound to.

            - `type: optional "azure"`

              default: azure

            - `subscription_id: string`

          - `Gcp object`

            Asserting party: the GCP project the organization is bound to.

            - `type: optional "gcp"`

              default: gcp

            - `project_number: string`

          - `Oidc object`

            Asserting party: a customer-registered OIDC federation issuer.

            - `type: optional "oidc"`

              default: oidc

            - `issuer: optional string or null`

              The federation issuer's URL. Null when the presented credential failed verification.

        - `ip_address: optional string or null`

        - `subject: optional string or null`

          The provider's verified identifier for the caller; its form depends on the provider.

        - `user_agent: optional string or null`

      - `AttestedDeviceActor object`

        An attested mobile device authenticated via Apple App Attest.

        - `type: optional "attested_device_actor"`

          default: attested_device_actor

        - `external_client_id: string`

        - `kid_hash: string`

        - `ip_address: optional string or null`

        - `user_agent: optional string or null`

    - `lti_platform_id: string`

      UUID of the LTI platform

    - `lti_platform_issuer: string`

      Platform issuer URL

    - `id: optional string`

      Unique identifier for the activity e.g. 'activity_abcd1234'

    - `created_at: optional string`

      When this activity occurred.

      format: date-time

    - `organization_id: optional string or null`

      Organization ID this activity is associated with

    - `organization_uuid: optional string or null`

      Organization UUID where the activity occurred. Null when the activity is not tied to an organization (for example, login and logout events or calls to the Compliance API).

  - `LtiPlatformUpdated object`

    Anthropic staff updated an LTI platform integration on behalf of an org.

    - `type: optional "lti_platform_updated"`

      default: lti_platform_updated

    - `actor: APIActor or UserActor or UnauthenticatedUserActor or 9 more`

      - `APIActor object`

        - `type: optional "api_actor"`

          default: api_actor

        - `api_key_id: string`

        - `ip_address: string`

        - `user_agent: string`

      - `UserActor object`

        - `type: optional "user_actor"`

          default: user_actor

        - `email_address: string`

          format: email

        - `ip_address: string`

        - `user_agent: string`

        - `user_id: string`

      - `UnauthenticatedUserActor object`

        - `type: optional "unauthenticated_user_actor"`

          default: unauthenticated_user_actor

        - `ip_address: string`

        - `user_agent: string`

        - `unauthenticated_email_address: optional string or null`

          format: email

      - `AnthropicActor object`

        - `type: optional "anthropic_actor"`

          default: anthropic_actor

        - `email_address: optional string or null`

          format: email

      - `SystemActor object`

        Automated background processing performed by Anthropic systems, acting
        without a user or customer credential.

        - `type: optional "system_actor"`

          default: system_actor

        - `service: optional string or null`

          Name of the automated process that performed the action, when known.

      - `AgentActor object`

        An agent acting under its own identity rather than a user's.

        - `type: optional "agent_actor"`

          default: agent_actor

        - `agent_id: string`

          The agent's ID, such as "cagt_01HX...".

      - `AdminAPIKeyActor object`

        - `type: optional "admin_api_key_actor"`

          default: admin_api_key_actor

        - `admin_api_key_id: string`

        - `ip_address: string`

        - `user_agent: string`

      - `ServiceAccountActor object`

        - `type: optional "service_account_actor"`

          default: service_account_actor

        - `ip_address: string`

        - `service_account_id: string`

        - `user_agent: string`

      - `ScimDirectorySyncActor object`

        - `type: optional "scim_directory_sync_actor"`

          default: scim_directory_sync_actor

        - `directory_id: string`

        - `workos_event_id: string`

        - `idp_connection_type: optional string or null`

      - `FederatedIdentityActor object`

        A federated external workload authenticated via a verified OIDC token.

        Carries the verified issuer, subject, and audience claims from the
        presented JWT.

        - `type: optional "federated_identity_actor"`

          default: federated_identity_actor

        - `issuer: string`

        - `subject: string`

        - `audience: optional array of string`

        - `ip_address: optional string or null`

        - `user_agent: optional string or null`

      - `FederatedActor object`

        An external identity asserted by a trusted provider — a cloud-provider
        gateway or a customer-registered federation issuer — acting without an
        Anthropic-provisioned account or service account.

        - `type: optional "federated_actor"`

          default: federated_actor

        - `provider: Aws or Azure or Gcp or Oidc`

          - `Aws object`

            Asserting party: the AWS account the organization is bound to.

            - `type: optional "aws"`

              default: aws

            - `account_id: string`

            - `signed_principal: string`

              The AWS-signed ARN of the IAM principal that requested the token.

          - `Azure object`

            Asserting party: the Azure subscription the organization is bound to.

            - `type: optional "azure"`

              default: azure

            - `subscription_id: string`

          - `Gcp object`

            Asserting party: the GCP project the organization is bound to.

            - `type: optional "gcp"`

              default: gcp

            - `project_number: string`

          - `Oidc object`

            Asserting party: a customer-registered OIDC federation issuer.

            - `type: optional "oidc"`

              default: oidc

            - `issuer: optional string or null`

              The federation issuer's URL. Null when the presented credential failed verification.

        - `ip_address: optional string or null`

        - `subject: optional string or null`

          The provider's verified identifier for the caller; its form depends on the provider.

        - `user_agent: optional string or null`

      - `AttestedDeviceActor object`

        An attested mobile device authenticated via Apple App Attest.

        - `type: optional "attested_device_actor"`

          default: attested_device_actor

        - `external_client_id: string`

        - `kid_hash: string`

        - `ip_address: optional string or null`

        - `user_agent: optional string or null`

    - `lti_platform_id: string`

      UUID of the LTI platform

    - `id: optional string`

      Unique identifier for the activity e.g. 'activity_abcd1234'

    - `created_at: optional string`

      When this activity occurred.

      format: date-time

    - `lti_platform_issuer: optional string or null`

      Platform issuer URL

    - `organization_id: optional string or null`

      Organization ID this activity is associated with

    - `organization_uuid: optional string or null`

      Organization UUID where the activity occurred. Null when the activity is not tied to an organization (for example, login and logout events or calls to the Compliance API).

  - `MagicLinkLoginFailed object`

    A magic link sign-in attempt failed.

    - `type: optional "magic_link_login_failed"`

      default: magic_link_login_failed

    - `actor: APIActor or UserActor or UnauthenticatedUserActor or 9 more`

      - `APIActor object`

        - `type: optional "api_actor"`

          default: api_actor

        - `api_key_id: string`

        - `ip_address: string`

        - `user_agent: string`

      - `UserActor object`

        - `type: optional "user_actor"`

          default: user_actor

        - `email_address: string`

          format: email

        - `ip_address: string`

        - `user_agent: string`

        - `user_id: string`

      - `UnauthenticatedUserActor object`

        - `type: optional "unauthenticated_user_actor"`

          default: unauthenticated_user_actor

        - `ip_address: string`

        - `user_agent: string`

        - `unauthenticated_email_address: optional string or null`

          format: email

      - `AnthropicActor object`

        - `type: optional "anthropic_actor"`

          default: anthropic_actor

        - `email_address: optional string or null`

          format: email

      - `SystemActor object`

        Automated background processing performed by Anthropic systems, acting
        without a user or customer credential.

        - `type: optional "system_actor"`

          default: system_actor

        - `service: optional string or null`

          Name of the automated process that performed the action, when known.

      - `AgentActor object`

        An agent acting under its own identity rather than a user's.

        - `type: optional "agent_actor"`

          default: agent_actor

        - `agent_id: string`

          The agent's ID, such as "cagt_01HX...".

      - `AdminAPIKeyActor object`

        - `type: optional "admin_api_key_actor"`

          default: admin_api_key_actor

        - `admin_api_key_id: string`

        - `ip_address: string`

        - `user_agent: string`

      - `ServiceAccountActor object`

        - `type: optional "service_account_actor"`

          default: service_account_actor

        - `ip_address: string`

        - `service_account_id: string`

        - `user_agent: string`

      - `ScimDirectorySyncActor object`

        - `type: optional "scim_directory_sync_actor"`

          default: scim_directory_sync_actor

        - `directory_id: string`

        - `workos_event_id: string`

        - `idp_connection_type: optional string or null`

      - `FederatedIdentityActor object`

        A federated external workload authenticated via a verified OIDC token.

        Carries the verified issuer, subject, and audience claims from the
        presented JWT.

        - `type: optional "federated_identity_actor"`

          default: federated_identity_actor

        - `issuer: string`

        - `subject: string`

        - `audience: optional array of string`

        - `ip_address: optional string or null`

        - `user_agent: optional string or null`

      - `FederatedActor object`

        An external identity asserted by a trusted provider — a cloud-provider
        gateway or a customer-registered federation issuer — acting without an
        Anthropic-provisioned account or service account.

        - `type: optional "federated_actor"`

          default: federated_actor

        - `provider: Aws or Azure or Gcp or Oidc`

          - `Aws object`

            Asserting party: the AWS account the organization is bound to.

            - `type: optional "aws"`

              default: aws

            - `account_id: string`

            - `signed_principal: string`

              The AWS-signed ARN of the IAM principal that requested the token.

          - `Azure object`

            Asserting party: the Azure subscription the organization is bound to.

            - `type: optional "azure"`

              default: azure

            - `subscription_id: string`

          - `Gcp object`

            Asserting party: the GCP project the organization is bound to.

            - `type: optional "gcp"`

              default: gcp

            - `project_number: string`

          - `Oidc object`

            Asserting party: a customer-registered OIDC federation issuer.

            - `type: optional "oidc"`

              default: oidc

            - `issuer: optional string or null`

              The federation issuer's URL. Null when the presented credential failed verification.

        - `ip_address: optional string or null`

        - `subject: optional string or null`

          The provider's verified identifier for the caller; its form depends on the provider.

        - `user_agent: optional string or null`

      - `AttestedDeviceActor object`

        An attested mobile device authenticated via Apple App Attest.

        - `type: optional "attested_device_actor"`

          default: attested_device_actor

        - `external_client_id: string`

        - `kid_hash: string`

        - `ip_address: optional string or null`

        - `user_agent: optional string or null`

    - `id: optional string`

      Unique identifier for the activity e.g. 'activity_abcd1234'

    - `created_at: optional string`

      When this activity occurred.

      format: date-time

    - `organization_id: optional string or null`

      Organization ID this activity is associated with

    - `organization_uuid: optional string or null`

      Organization UUID where the activity occurred. Null when the activity is not tied to an organization (for example, login and logout events or calls to the Compliance API).

  - `MagicLinkLoginInitiated object`

    A user requested a magic link sign-in email.

    - `type: optional "magic_link_login_initiated"`

      default: magic_link_login_initiated

    - `actor: APIActor or UserActor or UnauthenticatedUserActor or 9 more`

      - `APIActor object`

        - `type: optional "api_actor"`

          default: api_actor

        - `api_key_id: string`

        - `ip_address: string`

        - `user_agent: string`

      - `UserActor object`

        - `type: optional "user_actor"`

          default: user_actor

        - `email_address: string`

          format: email

        - `ip_address: string`

        - `user_agent: string`

        - `user_id: string`

      - `UnauthenticatedUserActor object`

        - `type: optional "unauthenticated_user_actor"`

          default: unauthenticated_user_actor

        - `ip_address: string`

        - `user_agent: string`

        - `unauthenticated_email_address: optional string or null`

          format: email

      - `AnthropicActor object`

        - `type: optional "anthropic_actor"`

          default: anthropic_actor

        - `email_address: optional string or null`

          format: email

      - `SystemActor object`

        Automated background processing performed by Anthropic systems, acting
        without a user or customer credential.

        - `type: optional "system_actor"`

          default: system_actor

        - `service: optional string or null`

          Name of the automated process that performed the action, when known.

      - `AgentActor object`

        An agent acting under its own identity rather than a user's.

        - `type: optional "agent_actor"`

          default: agent_actor

        - `agent_id: string`

          The agent's ID, such as "cagt_01HX...".

      - `AdminAPIKeyActor object`

        - `type: optional "admin_api_key_actor"`

          default: admin_api_key_actor

        - `admin_api_key_id: string`

        - `ip_address: string`

        - `user_agent: string`

      - `ServiceAccountActor object`

        - `type: optional "service_account_actor"`

          default: service_account_actor

        - `ip_address: string`

        - `service_account_id: string`

        - `user_agent: string`

      - `ScimDirectorySyncActor object`

        - `type: optional "scim_directory_sync_actor"`

          default: scim_directory_sync_actor

        - `directory_id: string`

        - `workos_event_id: string`

        - `idp_connection_type: optional string or null`

      - `FederatedIdentityActor object`

        A federated external workload authenticated via a verified OIDC token.

        Carries the verified issuer, subject, and audience claims from the
        presented JWT.

        - `type: optional "federated_identity_actor"`

          default: federated_identity_actor

        - `issuer: string`

        - `subject: string`

        - `audience: optional array of string`

        - `ip_address: optional string or null`

        - `user_agent: optional string or null`

      - `FederatedActor object`

        An external identity asserted by a trusted provider — a cloud-provider
        gateway or a customer-registered federation issuer — acting without an
        Anthropic-provisioned account or service account.

        - `type: optional "federated_actor"`

          default: federated_actor

        - `provider: Aws or Azure or Gcp or Oidc`

          - `Aws object`

            Asserting party: the AWS account the organization is bound to.

            - `type: optional "aws"`

              default: aws

            - `account_id: string`

            - `signed_principal: string`

              The AWS-signed ARN of the IAM principal that requested the token.

          - `Azure object`

            Asserting party: the Azure subscription the organization is bound to.

            - `type: optional "azure"`

              default: azure

            - `subscription_id: string`

          - `Gcp object`

            Asserting party: the GCP project the organization is bound to.

            - `type: optional "gcp"`

              default: gcp

            - `project_number: string`

          - `Oidc object`

            Asserting party: a customer-registered OIDC federation issuer.

            - `type: optional "oidc"`

              default: oidc

            - `issuer: optional string or null`

              The federation issuer's URL. Null when the presented credential failed verification.

        - `ip_address: optional string or null`

        - `subject: optional string or null`

          The provider's verified identifier for the caller; its form depends on the provider.

        - `user_agent: optional string or null`

      - `AttestedDeviceActor object`

        An attested mobile device authenticated via Apple App Attest.

        - `type: optional "attested_device_actor"`

          default: attested_device_actor

        - `external_client_id: string`

        - `kid_hash: string`

        - `ip_address: optional string or null`

        - `user_agent: optional string or null`

    - `id: optional string`

      Unique identifier for the activity e.g. 'activity_abcd1234'

    - `created_at: optional string`

      When this activity occurred.

      format: date-time

    - `organization_id: optional string or null`

      Organization ID this activity is associated with

    - `organization_uuid: optional string or null`

      Organization UUID where the activity occurred. Null when the activity is not tied to an organization (for example, login and logout events or calls to the Compliance API).

  - `MagicLinkLoginSucceeded object`

    A user successfully signed in with a magic link email.

    - `type: optional "magic_link_login_succeeded"`

      default: magic_link_login_succeeded

    - `actor: APIActor or UserActor or UnauthenticatedUserActor or 9 more`

      - `APIActor object`

        - `type: optional "api_actor"`

          default: api_actor

        - `api_key_id: string`

        - `ip_address: string`

        - `user_agent: string`

      - `UserActor object`

        - `type: optional "user_actor"`

          default: user_actor

        - `email_address: string`

          format: email

        - `ip_address: string`

        - `user_agent: string`

        - `user_id: string`

      - `UnauthenticatedUserActor object`

        - `type: optional "unauthenticated_user_actor"`

          default: unauthenticated_user_actor

        - `ip_address: string`

        - `user_agent: string`

        - `unauthenticated_email_address: optional string or null`

          format: email

      - `AnthropicActor object`

        - `type: optional "anthropic_actor"`

          default: anthropic_actor

        - `email_address: optional string or null`

          format: email

      - `SystemActor object`

        Automated background processing performed by Anthropic systems, acting
        without a user or customer credential.

        - `type: optional "system_actor"`

          default: system_actor

        - `service: optional string or null`

          Name of the automated process that performed the action, when known.

      - `AgentActor object`

        An agent acting under its own identity rather than a user's.

        - `type: optional "agent_actor"`

          default: agent_actor

        - `agent_id: string`

          The agent's ID, such as "cagt_01HX...".

      - `AdminAPIKeyActor object`

        - `type: optional "admin_api_key_actor"`

          default: admin_api_key_actor

        - `admin_api_key_id: string`

        - `ip_address: string`

        - `user_agent: string`

      - `ServiceAccountActor object`

        - `type: optional "service_account_actor"`

          default: service_account_actor

        - `ip_address: string`

        - `service_account_id: string`

        - `user_agent: string`

      - `ScimDirectorySyncActor object`

        - `type: optional "scim_directory_sync_actor"`

          default: scim_directory_sync_actor

        - `directory_id: string`

        - `workos_event_id: string`

        - `idp_connection_type: optional string or null`

      - `FederatedIdentityActor object`

        A federated external workload authenticated via a verified OIDC token.

        Carries the verified issuer, subject, and audience claims from the
        presented JWT.

        - `type: optional "federated_identity_actor"`

          default: federated_identity_actor

        - `issuer: string`

        - `subject: string`

        - `audience: optional array of string`

        - `ip_address: optional string or null`

        - `user_agent: optional string or null`

      - `FederatedActor object`

        An external identity asserted by a trusted provider — a cloud-provider
        gateway or a customer-registered federation issuer — acting without an
        Anthropic-provisioned account or service account.

        - `type: optional "federated_actor"`

          default: federated_actor

        - `provider: Aws or Azure or Gcp or Oidc`

          - `Aws object`

            Asserting party: the AWS account the organization is bound to.

            - `type: optional "aws"`

              default: aws

            - `account_id: string`

            - `signed_principal: string`

              The AWS-signed ARN of the IAM principal that requested the token.

          - `Azure object`

            Asserting party: the Azure subscription the organization is bound to.

            - `type: optional "azure"`

              default: azure

            - `subscription_id: string`

          - `Gcp object`

            Asserting party: the GCP project the organization is bound to.

            - `type: optional "gcp"`

              default: gcp

            - `project_number: string`

          - `Oidc object`

            Asserting party: a customer-registered OIDC federation issuer.

            - `type: optional "oidc"`

              default: oidc

            - `issuer: optional string or null`

              The federation issuer's URL. Null when the presented credential failed verification.

        - `ip_address: optional string or null`

        - `subject: optional string or null`

          The provider's verified identifier for the caller; its form depends on the provider.

        - `user_agent: optional string or null`

      - `AttestedDeviceActor object`

        An attested mobile device authenticated via Apple App Attest.

        - `type: optional "attested_device_actor"`

          default: attested_device_actor

        - `external_client_id: string`

        - `kid_hash: string`

        - `ip_address: optional string or null`

        - `user_agent: optional string or null`

    - `id: optional string`

      Unique identifier for the activity e.g. 'activity_abcd1234'

    - `auth_method: optional "magic_link" or "unspecified" or null`

      The method the user used to authenticate. May be absent on activities recorded before this field was introduced.

      - `"magic_link"`

      - `"unspecified"`

    - `created_at: optional string`

      When this activity occurred.

      format: date-time

    - `mfa_method: optional "not_used" or "unspecified" or null`

      The second authentication factor performed during this login, if any. `null` when the second-factor status is not recorded on this event — for example, when authentication was delegated to an external identity provider and any second factor is not visible to Anthropic, or when this event is one step of a multistep login whose MFA is reported on another activity. May be absent on activities recorded before this field was introduced.

      - `"not_used"`

      - `"unspecified"`

    - `organization_id: optional string or null`

      Organization ID this activity is associated with

    - `organization_uuid: optional string or null`

      Organization UUID where the activity occurred. Null when the activity is not tied to an organization (for example, login and logout events or calls to the Compliance API).

  - `ManagedOrganizationSetupCompleted object`

    Managed (AWS Marketplace) organization setup was completed.

    - `type: optional "managed_organization_setup_completed"`

      default: managed_organization_setup_completed

    - `actor: APIActor or UserActor or UnauthenticatedUserActor or 9 more`

      - `APIActor object`

        - `type: optional "api_actor"`

          default: api_actor

        - `api_key_id: string`

        - `ip_address: string`

        - `user_agent: string`

      - `UserActor object`

        - `type: optional "user_actor"`

          default: user_actor

        - `email_address: string`

          format: email

        - `ip_address: string`

        - `user_agent: string`

        - `user_id: string`

      - `UnauthenticatedUserActor object`

        - `type: optional "unauthenticated_user_actor"`

          default: unauthenticated_user_actor

        - `ip_address: string`

        - `user_agent: string`

        - `unauthenticated_email_address: optional string or null`

          format: email

      - `AnthropicActor object`

        - `type: optional "anthropic_actor"`

          default: anthropic_actor

        - `email_address: optional string or null`

          format: email

      - `SystemActor object`

        Automated background processing performed by Anthropic systems, acting
        without a user or customer credential.

        - `type: optional "system_actor"`

          default: system_actor

        - `service: optional string or null`

          Name of the automated process that performed the action, when known.

      - `AgentActor object`

        An agent acting under its own identity rather than a user's.

        - `type: optional "agent_actor"`

          default: agent_actor

        - `agent_id: string`

          The agent's ID, such as "cagt_01HX...".

      - `AdminAPIKeyActor object`

        - `type: optional "admin_api_key_actor"`

          default: admin_api_key_actor

        - `admin_api_key_id: string`

        - `ip_address: string`

        - `user_agent: string`

      - `ServiceAccountActor object`

        - `type: optional "service_account_actor"`

          default: service_account_actor

        - `ip_address: string`

        - `service_account_id: string`

        - `user_agent: string`

      - `ScimDirectorySyncActor object`

        - `type: optional "scim_directory_sync_actor"`

          default: scim_directory_sync_actor

        - `directory_id: string`

        - `workos_event_id: string`

        - `idp_connection_type: optional string or null`

      - `FederatedIdentityActor object`

        A federated external workload authenticated via a verified OIDC token.

        Carries the verified issuer, subject, and audience claims from the
        presented JWT.

        - `type: optional "federated_identity_actor"`

          default: federated_identity_actor

        - `issuer: string`

        - `subject: string`

        - `audience: optional array of string`

        - `ip_address: optional string or null`

        - `user_agent: optional string or null`

      - `FederatedActor object`

        An external identity asserted by a trusted provider — a cloud-provider
        gateway or a customer-registered federation issuer — acting without an
        Anthropic-provisioned account or service account.

        - `type: optional "federated_actor"`

          default: federated_actor

        - `provider: Aws or Azure or Gcp or Oidc`

          - `Aws object`

            Asserting party: the AWS account the organization is bound to.

            - `type: optional "aws"`

              default: aws

            - `account_id: string`

            - `signed_principal: string`

              The AWS-signed ARN of the IAM principal that requested the token.

          - `Azure object`

            Asserting party: the Azure subscription the organization is bound to.

            - `type: optional "azure"`

              default: azure

            - `subscription_id: string`

          - `Gcp object`

            Asserting party: the GCP project the organization is bound to.

            - `type: optional "gcp"`

              default: gcp

            - `project_number: string`

          - `Oidc object`

            Asserting party: a customer-registered OIDC federation issuer.

            - `type: optional "oidc"`

              default: oidc

            - `issuer: optional string or null`

              The federation issuer's URL. Null when the presented credential failed verification.

        - `ip_address: optional string or null`

        - `subject: optional string or null`

          The provider's verified identifier for the caller; its form depends on the provider.

        - `user_agent: optional string or null`

      - `AttestedDeviceActor object`

        An attested mobile device authenticated via Apple App Attest.

        - `type: optional "attested_device_actor"`

          default: attested_device_actor

        - `external_client_id: string`

        - `kid_hash: string`

        - `ip_address: optional string or null`

        - `user_agent: optional string or null`

    - `id: optional string`

      Unique identifier for the activity e.g. 'activity_abcd1234'

    - `created_at: optional string`

      When this activity occurred.

      format: date-time

    - `organization_id: optional string or null`

      Organization ID this activity is associated with

    - `organization_uuid: optional string or null`

      Organization UUID where the activity occurred. Null when the activity is not tied to an organization (for example, login and logout events or calls to the Compliance API).

  - `MarketplaceCreated object`

    Admin created an organization marketplace.

    - `type: optional "marketplace_created"`

      default: marketplace_created

    - `actor: APIActor or UserActor or UnauthenticatedUserActor or 9 more`

      - `APIActor object`

        - `type: optional "api_actor"`

          default: api_actor

        - `api_key_id: string`

        - `ip_address: string`

        - `user_agent: string`

      - `UserActor object`

        - `type: optional "user_actor"`

          default: user_actor

        - `email_address: string`

          format: email

        - `ip_address: string`

        - `user_agent: string`

        - `user_id: string`

      - `UnauthenticatedUserActor object`

        - `type: optional "unauthenticated_user_actor"`

          default: unauthenticated_user_actor

        - `ip_address: string`

        - `user_agent: string`

        - `unauthenticated_email_address: optional string or null`

          format: email

      - `AnthropicActor object`

        - `type: optional "anthropic_actor"`

          default: anthropic_actor

        - `email_address: optional string or null`

          format: email

      - `SystemActor object`

        Automated background processing performed by Anthropic systems, acting
        without a user or customer credential.

        - `type: optional "system_actor"`

          default: system_actor

        - `service: optional string or null`

          Name of the automated process that performed the action, when known.

      - `AgentActor object`

        An agent acting under its own identity rather than a user's.

        - `type: optional "agent_actor"`

          default: agent_actor

        - `agent_id: string`

          The agent's ID, such as "cagt_01HX...".

      - `AdminAPIKeyActor object`

        - `type: optional "admin_api_key_actor"`

          default: admin_api_key_actor

        - `admin_api_key_id: string`

        - `ip_address: string`

        - `user_agent: string`

      - `ServiceAccountActor object`

        - `type: optional "service_account_actor"`

          default: service_account_actor

        - `ip_address: string`

        - `service_account_id: string`

        - `user_agent: string`

      - `ScimDirectorySyncActor object`

        - `type: optional "scim_directory_sync_actor"`

          default: scim_directory_sync_actor

        - `directory_id: string`

        - `workos_event_id: string`

        - `idp_connection_type: optional string or null`

      - `FederatedIdentityActor object`

        A federated external workload authenticated via a verified OIDC token.

        Carries the verified issuer, subject, and audience claims from the
        presented JWT.

        - `type: optional "federated_identity_actor"`

          default: federated_identity_actor

        - `issuer: string`

        - `subject: string`

        - `audience: optional array of string`

        - `ip_address: optional string or null`

        - `user_agent: optional string or null`

      - `FederatedActor object`

        An external identity asserted by a trusted provider — a cloud-provider
        gateway or a customer-registered federation issuer — acting without an
        Anthropic-provisioned account or service account.

        - `type: optional "federated_actor"`

          default: federated_actor

        - `provider: Aws or Azure or Gcp or Oidc`

          - `Aws object`

            Asserting party: the AWS account the organization is bound to.

            - `type: optional "aws"`

              default: aws

            - `account_id: string`

            - `signed_principal: string`

              The AWS-signed ARN of the IAM principal that requested the token.

          - `Azure object`

            Asserting party: the Azure subscription the organization is bound to.

            - `type: optional "azure"`

              default: azure

            - `subscription_id: string`

          - `Gcp object`

            Asserting party: the GCP project the organization is bound to.

            - `type: optional "gcp"`

              default: gcp

            - `project_number: string`

          - `Oidc object`

            Asserting party: a customer-registered OIDC federation issuer.

            - `type: optional "oidc"`

              default: oidc

            - `issuer: optional string or null`

              The federation issuer's URL. Null when the presented credential failed verification.

        - `ip_address: optional string or null`

        - `subject: optional string or null`

          The provider's verified identifier for the caller; its form depends on the provider.

        - `user_agent: optional string or null`

      - `AttestedDeviceActor object`

        An attested mobile device authenticated via Apple App Attest.

        - `type: optional "attested_device_actor"`

          default: attested_device_actor

        - `external_client_id: string`

        - `kid_hash: string`

        - `ip_address: optional string or null`

        - `user_agent: optional string or null`

    - `marketplace_id: string`

      Tagged ID of the marketplace

    - `id: optional string`

      Unique identifier for the activity e.g. 'activity_abcd1234'

    - `attestations: optional array of object`

      Legal attestations given with this change, such as "safe_for_phi"; empty when the request carried none.

      - `type: string`

        Attestation type, such as "safe_for_phi" (acceptance of the HIPAA notice shown for the change).

      - `content_hash: string`

        Digest of the legal text that was accepted, identifying its version, as the actor's client reported it (not verified against a known document).

    - `created_at: optional string`

      When this activity occurred.

      format: date-time

    - `default_installation_preference: optional string or null`

      Default installation preference the marketplace was created with, applied to its plugins that have no preference of their own (required, auto_install, available or not_available); absent when none was set

    - `organization_id: optional string or null`

      Organization ID this activity is associated with

    - `organization_uuid: optional string or null`

      Organization UUID where the activity occurred. Null when the activity is not tied to an organization (for example, login and logout events or calls to the Compliance API).

  - `MarketplaceDeleted object`

    Admin deleted an organization marketplace.

    - `type: optional "marketplace_deleted"`

      default: marketplace_deleted

    - `actor: APIActor or UserActor or UnauthenticatedUserActor or 9 more`

      - `APIActor object`

        - `type: optional "api_actor"`

          default: api_actor

        - `api_key_id: string`

        - `ip_address: string`

        - `user_agent: string`

      - `UserActor object`

        - `type: optional "user_actor"`

          default: user_actor

        - `email_address: string`

          format: email

        - `ip_address: string`

        - `user_agent: string`

        - `user_id: string`

      - `UnauthenticatedUserActor object`

        - `type: optional "unauthenticated_user_actor"`

          default: unauthenticated_user_actor

        - `ip_address: string`

        - `user_agent: string`

        - `unauthenticated_email_address: optional string or null`

          format: email

      - `AnthropicActor object`

        - `type: optional "anthropic_actor"`

          default: anthropic_actor

        - `email_address: optional string or null`

          format: email

      - `SystemActor object`

        Automated background processing performed by Anthropic systems, acting
        without a user or customer credential.

        - `type: optional "system_actor"`

          default: system_actor

        - `service: optional string or null`

          Name of the automated process that performed the action, when known.

      - `AgentActor object`

        An agent acting under its own identity rather than a user's.

        - `type: optional "agent_actor"`

          default: agent_actor

        - `agent_id: string`

          The agent's ID, such as "cagt_01HX...".

      - `AdminAPIKeyActor object`

        - `type: optional "admin_api_key_actor"`

          default: admin_api_key_actor

        - `admin_api_key_id: string`

        - `ip_address: string`

        - `user_agent: string`

      - `ServiceAccountActor object`

        - `type: optional "service_account_actor"`

          default: service_account_actor

        - `ip_address: string`

        - `service_account_id: string`

        - `user_agent: string`

      - `ScimDirectorySyncActor object`

        - `type: optional "scim_directory_sync_actor"`

          default: scim_directory_sync_actor

        - `directory_id: string`

        - `workos_event_id: string`

        - `idp_connection_type: optional string or null`

      - `FederatedIdentityActor object`

        A federated external workload authenticated via a verified OIDC token.

        Carries the verified issuer, subject, and audience claims from the
        presented JWT.

        - `type: optional "federated_identity_actor"`

          default: federated_identity_actor

        - `issuer: string`

        - `subject: string`

        - `audience: optional array of string`

        - `ip_address: optional string or null`

        - `user_agent: optional string or null`

      - `FederatedActor object`

        An external identity asserted by a trusted provider — a cloud-provider
        gateway or a customer-registered federation issuer — acting without an
        Anthropic-provisioned account or service account.

        - `type: optional "federated_actor"`

          default: federated_actor

        - `provider: Aws or Azure or Gcp or Oidc`

          - `Aws object`

            Asserting party: the AWS account the organization is bound to.

            - `type: optional "aws"`

              default: aws

            - `account_id: string`

            - `signed_principal: string`

              The AWS-signed ARN of the IAM principal that requested the token.

          - `Azure object`

            Asserting party: the Azure subscription the organization is bound to.

            - `type: optional "azure"`

              default: azure

            - `subscription_id: string`

          - `Gcp object`

            Asserting party: the GCP project the organization is bound to.

            - `type: optional "gcp"`

              default: gcp

            - `project_number: string`

          - `Oidc object`

            Asserting party: a customer-registered OIDC federation issuer.

            - `type: optional "oidc"`

              default: oidc

            - `issuer: optional string or null`

              The federation issuer's URL. Null when the presented credential failed verification.

        - `ip_address: optional string or null`

        - `subject: optional string or null`

          The provider's verified identifier for the caller; its form depends on the provider.

        - `user_agent: optional string or null`

      - `AttestedDeviceActor object`

        An attested mobile device authenticated via Apple App Attest.

        - `type: optional "attested_device_actor"`

          default: attested_device_actor

        - `external_client_id: string`

        - `kid_hash: string`

        - `ip_address: optional string or null`

        - `user_agent: optional string or null`

    - `marketplace_id: string`

      Tagged ID of the marketplace

    - `id: optional string`

      Unique identifier for the activity e.g. 'activity_abcd1234'

    - `created_at: optional string`

      When this activity occurred.

      format: date-time

    - `organization_id: optional string or null`

      Organization ID this activity is associated with

    - `organization_uuid: optional string or null`

      Organization UUID where the activity occurred. Null when the activity is not tied to an organization (for example, login and logout events or calls to the Compliance API).

  - `MarketplaceManagerRoleAssigned object`

    Admin allowed an RBAC custom role to manage an organization plugin marketplace.

    - `type: optional "marketplace_manager_role_assigned"`

      default: marketplace_manager_role_assigned

    - `actor: APIActor or UserActor or UnauthenticatedUserActor or 9 more`

      - `APIActor object`

        - `type: optional "api_actor"`

          default: api_actor

        - `api_key_id: string`

        - `ip_address: string`

        - `user_agent: string`

      - `UserActor object`

        - `type: optional "user_actor"`

          default: user_actor

        - `email_address: string`

          format: email

        - `ip_address: string`

        - `user_agent: string`

        - `user_id: string`

      - `UnauthenticatedUserActor object`

        - `type: optional "unauthenticated_user_actor"`

          default: unauthenticated_user_actor

        - `ip_address: string`

        - `user_agent: string`

        - `unauthenticated_email_address: optional string or null`

          format: email

      - `AnthropicActor object`

        - `type: optional "anthropic_actor"`

          default: anthropic_actor

        - `email_address: optional string or null`

          format: email

      - `SystemActor object`

        Automated background processing performed by Anthropic systems, acting
        without a user or customer credential.

        - `type: optional "system_actor"`

          default: system_actor

        - `service: optional string or null`

          Name of the automated process that performed the action, when known.

      - `AgentActor object`

        An agent acting under its own identity rather than a user's.

        - `type: optional "agent_actor"`

          default: agent_actor

        - `agent_id: string`

          The agent's ID, such as "cagt_01HX...".

      - `AdminAPIKeyActor object`

        - `type: optional "admin_api_key_actor"`

          default: admin_api_key_actor

        - `admin_api_key_id: string`

        - `ip_address: string`

        - `user_agent: string`

      - `ServiceAccountActor object`

        - `type: optional "service_account_actor"`

          default: service_account_actor

        - `ip_address: string`

        - `service_account_id: string`

        - `user_agent: string`

      - `ScimDirectorySyncActor object`

        - `type: optional "scim_directory_sync_actor"`

          default: scim_directory_sync_actor

        - `directory_id: string`

        - `workos_event_id: string`

        - `idp_connection_type: optional string or null`

      - `FederatedIdentityActor object`

        A federated external workload authenticated via a verified OIDC token.

        Carries the verified issuer, subject, and audience claims from the
        presented JWT.

        - `type: optional "federated_identity_actor"`

          default: federated_identity_actor

        - `issuer: string`

        - `subject: string`

        - `audience: optional array of string`

        - `ip_address: optional string or null`

        - `user_agent: optional string or null`

      - `FederatedActor object`

        An external identity asserted by a trusted provider — a cloud-provider
        gateway or a customer-registered federation issuer — acting without an
        Anthropic-provisioned account or service account.

        - `type: optional "federated_actor"`

          default: federated_actor

        - `provider: Aws or Azure or Gcp or Oidc`

          - `Aws object`

            Asserting party: the AWS account the organization is bound to.

            - `type: optional "aws"`

              default: aws

            - `account_id: string`

            - `signed_principal: string`

              The AWS-signed ARN of the IAM principal that requested the token.

          - `Azure object`

            Asserting party: the Azure subscription the organization is bound to.

            - `type: optional "azure"`

              default: azure

            - `subscription_id: string`

          - `Gcp object`

            Asserting party: the GCP project the organization is bound to.

            - `type: optional "gcp"`

              default: gcp

            - `project_number: string`

          - `Oidc object`

            Asserting party: a customer-registered OIDC federation issuer.

            - `type: optional "oidc"`

              default: oidc

            - `issuer: optional string or null`

              The federation issuer's URL. Null when the presented credential failed verification.

        - `ip_address: optional string or null`

        - `subject: optional string or null`

          The provider's verified identifier for the caller; its form depends on the provider.

        - `user_agent: optional string or null`

      - `AttestedDeviceActor object`

        An attested mobile device authenticated via Apple App Attest.

        - `type: optional "attested_device_actor"`

          default: attested_device_actor

        - `external_client_id: string`

        - `kid_hash: string`

        - `ip_address: optional string or null`

        - `user_agent: optional string or null`

    - `marketplace_id: string`

      Tagged ID of the marketplace the role may now manage

    - `role_id: string`

      Tagged ID of the role

    - `id: optional string`

      Unique identifier for the activity e.g. 'activity_abcd1234'

    - `created_at: optional string`

      When this activity occurred.

      format: date-time

    - `organization_id: optional string or null`

      Organization ID this activity is associated with

    - `organization_uuid: optional string or null`

      Organization UUID where the activity occurred. Null when the activity is not tied to an organization (for example, login and logout events or calls to the Compliance API).

  - `MarketplaceManagerRoleUnassigned object`

    Admin stopped an RBAC custom role from managing an organization plugin marketplace.

    - `type: optional "marketplace_manager_role_unassigned"`

      default: marketplace_manager_role_unassigned

    - `actor: APIActor or UserActor or UnauthenticatedUserActor or 9 more`

      - `APIActor object`

        - `type: optional "api_actor"`

          default: api_actor

        - `api_key_id: string`

        - `ip_address: string`

        - `user_agent: string`

      - `UserActor object`

        - `type: optional "user_actor"`

          default: user_actor

        - `email_address: string`

          format: email

        - `ip_address: string`

        - `user_agent: string`

        - `user_id: string`

      - `UnauthenticatedUserActor object`

        - `type: optional "unauthenticated_user_actor"`

          default: unauthenticated_user_actor

        - `ip_address: string`

        - `user_agent: string`

        - `unauthenticated_email_address: optional string or null`

          format: email

      - `AnthropicActor object`

        - `type: optional "anthropic_actor"`

          default: anthropic_actor

        - `email_address: optional string or null`

          format: email

      - `SystemActor object`

        Automated background processing performed by Anthropic systems, acting
        without a user or customer credential.

        - `type: optional "system_actor"`

          default: system_actor

        - `service: optional string or null`

          Name of the automated process that performed the action, when known.

      - `AgentActor object`

        An agent acting under its own identity rather than a user's.

        - `type: optional "agent_actor"`

          default: agent_actor

        - `agent_id: string`

          The agent's ID, such as "cagt_01HX...".

      - `AdminAPIKeyActor object`

        - `type: optional "admin_api_key_actor"`

          default: admin_api_key_actor

        - `admin_api_key_id: string`

        - `ip_address: string`

        - `user_agent: string`

      - `ServiceAccountActor object`

        - `type: optional "service_account_actor"`

          default: service_account_actor

        - `ip_address: string`

        - `service_account_id: string`

        - `user_agent: string`

      - `ScimDirectorySyncActor object`

        - `type: optional "scim_directory_sync_actor"`

          default: scim_directory_sync_actor

        - `directory_id: string`

        - `workos_event_id: string`

        - `idp_connection_type: optional string or null`

      - `FederatedIdentityActor object`

        A federated external workload authenticated via a verified OIDC token.

        Carries the verified issuer, subject, and audience claims from the
        presented JWT.

        - `type: optional "federated_identity_actor"`

          default: federated_identity_actor

        - `issuer: string`

        - `subject: string`

        - `audience: optional array of string`

        - `ip_address: optional string or null`

        - `user_agent: optional string or null`

      - `FederatedActor object`

        An external identity asserted by a trusted provider — a cloud-provider
        gateway or a customer-registered federation issuer — acting without an
        Anthropic-provisioned account or service account.

        - `type: optional "federated_actor"`

          default: federated_actor

        - `provider: Aws or Azure or Gcp or Oidc`

          - `Aws object`

            Asserting party: the AWS account the organization is bound to.

            - `type: optional "aws"`

              default: aws

            - `account_id: string`

            - `signed_principal: string`

              The AWS-signed ARN of the IAM principal that requested the token.

          - `Azure object`

            Asserting party: the Azure subscription the organization is bound to.

            - `type: optional "azure"`

              default: azure

            - `subscription_id: string`

          - `Gcp object`

            Asserting party: the GCP project the organization is bound to.

            - `type: optional "gcp"`

              default: gcp

            - `project_number: string`

          - `Oidc object`

            Asserting party: a customer-registered OIDC federation issuer.

            - `type: optional "oidc"`

              default: oidc

            - `issuer: optional string or null`

              The federation issuer's URL. Null when the presented credential failed verification.

        - `ip_address: optional string or null`

        - `subject: optional string or null`

          The provider's verified identifier for the caller; its form depends on the provider.

        - `user_agent: optional string or null`

      - `AttestedDeviceActor object`

        An attested mobile device authenticated via Apple App Attest.

        - `type: optional "attested_device_actor"`

          default: attested_device_actor

        - `external_client_id: string`

        - `kid_hash: string`

        - `ip_address: optional string or null`

        - `user_agent: optional string or null`

    - `marketplace_id: string`

      Tagged ID of the marketplace the role no longer manages

    - `role_id: string`

      Tagged ID of the role

    - `id: optional string`

      Unique identifier for the activity e.g. 'activity_abcd1234'

    - `created_at: optional string`

      When this activity occurred.

      format: date-time

    - `organization_id: optional string or null`

      Organization ID this activity is associated with

    - `organization_uuid: optional string or null`

      Organization UUID where the activity occurred. Null when the activity is not tied to an organization (for example, login and logout events or calls to the Compliance API).

  - `MarketplaceUpdated object`

    Admin updated an organization marketplace.

    - `type: optional "marketplace_updated"`

      default: marketplace_updated

    - `actor: APIActor or UserActor or UnauthenticatedUserActor or 9 more`

      - `APIActor object`

        - `type: optional "api_actor"`

          default: api_actor

        - `api_key_id: string`

        - `ip_address: string`

        - `user_agent: string`

      - `UserActor object`

        - `type: optional "user_actor"`

          default: user_actor

        - `email_address: string`

          format: email

        - `ip_address: string`

        - `user_agent: string`

        - `user_id: string`

      - `UnauthenticatedUserActor object`

        - `type: optional "unauthenticated_user_actor"`

          default: unauthenticated_user_actor

        - `ip_address: string`

        - `user_agent: string`

        - `unauthenticated_email_address: optional string or null`

          format: email

      - `AnthropicActor object`

        - `type: optional "anthropic_actor"`

          default: anthropic_actor

        - `email_address: optional string or null`

          format: email

      - `SystemActor object`

        Automated background processing performed by Anthropic systems, acting
        without a user or customer credential.

        - `type: optional "system_actor"`

          default: system_actor

        - `service: optional string or null`

          Name of the automated process that performed the action, when known.

      - `AgentActor object`

        An agent acting under its own identity rather than a user's.

        - `type: optional "agent_actor"`

          default: agent_actor

        - `agent_id: string`

          The agent's ID, such as "cagt_01HX...".

      - `AdminAPIKeyActor object`

        - `type: optional "admin_api_key_actor"`

          default: admin_api_key_actor

        - `admin_api_key_id: string`

        - `ip_address: string`

        - `user_agent: string`

      - `ServiceAccountActor object`

        - `type: optional "service_account_actor"`

          default: service_account_actor

        - `ip_address: string`

        - `service_account_id: string`

        - `user_agent: string`

      - `ScimDirectorySyncActor object`

        - `type: optional "scim_directory_sync_actor"`

          default: scim_directory_sync_actor

        - `directory_id: string`

        - `workos_event_id: string`

        - `idp_connection_type: optional string or null`

      - `FederatedIdentityActor object`

        A federated external workload authenticated via a verified OIDC token.

        Carries the verified issuer, subject, and audience claims from the
        presented JWT.

        - `type: optional "federated_identity_actor"`

          default: federated_identity_actor

        - `issuer: string`

        - `subject: string`

        - `audience: optional array of string`

        - `ip_address: optional string or null`

        - `user_agent: optional string or null`

      - `FederatedActor object`

        An external identity asserted by a trusted provider — a cloud-provider
        gateway or a customer-registered federation issuer — acting without an
        Anthropic-provisioned account or service account.

        - `type: optional "federated_actor"`

          default: federated_actor

        - `provider: Aws or Azure or Gcp or Oidc`

          - `Aws object`

            Asserting party: the AWS account the organization is bound to.

            - `type: optional "aws"`

              default: aws

            - `account_id: string`

            - `signed_principal: string`

              The AWS-signed ARN of the IAM principal that requested the token.

          - `Azure object`

            Asserting party: the Azure subscription the organization is bound to.

            - `type: optional "azure"`

              default: azure

            - `subscription_id: string`

          - `Gcp object`

            Asserting party: the GCP project the organization is bound to.

            - `type: optional "gcp"`

              default: gcp

            - `project_number: string`

          - `Oidc object`

            Asserting party: a customer-registered OIDC federation issuer.

            - `type: optional "oidc"`

              default: oidc

            - `issuer: optional string or null`

              The federation issuer's URL. Null when the presented credential failed verification.

        - `ip_address: optional string or null`

        - `subject: optional string or null`

          The provider's verified identifier for the caller; its form depends on the provider.

        - `user_agent: optional string or null`

      - `AttestedDeviceActor object`

        An attested mobile device authenticated via Apple App Attest.

        - `type: optional "attested_device_actor"`

          default: attested_device_actor

        - `external_client_id: string`

        - `kid_hash: string`

        - `ip_address: optional string or null`

        - `user_agent: optional string or null`

    - `marketplace_id: string`

      Tagged ID of the marketplace

    - `id: optional string`

      Unique identifier for the activity e.g. 'activity_abcd1234'

    - `attestations: optional array of object`

      Legal attestations given with this change, such as "safe_for_phi"; empty when the request carried none.

      - `type: string`

        Attestation type, such as "safe_for_phi" (acceptance of the HIPAA notice shown for the change).

      - `content_hash: string`

        Digest of the legal text that was accepted, identifying its version, as the actor's client reported it (not verified against a known document).

    - `created_at: optional string`

      When this activity occurred.

      format: date-time

    - `organization_id: optional string or null`

      Organization ID this activity is associated with

    - `organization_uuid: optional string or null`

      Organization UUID where the activity occurred. Null when the activity is not tied to an organization (for example, login and logout events or calls to the Compliance API).

    - `updates: optional array of object`

      The setting changes applied in this update; empty for an update that changed no recorded setting (such as a sync)

      - `type: "default_installation_preference" or "unspecified"`

        The marketplace setting that changed

        - `"default_installation_preference"`

        - `"unspecified"`

      - `current_value: string`

        Setting value immediately after this change; empty when the setting is no longer set

      - `previous_value: string`

        Setting value immediately before this change; empty when the setting was not set

  - `MarketplaceWebhookDeleted object`

    Admin removed the GitHub push webhook for a marketplace.

    - `type: optional "marketplace_webhook_deleted"`

      default: marketplace_webhook_deleted

    - `actor: APIActor or UserActor or UnauthenticatedUserActor or 9 more`

      - `APIActor object`

        - `type: optional "api_actor"`

          default: api_actor

        - `api_key_id: string`

        - `ip_address: string`

        - `user_agent: string`

      - `UserActor object`

        - `type: optional "user_actor"`

          default: user_actor

        - `email_address: string`

          format: email

        - `ip_address: string`

        - `user_agent: string`

        - `user_id: string`

      - `UnauthenticatedUserActor object`

        - `type: optional "unauthenticated_user_actor"`

          default: unauthenticated_user_actor

        - `ip_address: string`

        - `user_agent: string`

        - `unauthenticated_email_address: optional string or null`

          format: email

      - `AnthropicActor object`

        - `type: optional "anthropic_actor"`

          default: anthropic_actor

        - `email_address: optional string or null`

          format: email

      - `SystemActor object`

        Automated background processing performed by Anthropic systems, acting
        without a user or customer credential.

        - `type: optional "system_actor"`

          default: system_actor

        - `service: optional string or null`

          Name of the automated process that performed the action, when known.

      - `AgentActor object`

        An agent acting under its own identity rather than a user's.

        - `type: optional "agent_actor"`

          default: agent_actor

        - `agent_id: string`

          The agent's ID, such as "cagt_01HX...".

      - `AdminAPIKeyActor object`

        - `type: optional "admin_api_key_actor"`

          default: admin_api_key_actor

        - `admin_api_key_id: string`

        - `ip_address: string`

        - `user_agent: string`

      - `ServiceAccountActor object`

        - `type: optional "service_account_actor"`

          default: service_account_actor

        - `ip_address: string`

        - `service_account_id: string`

        - `user_agent: string`

      - `ScimDirectorySyncActor object`

        - `type: optional "scim_directory_sync_actor"`

          default: scim_directory_sync_actor

        - `directory_id: string`

        - `workos_event_id: string`

        - `idp_connection_type: optional string or null`

      - `FederatedIdentityActor object`

        A federated external workload authenticated via a verified OIDC token.

        Carries the verified issuer, subject, and audience claims from the
        presented JWT.

        - `type: optional "federated_identity_actor"`

          default: federated_identity_actor

        - `issuer: string`

        - `subject: string`

        - `audience: optional array of string`

        - `ip_address: optional string or null`

        - `user_agent: optional string or null`

      - `FederatedActor object`

        An external identity asserted by a trusted provider — a cloud-provider
        gateway or a customer-registered federation issuer — acting without an
        Anthropic-provisioned account or service account.

        - `type: optional "federated_actor"`

          default: federated_actor

        - `provider: Aws or Azure or Gcp or Oidc`

          - `Aws object`

            Asserting party: the AWS account the organization is bound to.

            - `type: optional "aws"`

              default: aws

            - `account_id: string`

            - `signed_principal: string`

              The AWS-signed ARN of the IAM principal that requested the token.

          - `Azure object`

            Asserting party: the Azure subscription the organization is bound to.

            - `type: optional "azure"`

              default: azure

            - `subscription_id: string`

          - `Gcp object`

            Asserting party: the GCP project the organization is bound to.

            - `type: optional "gcp"`

              default: gcp

            - `project_number: string`

          - `Oidc object`

            Asserting party: a customer-registered OIDC federation issuer.

            - `type: optional "oidc"`

              default: oidc

            - `issuer: optional string or null`

              The federation issuer's URL. Null when the presented credential failed verification.

        - `ip_address: optional string or null`

        - `subject: optional string or null`

          The provider's verified identifier for the caller; its form depends on the provider.

        - `user_agent: optional string or null`

      - `AttestedDeviceActor object`

        An attested mobile device authenticated via Apple App Attest.

        - `type: optional "attested_device_actor"`

          default: attested_device_actor

        - `external_client_id: string`

        - `kid_hash: string`

        - `ip_address: optional string or null`

        - `user_agent: optional string or null`

    - `marketplace_id: string`

      Tagged ID of the marketplace

    - `id: optional string`

      Unique identifier for the activity e.g. 'activity_abcd1234'

    - `created_at: optional string`

      When this activity occurred.

      format: date-time

    - `organization_id: optional string or null`

      Organization ID this activity is associated with

    - `organization_uuid: optional string or null`

      Organization UUID where the activity occurred. Null when the activity is not tied to an organization (for example, login and logout events or calls to the Compliance API).

  - `MarketplaceWebhookProvisioned object`

    Admin provisioned a GitHub push webhook for a marketplace.

    - `type: optional "marketplace_webhook_provisioned"`

      default: marketplace_webhook_provisioned

    - `actor: APIActor or UserActor or UnauthenticatedUserActor or 9 more`

      - `APIActor object`

        - `type: optional "api_actor"`

          default: api_actor

        - `api_key_id: string`

        - `ip_address: string`

        - `user_agent: string`

      - `UserActor object`

        - `type: optional "user_actor"`

          default: user_actor

        - `email_address: string`

          format: email

        - `ip_address: string`

        - `user_agent: string`

        - `user_id: string`

      - `UnauthenticatedUserActor object`

        - `type: optional "unauthenticated_user_actor"`

          default: unauthenticated_user_actor

        - `ip_address: string`

        - `user_agent: string`

        - `unauthenticated_email_address: optional string or null`

          format: email

      - `AnthropicActor object`

        - `type: optional "anthropic_actor"`

          default: anthropic_actor

        - `email_address: optional string or null`

          format: email

      - `SystemActor object`

        Automated background processing performed by Anthropic systems, acting
        without a user or customer credential.

        - `type: optional "system_actor"`

          default: system_actor

        - `service: optional string or null`

          Name of the automated process that performed the action, when known.

      - `AgentActor object`

        An agent acting under its own identity rather than a user's.

        - `type: optional "agent_actor"`

          default: agent_actor

        - `agent_id: string`

          The agent's ID, such as "cagt_01HX...".

      - `AdminAPIKeyActor object`

        - `type: optional "admin_api_key_actor"`

          default: admin_api_key_actor

        - `admin_api_key_id: string`

        - `ip_address: string`

        - `user_agent: string`

      - `ServiceAccountActor object`

        - `type: optional "service_account_actor"`

          default: service_account_actor

        - `ip_address: string`

        - `service_account_id: string`

        - `user_agent: string`

      - `ScimDirectorySyncActor object`

        - `type: optional "scim_directory_sync_actor"`

          default: scim_directory_sync_actor

        - `directory_id: string`

        - `workos_event_id: string`

        - `idp_connection_type: optional string or null`

      - `FederatedIdentityActor object`

        A federated external workload authenticated via a verified OIDC token.

        Carries the verified issuer, subject, and audience claims from the
        presented JWT.

        - `type: optional "federated_identity_actor"`

          default: federated_identity_actor

        - `issuer: string`

        - `subject: string`

        - `audience: optional array of string`

        - `ip_address: optional string or null`

        - `user_agent: optional string or null`

      - `FederatedActor object`

        An external identity asserted by a trusted provider — a cloud-provider
        gateway or a customer-registered federation issuer — acting without an
        Anthropic-provisioned account or service account.

        - `type: optional "federated_actor"`

          default: federated_actor

        - `provider: Aws or Azure or Gcp or Oidc`

          - `Aws object`

            Asserting party: the AWS account the organization is bound to.

            - `type: optional "aws"`

              default: aws

            - `account_id: string`

            - `signed_principal: string`

              The AWS-signed ARN of the IAM principal that requested the token.

          - `Azure object`

            Asserting party: the Azure subscription the organization is bound to.

            - `type: optional "azure"`

              default: azure

            - `subscription_id: string`

          - `Gcp object`

            Asserting party: the GCP project the organization is bound to.

            - `type: optional "gcp"`

              default: gcp

            - `project_number: string`

          - `Oidc object`

            Asserting party: a customer-registered OIDC federation issuer.

            - `type: optional "oidc"`

              default: oidc

            - `issuer: optional string or null`

              The federation issuer's URL. Null when the presented credential failed verification.

        - `ip_address: optional string or null`

        - `subject: optional string or null`

          The provider's verified identifier for the caller; its form depends on the provider.

        - `user_agent: optional string or null`

      - `AttestedDeviceActor object`

        An attested mobile device authenticated via Apple App Attest.

        - `type: optional "attested_device_actor"`

          default: attested_device_actor

        - `external_client_id: string`

        - `kid_hash: string`

        - `ip_address: optional string or null`

        - `user_agent: optional string or null`

    - `marketplace_id: string`

      Tagged ID of the marketplace

    - `id: optional string`

      Unique identifier for the activity e.g. 'activity_abcd1234'

    - `created_at: optional string`

      When this activity occurred.

      format: date-time

    - `github_webhook_id: optional number or null`

      GitHub-assigned webhook ID returned by the hooks API

    - `organization_id: optional string or null`

      Organization ID this activity is associated with

    - `organization_uuid: optional string or null`

      Organization UUID where the activity occurred. Null when the activity is not tied to an organization (for example, login and logout events or calls to the Compliance API).

  - `McpDirectoryServerCreated object`

    The organization created a draft MCP directory listing.

    - `type: optional "mcp_directory_server_created"`

      default: mcp_directory_server_created

    - `actor: APIActor or UserActor or UnauthenticatedUserActor or 9 more`

      - `APIActor object`

        - `type: optional "api_actor"`

          default: api_actor

        - `api_key_id: string`

        - `ip_address: string`

        - `user_agent: string`

      - `UserActor object`

        - `type: optional "user_actor"`

          default: user_actor

        - `email_address: string`

          format: email

        - `ip_address: string`

        - `user_agent: string`

        - `user_id: string`

      - `UnauthenticatedUserActor object`

        - `type: optional "unauthenticated_user_actor"`

          default: unauthenticated_user_actor

        - `ip_address: string`

        - `user_agent: string`

        - `unauthenticated_email_address: optional string or null`

          format: email

      - `AnthropicActor object`

        - `type: optional "anthropic_actor"`

          default: anthropic_actor

        - `email_address: optional string or null`

          format: email

      - `SystemActor object`

        Automated background processing performed by Anthropic systems, acting
        without a user or customer credential.

        - `type: optional "system_actor"`

          default: system_actor

        - `service: optional string or null`

          Name of the automated process that performed the action, when known.

      - `AgentActor object`

        An agent acting under its own identity rather than a user's.

        - `type: optional "agent_actor"`

          default: agent_actor

        - `agent_id: string`

          The agent's ID, such as "cagt_01HX...".

      - `AdminAPIKeyActor object`

        - `type: optional "admin_api_key_actor"`

          default: admin_api_key_actor

        - `admin_api_key_id: string`

        - `ip_address: string`

        - `user_agent: string`

      - `ServiceAccountActor object`

        - `type: optional "service_account_actor"`

          default: service_account_actor

        - `ip_address: string`

        - `service_account_id: string`

        - `user_agent: string`

      - `ScimDirectorySyncActor object`

        - `type: optional "scim_directory_sync_actor"`

          default: scim_directory_sync_actor

        - `directory_id: string`

        - `workos_event_id: string`

        - `idp_connection_type: optional string or null`

      - `FederatedIdentityActor object`

        A federated external workload authenticated via a verified OIDC token.

        Carries the verified issuer, subject, and audience claims from the
        presented JWT.

        - `type: optional "federated_identity_actor"`

          default: federated_identity_actor

        - `issuer: string`

        - `subject: string`

        - `audience: optional array of string`

        - `ip_address: optional string or null`

        - `user_agent: optional string or null`

      - `FederatedActor object`

        An external identity asserted by a trusted provider — a cloud-provider
        gateway or a customer-registered federation issuer — acting without an
        Anthropic-provisioned account or service account.

        - `type: optional "federated_actor"`

          default: federated_actor

        - `provider: Aws or Azure or Gcp or Oidc`

          - `Aws object`

            Asserting party: the AWS account the organization is bound to.

            - `type: optional "aws"`

              default: aws

            - `account_id: string`

            - `signed_principal: string`

              The AWS-signed ARN of the IAM principal that requested the token.

          - `Azure object`

            Asserting party: the Azure subscription the organization is bound to.

            - `type: optional "azure"`

              default: azure

            - `subscription_id: string`

          - `Gcp object`

            Asserting party: the GCP project the organization is bound to.

            - `type: optional "gcp"`

              default: gcp

            - `project_number: string`

          - `Oidc object`

            Asserting party: a customer-registered OIDC federation issuer.

            - `type: optional "oidc"`

              default: oidc

            - `issuer: optional string or null`

              The federation issuer's URL. Null when the presented credential failed verification.

        - `ip_address: optional string or null`

        - `subject: optional string or null`

          The provider's verified identifier for the caller; its form depends on the provider.

        - `user_agent: optional string or null`

      - `AttestedDeviceActor object`

        An attested mobile device authenticated via Apple App Attest.

        - `type: optional "attested_device_actor"`

          default: attested_device_actor

        - `external_client_id: string`

        - `kid_hash: string`

        - `ip_address: optional string or null`

        - `user_agent: optional string or null`

    - `mcp_directory_server_id: string`

      Tagged ID of the MCP directory listing

    - `id: optional string`

      Unique identifier for the activity e.g. 'activity_abcd1234'

    - `created_at: optional string`

      When this activity occurred.

      format: date-time

    - `organization_id: optional string or null`

      Organization ID this activity is associated with

    - `organization_uuid: optional string or null`

      Organization UUID where the activity occurred. Null when the activity is not tied to an organization (for example, login and logout events or calls to the Compliance API).

  - `McpDirectoryServerDeleted object`

    The organization deleted its MCP directory listing.

    - `type: optional "mcp_directory_server_deleted"`

      default: mcp_directory_server_deleted

    - `actor: APIActor or UserActor or UnauthenticatedUserActor or 9 more`

      - `APIActor object`

        - `type: optional "api_actor"`

          default: api_actor

        - `api_key_id: string`

        - `ip_address: string`

        - `user_agent: string`

      - `UserActor object`

        - `type: optional "user_actor"`

          default: user_actor

        - `email_address: string`

          format: email

        - `ip_address: string`

        - `user_agent: string`

        - `user_id: string`

      - `UnauthenticatedUserActor object`

        - `type: optional "unauthenticated_user_actor"`

          default: unauthenticated_user_actor

        - `ip_address: string`

        - `user_agent: string`

        - `unauthenticated_email_address: optional string or null`

          format: email

      - `AnthropicActor object`

        - `type: optional "anthropic_actor"`

          default: anthropic_actor

        - `email_address: optional string or null`

          format: email

      - `SystemActor object`

        Automated background processing performed by Anthropic systems, acting
        without a user or customer credential.

        - `type: optional "system_actor"`

          default: system_actor

        - `service: optional string or null`

          Name of the automated process that performed the action, when known.

      - `AgentActor object`

        An agent acting under its own identity rather than a user's.

        - `type: optional "agent_actor"`

          default: agent_actor

        - `agent_id: string`

          The agent's ID, such as "cagt_01HX...".

      - `AdminAPIKeyActor object`

        - `type: optional "admin_api_key_actor"`

          default: admin_api_key_actor

        - `admin_api_key_id: string`

        - `ip_address: string`

        - `user_agent: string`

      - `ServiceAccountActor object`

        - `type: optional "service_account_actor"`

          default: service_account_actor

        - `ip_address: string`

        - `service_account_id: string`

        - `user_agent: string`

      - `ScimDirectorySyncActor object`

        - `type: optional "scim_directory_sync_actor"`

          default: scim_directory_sync_actor

        - `directory_id: string`

        - `workos_event_id: string`

        - `idp_connection_type: optional string or null`

      - `FederatedIdentityActor object`

        A federated external workload authenticated via a verified OIDC token.

        Carries the verified issuer, subject, and audience claims from the
        presented JWT.

        - `type: optional "federated_identity_actor"`

          default: federated_identity_actor

        - `issuer: string`

        - `subject: string`

        - `audience: optional array of string`

        - `ip_address: optional string or null`

        - `user_agent: optional string or null`

      - `FederatedActor object`

        An external identity asserted by a trusted provider — a cloud-provider
        gateway or a customer-registered federation issuer — acting without an
        Anthropic-provisioned account or service account.

        - `type: optional "federated_actor"`

          default: federated_actor

        - `provider: Aws or Azure or Gcp or Oidc`

          - `Aws object`

            Asserting party: the AWS account the organization is bound to.

            - `type: optional "aws"`

              default: aws

            - `account_id: string`

            - `signed_principal: string`

              The AWS-signed ARN of the IAM principal that requested the token.

          - `Azure object`

            Asserting party: the Azure subscription the organization is bound to.

            - `type: optional "azure"`

              default: azure

            - `subscription_id: string`

          - `Gcp object`

            Asserting party: the GCP project the organization is bound to.

            - `type: optional "gcp"`

              default: gcp

            - `project_number: string`

          - `Oidc object`

            Asserting party: a customer-registered OIDC federation issuer.

            - `type: optional "oidc"`

              default: oidc

            - `issuer: optional string or null`

              The federation issuer's URL. Null when the presented credential failed verification.

        - `ip_address: optional string or null`

        - `subject: optional string or null`

          The provider's verified identifier for the caller; its form depends on the provider.

        - `user_agent: optional string or null`

      - `AttestedDeviceActor object`

        An attested mobile device authenticated via Apple App Attest.

        - `type: optional "attested_device_actor"`

          default: attested_device_actor

        - `external_client_id: string`

        - `kid_hash: string`

        - `ip_address: optional string or null`

        - `user_agent: optional string or null`

    - `mcp_directory_server_id: string`

      Tagged ID of the MCP directory listing

    - `id: optional string`

      Unique identifier for the activity e.g. 'activity_abcd1234'

    - `created_at: optional string`

      When this activity occurred.

      format: date-time

    - `organization_id: optional string or null`

      Organization ID this activity is associated with

    - `organization_uuid: optional string or null`

      Organization UUID where the activity occurred. Null when the activity is not tied to an organization (for example, login and logout events or calls to the Compliance API).

  - `McpDirectoryServerPublished object`

    The organization published its approved MCP directory listing.

    - `type: optional "mcp_directory_server_published"`

      default: mcp_directory_server_published

    - `actor: APIActor or UserActor or UnauthenticatedUserActor or 9 more`

      - `APIActor object`

        - `type: optional "api_actor"`

          default: api_actor

        - `api_key_id: string`

        - `ip_address: string`

        - `user_agent: string`

      - `UserActor object`

        - `type: optional "user_actor"`

          default: user_actor

        - `email_address: string`

          format: email

        - `ip_address: string`

        - `user_agent: string`

        - `user_id: string`

      - `UnauthenticatedUserActor object`

        - `type: optional "unauthenticated_user_actor"`

          default: unauthenticated_user_actor

        - `ip_address: string`

        - `user_agent: string`

        - `unauthenticated_email_address: optional string or null`

          format: email

      - `AnthropicActor object`

        - `type: optional "anthropic_actor"`

          default: anthropic_actor

        - `email_address: optional string or null`

          format: email

      - `SystemActor object`

        Automated background processing performed by Anthropic systems, acting
        without a user or customer credential.

        - `type: optional "system_actor"`

          default: system_actor

        - `service: optional string or null`

          Name of the automated process that performed the action, when known.

      - `AgentActor object`

        An agent acting under its own identity rather than a user's.

        - `type: optional "agent_actor"`

          default: agent_actor

        - `agent_id: string`

          The agent's ID, such as "cagt_01HX...".

      - `AdminAPIKeyActor object`

        - `type: optional "admin_api_key_actor"`

          default: admin_api_key_actor

        - `admin_api_key_id: string`

        - `ip_address: string`

        - `user_agent: string`

      - `ServiceAccountActor object`

        - `type: optional "service_account_actor"`

          default: service_account_actor

        - `ip_address: string`

        - `service_account_id: string`

        - `user_agent: string`

      - `ScimDirectorySyncActor object`

        - `type: optional "scim_directory_sync_actor"`

          default: scim_directory_sync_actor

        - `directory_id: string`

        - `workos_event_id: string`

        - `idp_connection_type: optional string or null`

      - `FederatedIdentityActor object`

        A federated external workload authenticated via a verified OIDC token.

        Carries the verified issuer, subject, and audience claims from the
        presented JWT.

        - `type: optional "federated_identity_actor"`

          default: federated_identity_actor

        - `issuer: string`

        - `subject: string`

        - `audience: optional array of string`

        - `ip_address: optional string or null`

        - `user_agent: optional string or null`

      - `FederatedActor object`

        An external identity asserted by a trusted provider — a cloud-provider
        gateway or a customer-registered federation issuer — acting without an
        Anthropic-provisioned account or service account.

        - `type: optional "federated_actor"`

          default: federated_actor

        - `provider: Aws or Azure or Gcp or Oidc`

          - `Aws object`

            Asserting party: the AWS account the organization is bound to.

            - `type: optional "aws"`

              default: aws

            - `account_id: string`

            - `signed_principal: string`

              The AWS-signed ARN of the IAM principal that requested the token.

          - `Azure object`

            Asserting party: the Azure subscription the organization is bound to.

            - `type: optional "azure"`

              default: azure

            - `subscription_id: string`

          - `Gcp object`

            Asserting party: the GCP project the organization is bound to.

            - `type: optional "gcp"`

              default: gcp

            - `project_number: string`

          - `Oidc object`

            Asserting party: a customer-registered OIDC federation issuer.

            - `type: optional "oidc"`

              default: oidc

            - `issuer: optional string or null`

              The federation issuer's URL. Null when the presented credential failed verification.

        - `ip_address: optional string or null`

        - `subject: optional string or null`

          The provider's verified identifier for the caller; its form depends on the provider.

        - `user_agent: optional string or null`

      - `AttestedDeviceActor object`

        An attested mobile device authenticated via Apple App Attest.

        - `type: optional "attested_device_actor"`

          default: attested_device_actor

        - `external_client_id: string`

        - `kid_hash: string`

        - `ip_address: optional string or null`

        - `user_agent: optional string or null`

    - `mcp_directory_server_id: string`

      Tagged ID of the MCP directory listing

    - `mcp_directory_server_name: string`

      Display name of the MCP directory listing

    - `id: optional string`

      Unique identifier for the activity e.g. 'activity_abcd1234'

    - `created_at: optional string`

      When this activity occurred.

      format: date-time

    - `organization_id: optional string or null`

      Organization ID this activity is associated with

    - `organization_uuid: optional string or null`

      Organization UUID where the activity occurred. Null when the activity is not tied to an organization (for example, login and logout events or calls to the Compliance API).

  - `McpDirectoryServerUpdated object`

    The organization changed its MCP directory listing.

    - `type: optional "mcp_directory_server_updated"`

      default: mcp_directory_server_updated

    - `action: "credential_cleared" or "credential_rotated" or "credential_set" or 4 more`

      What changed (values may be added over time): `edited` (the listing, or the information kept for its review, was saved; most edits to a published listing then wait for review), `submitted` (a draft listing was sent for review), `pending_edit_discarded` (an edit that was not yet published was discarded), `credential_set` (a sign-in credential was stored for the listing), `credential_rotated` (a stored credential was replaced) or `credential_cleared` (a stored credential was removed). When it isn't known what was stored before, `credential_set` can also mean a client ID that was already there, `credential_rotated` a credential stored for the first time, and `credential_cleared` a removal of something that wasn't there.

      - `"credential_cleared"`

      - `"credential_rotated"`

      - `"credential_set"`

      - `"edited"`

      - `"pending_edit_discarded"`

      - `"submitted"`

      - `"unspecified"`

    - `actor: APIActor or UserActor or UnauthenticatedUserActor or 9 more`

      - `APIActor object`

        - `type: optional "api_actor"`

          default: api_actor

        - `api_key_id: string`

        - `ip_address: string`

        - `user_agent: string`

      - `UserActor object`

        - `type: optional "user_actor"`

          default: user_actor

        - `email_address: string`

          format: email

        - `ip_address: string`

        - `user_agent: string`

        - `user_id: string`

      - `UnauthenticatedUserActor object`

        - `type: optional "unauthenticated_user_actor"`

          default: unauthenticated_user_actor

        - `ip_address: string`

        - `user_agent: string`

        - `unauthenticated_email_address: optional string or null`

          format: email

      - `AnthropicActor object`

        - `type: optional "anthropic_actor"`

          default: anthropic_actor

        - `email_address: optional string or null`

          format: email

      - `SystemActor object`

        Automated background processing performed by Anthropic systems, acting
        without a user or customer credential.

        - `type: optional "system_actor"`

          default: system_actor

        - `service: optional string or null`

          Name of the automated process that performed the action, when known.

      - `AgentActor object`

        An agent acting under its own identity rather than a user's.

        - `type: optional "agent_actor"`

          default: agent_actor

        - `agent_id: string`

          The agent's ID, such as "cagt_01HX...".

      - `AdminAPIKeyActor object`

        - `type: optional "admin_api_key_actor"`

          default: admin_api_key_actor

        - `admin_api_key_id: string`

        - `ip_address: string`

        - `user_agent: string`

      - `ServiceAccountActor object`

        - `type: optional "service_account_actor"`

          default: service_account_actor

        - `ip_address: string`

        - `service_account_id: string`

        - `user_agent: string`

      - `ScimDirectorySyncActor object`

        - `type: optional "scim_directory_sync_actor"`

          default: scim_directory_sync_actor

        - `directory_id: string`

        - `workos_event_id: string`

        - `idp_connection_type: optional string or null`

      - `FederatedIdentityActor object`

        A federated external workload authenticated via a verified OIDC token.

        Carries the verified issuer, subject, and audience claims from the
        presented JWT.

        - `type: optional "federated_identity_actor"`

          default: federated_identity_actor

        - `issuer: string`

        - `subject: string`

        - `audience: optional array of string`

        - `ip_address: optional string or null`

        - `user_agent: optional string or null`

      - `FederatedActor object`

        An external identity asserted by a trusted provider — a cloud-provider
        gateway or a customer-registered federation issuer — acting without an
        Anthropic-provisioned account or service account.

        - `type: optional "federated_actor"`

          default: federated_actor

        - `provider: Aws or Azure or Gcp or Oidc`

          - `Aws object`

            Asserting party: the AWS account the organization is bound to.

            - `type: optional "aws"`

              default: aws

            - `account_id: string`

            - `signed_principal: string`

              The AWS-signed ARN of the IAM principal that requested the token.

          - `Azure object`

            Asserting party: the Azure subscription the organization is bound to.

            - `type: optional "azure"`

              default: azure

            - `subscription_id: string`

          - `Gcp object`

            Asserting party: the GCP project the organization is bound to.

            - `type: optional "gcp"`

              default: gcp

            - `project_number: string`

          - `Oidc object`

            Asserting party: a customer-registered OIDC federation issuer.

            - `type: optional "oidc"`

              default: oidc

            - `issuer: optional string or null`

              The federation issuer's URL. Null when the presented credential failed verification.

        - `ip_address: optional string or null`

        - `subject: optional string or null`

          The provider's verified identifier for the caller; its form depends on the provider.

        - `user_agent: optional string or null`

      - `AttestedDeviceActor object`

        An attested mobile device authenticated via Apple App Attest.

        - `type: optional "attested_device_actor"`

          default: attested_device_actor

        - `external_client_id: string`

        - `kid_hash: string`

        - `ip_address: optional string or null`

        - `user_agent: optional string or null`

    - `mcp_directory_server_id: string`

      Tagged ID of the MCP directory listing

    - `id: optional string`

      Unique identifier for the activity e.g. 'activity_abcd1234'

    - `created_at: optional string`

      When this activity occurred.

      format: date-time

    - `credential_types: optional array of "client_id" or "client_secret" or "header" or "unspecified"`

      For a credential action, the kinds of credential that changed. Values, client IDs and header names aren't recorded.

      - `"client_id"`

      - `"client_secret"`

      - `"header"`

      - `"unspecified"`

    - `organization_id: optional string or null`

      Organization ID this activity is associated with

    - `organization_uuid: optional string or null`

      Organization UUID where the activity occurred. Null when the activity is not tied to an organization (for example, login and logout events or calls to the Compliance API).

  - `McpServerCreated object`

    An MCP server was added to the organization.

    - `type: optional "mcp_server_created"`

      default: mcp_server_created

    - `actor: APIActor or UserActor or UnauthenticatedUserActor or 9 more`

      - `APIActor object`

        - `type: optional "api_actor"`

          default: api_actor

        - `api_key_id: string`

        - `ip_address: string`

        - `user_agent: string`

      - `UserActor object`

        - `type: optional "user_actor"`

          default: user_actor

        - `email_address: string`

          format: email

        - `ip_address: string`

        - `user_agent: string`

        - `user_id: string`

      - `UnauthenticatedUserActor object`

        - `type: optional "unauthenticated_user_actor"`

          default: unauthenticated_user_actor

        - `ip_address: string`

        - `user_agent: string`

        - `unauthenticated_email_address: optional string or null`

          format: email

      - `AnthropicActor object`

        - `type: optional "anthropic_actor"`

          default: anthropic_actor

        - `email_address: optional string or null`

          format: email

      - `SystemActor object`

        Automated background processing performed by Anthropic systems, acting
        without a user or customer credential.

        - `type: optional "system_actor"`

          default: system_actor

        - `service: optional string or null`

          Name of the automated process that performed the action, when known.

      - `AgentActor object`

        An agent acting under its own identity rather than a user's.

        - `type: optional "agent_actor"`

          default: agent_actor

        - `agent_id: string`

          The agent's ID, such as "cagt_01HX...".

      - `AdminAPIKeyActor object`

        - `type: optional "admin_api_key_actor"`

          default: admin_api_key_actor

        - `admin_api_key_id: string`

        - `ip_address: string`

        - `user_agent: string`

      - `ServiceAccountActor object`

        - `type: optional "service_account_actor"`

          default: service_account_actor

        - `ip_address: string`

        - `service_account_id: string`

        - `user_agent: string`

      - `ScimDirectorySyncActor object`

        - `type: optional "scim_directory_sync_actor"`

          default: scim_directory_sync_actor

        - `directory_id: string`

        - `workos_event_id: string`

        - `idp_connection_type: optional string or null`

      - `FederatedIdentityActor object`

        A federated external workload authenticated via a verified OIDC token.

        Carries the verified issuer, subject, and audience claims from the
        presented JWT.

        - `type: optional "federated_identity_actor"`

          default: federated_identity_actor

        - `issuer: string`

        - `subject: string`

        - `audience: optional array of string`

        - `ip_address: optional string or null`

        - `user_agent: optional string or null`

      - `FederatedActor object`

        An external identity asserted by a trusted provider — a cloud-provider
        gateway or a customer-registered federation issuer — acting without an
        Anthropic-provisioned account or service account.

        - `type: optional "federated_actor"`

          default: federated_actor

        - `provider: Aws or Azure or Gcp or Oidc`

          - `Aws object`

            Asserting party: the AWS account the organization is bound to.

            - `type: optional "aws"`

              default: aws

            - `account_id: string`

            - `signed_principal: string`

              The AWS-signed ARN of the IAM principal that requested the token.

          - `Azure object`

            Asserting party: the Azure subscription the organization is bound to.

            - `type: optional "azure"`

              default: azure

            - `subscription_id: string`

          - `Gcp object`

            Asserting party: the GCP project the organization is bound to.

            - `type: optional "gcp"`

              default: gcp

            - `project_number: string`

          - `Oidc object`

            Asserting party: a customer-registered OIDC federation issuer.

            - `type: optional "oidc"`

              default: oidc

            - `issuer: optional string or null`

              The federation issuer's URL. Null when the presented credential failed verification.

        - `ip_address: optional string or null`

        - `subject: optional string or null`

          The provider's verified identifier for the caller; its form depends on the provider.

        - `user_agent: optional string or null`

      - `AttestedDeviceActor object`

        An attested mobile device authenticated via Apple App Attest.

        - `type: optional "attested_device_actor"`

          default: attested_device_actor

        - `external_client_id: string`

        - `kid_hash: string`

        - `ip_address: optional string or null`

        - `user_agent: optional string or null`

    - `mcp_server_id: string`

      Tagged ID of the MCP server

    - `mcp_server_name: string`

      Display name of the MCP server

    - `id: optional string`

      Unique identifier for the activity e.g. 'activity_abcd1234'

    - `attestations: optional array of object`

      Legal attestations given with this change, such as "safe_for_phi"; empty when the request carried none.

      - `type: string`

        Attestation type, such as "safe_for_phi" (acceptance of the HIPAA notice shown for the change).

      - `content_hash: string`

        Digest of the legal text that was accepted, identifying its version, as the actor's client reported it (not verified against a known document).

    - `auth_method_type: optional "no_auth" or "oauth" or "static_headers" or "unspecified" or null`

      How the connector authenticates, when the request declared it. Absent otherwise.

      - `"no_auth"`

      - `"oauth"`

      - `"static_headers"`

      - `"unspecified"`

    - `created_at: optional string`

      When this activity occurred.

      format: date-time

    - `header_count: optional number or null`

      How many request headers the request declared, when it declared an auth method or no auth. Absent otherwise.

    - `organization_id: optional string or null`

      Organization ID this activity is associated with

    - `organization_uuid: optional string or null`

      Organization UUID where the activity occurred. Null when the activity is not tied to an organization (for example, login and logout events or calls to the Compliance API).

  - `McpServerDeleted object`

    An MCP server was removed from the organization.

    - `type: optional "mcp_server_deleted"`

      default: mcp_server_deleted

    - `actor: APIActor or UserActor or UnauthenticatedUserActor or 9 more`

      - `APIActor object`

        - `type: optional "api_actor"`

          default: api_actor

        - `api_key_id: string`

        - `ip_address: string`

        - `user_agent: string`

      - `UserActor object`

        - `type: optional "user_actor"`

          default: user_actor

        - `email_address: string`

          format: email

        - `ip_address: string`

        - `user_agent: string`

        - `user_id: string`

      - `UnauthenticatedUserActor object`

        - `type: optional "unauthenticated_user_actor"`

          default: unauthenticated_user_actor

        - `ip_address: string`

        - `user_agent: string`

        - `unauthenticated_email_address: optional string or null`

          format: email

      - `AnthropicActor object`

        - `type: optional "anthropic_actor"`

          default: anthropic_actor

        - `email_address: optional string or null`

          format: email

      - `SystemActor object`

        Automated background processing performed by Anthropic systems, acting
        without a user or customer credential.

        - `type: optional "system_actor"`

          default: system_actor

        - `service: optional string or null`

          Name of the automated process that performed the action, when known.

      - `AgentActor object`

        An agent acting under its own identity rather than a user's.

        - `type: optional "agent_actor"`

          default: agent_actor

        - `agent_id: string`

          The agent's ID, such as "cagt_01HX...".

      - `AdminAPIKeyActor object`

        - `type: optional "admin_api_key_actor"`

          default: admin_api_key_actor

        - `admin_api_key_id: string`

        - `ip_address: string`

        - `user_agent: string`

      - `ServiceAccountActor object`

        - `type: optional "service_account_actor"`

          default: service_account_actor

        - `ip_address: string`

        - `service_account_id: string`

        - `user_agent: string`

      - `ScimDirectorySyncActor object`

        - `type: optional "scim_directory_sync_actor"`

          default: scim_directory_sync_actor

        - `directory_id: string`

        - `workos_event_id: string`

        - `idp_connection_type: optional string or null`

      - `FederatedIdentityActor object`

        A federated external workload authenticated via a verified OIDC token.

        Carries the verified issuer, subject, and audience claims from the
        presented JWT.

        - `type: optional "federated_identity_actor"`

          default: federated_identity_actor

        - `issuer: string`

        - `subject: string`

        - `audience: optional array of string`

        - `ip_address: optional string or null`

        - `user_agent: optional string or null`

      - `FederatedActor object`

        An external identity asserted by a trusted provider — a cloud-provider
        gateway or a customer-registered federation issuer — acting without an
        Anthropic-provisioned account or service account.

        - `type: optional "federated_actor"`

          default: federated_actor

        - `provider: Aws or Azure or Gcp or Oidc`

          - `Aws object`

            Asserting party: the AWS account the organization is bound to.

            - `type: optional "aws"`

              default: aws

            - `account_id: string`

            - `signed_principal: string`

              The AWS-signed ARN of the IAM principal that requested the token.

          - `Azure object`

            Asserting party: the Azure subscription the organization is bound to.

            - `type: optional "azure"`

              default: azure

            - `subscription_id: string`

          - `Gcp object`

            Asserting party: the GCP project the organization is bound to.

            - `type: optional "gcp"`

              default: gcp

            - `project_number: string`

          - `Oidc object`

            Asserting party: a customer-registered OIDC federation issuer.

            - `type: optional "oidc"`

              default: oidc

            - `issuer: optional string or null`

              The federation issuer's URL. Null when the presented credential failed verification.

        - `ip_address: optional string or null`

        - `subject: optional string or null`

          The provider's verified identifier for the caller; its form depends on the provider.

        - `user_agent: optional string or null`

      - `AttestedDeviceActor object`

        An attested mobile device authenticated via Apple App Attest.

        - `type: optional "attested_device_actor"`

          default: attested_device_actor

        - `external_client_id: string`

        - `kid_hash: string`

        - `ip_address: optional string or null`

        - `user_agent: optional string or null`

    - `mcp_server_id: string`

      Tagged ID of the MCP server

    - `mcp_server_name: string`

      Display name of the MCP server

    - `id: optional string`

      Unique identifier for the activity e.g. 'activity_abcd1234'

    - `created_at: optional string`

      When this activity occurred.

      format: date-time

    - `organization_id: optional string or null`

      Organization ID this activity is associated with

    - `organization_uuid: optional string or null`

      Organization UUID where the activity occurred. Null when the activity is not tied to an organization (for example, login and logout events or calls to the Compliance API).

  - `McpServerManagedAuthIssuerRegistered object`

    An administrator asked an MCP server's authorization server to trust an identity issuer for the organization's enterprise managed authorization (auto-connect); the event is recorded whether the server accepted the request, refused it or gave no clear answer. Most attempts that ended before Claude tried to send the request, for example because the administrator declined at the authorization server's sign-in page, are not recorded, and rarely an attempt that got further may also go unrecorded.

    - `type: optional "mcp_server_managed_auth_issuer_registered"`

      default: mcp_server_managed_auth_issuer_registered

    - `actor: APIActor or UserActor or UnauthenticatedUserActor or 9 more`

      - `APIActor object`

        - `type: optional "api_actor"`

          default: api_actor

        - `api_key_id: string`

        - `ip_address: string`

        - `user_agent: string`

      - `UserActor object`

        - `type: optional "user_actor"`

          default: user_actor

        - `email_address: string`

          format: email

        - `ip_address: string`

        - `user_agent: string`

        - `user_id: string`

      - `UnauthenticatedUserActor object`

        - `type: optional "unauthenticated_user_actor"`

          default: unauthenticated_user_actor

        - `ip_address: string`

        - `user_agent: string`

        - `unauthenticated_email_address: optional string or null`

          format: email

      - `AnthropicActor object`

        - `type: optional "anthropic_actor"`

          default: anthropic_actor

        - `email_address: optional string or null`

          format: email

      - `SystemActor object`

        Automated background processing performed by Anthropic systems, acting
        without a user or customer credential.

        - `type: optional "system_actor"`

          default: system_actor

        - `service: optional string or null`

          Name of the automated process that performed the action, when known.

      - `AgentActor object`

        An agent acting under its own identity rather than a user's.

        - `type: optional "agent_actor"`

          default: agent_actor

        - `agent_id: string`

          The agent's ID, such as "cagt_01HX...".

      - `AdminAPIKeyActor object`

        - `type: optional "admin_api_key_actor"`

          default: admin_api_key_actor

        - `admin_api_key_id: string`

        - `ip_address: string`

        - `user_agent: string`

      - `ServiceAccountActor object`

        - `type: optional "service_account_actor"`

          default: service_account_actor

        - `ip_address: string`

        - `service_account_id: string`

        - `user_agent: string`

      - `ScimDirectorySyncActor object`

        - `type: optional "scim_directory_sync_actor"`

          default: scim_directory_sync_actor

        - `directory_id: string`

        - `workos_event_id: string`

        - `idp_connection_type: optional string or null`

      - `FederatedIdentityActor object`

        A federated external workload authenticated via a verified OIDC token.

        Carries the verified issuer, subject, and audience claims from the
        presented JWT.

        - `type: optional "federated_identity_actor"`

          default: federated_identity_actor

        - `issuer: string`

        - `subject: string`

        - `audience: optional array of string`

        - `ip_address: optional string or null`

        - `user_agent: optional string or null`

      - `FederatedActor object`

        An external identity asserted by a trusted provider — a cloud-provider
        gateway or a customer-registered federation issuer — acting without an
        Anthropic-provisioned account or service account.

        - `type: optional "federated_actor"`

          default: federated_actor

        - `provider: Aws or Azure or Gcp or Oidc`

          - `Aws object`

            Asserting party: the AWS account the organization is bound to.

            - `type: optional "aws"`

              default: aws

            - `account_id: string`

            - `signed_principal: string`

              The AWS-signed ARN of the IAM principal that requested the token.

          - `Azure object`

            Asserting party: the Azure subscription the organization is bound to.

            - `type: optional "azure"`

              default: azure

            - `subscription_id: string`

          - `Gcp object`

            Asserting party: the GCP project the organization is bound to.

            - `type: optional "gcp"`

              default: gcp

            - `project_number: string`

          - `Oidc object`

            Asserting party: a customer-registered OIDC federation issuer.

            - `type: optional "oidc"`

              default: oidc

            - `issuer: optional string or null`

              The federation issuer's URL. Null when the presented credential failed verification.

        - `ip_address: optional string or null`

        - `subject: optional string or null`

          The provider's verified identifier for the caller; its form depends on the provider.

        - `user_agent: optional string or null`

      - `AttestedDeviceActor object`

        An attested mobile device authenticated via Apple App Attest.

        - `type: optional "attested_device_actor"`

          default: attested_device_actor

        - `external_client_id: string`

        - `kid_hash: string`

        - `ip_address: optional string or null`

        - `user_agent: optional string or null`

    - `managed_auth_mode: string`

      The managed-authorization mode of the request: "claude" (Claude-issued auth, where Claude issues the identity assertions) or "sso" (IdP-managed auth, where the organization's identity provider issues them).

    - `mcp_server_id: string`

      Tagged ID of the MCP server, for example "mcpsrv_01Ab...".

    - `outcome: "refused" or "success" or "unconfirmed" or "unspecified"`

      How the request ended. "success": the authorization server accepted the issuer. "refused": it answered with a refusal. "unconfirmed": no clear answer came back, so the issuer may or may not be trusted; to find out, ask the connected service behind the MCP server. "unspecified" is never emitted.

      - `"refused"`

      - `"success"`

      - `"unconfirmed"`

      - `"unspecified"`

    - `result_code: string`

      A more specific code for how the request ended. With outcome "success": "success". With "refused": "access_denied" or "issuer_in_use" (error codes the authorization server returned: it refused the request as not permitted, or reported that the issuer is already registered) or "authorization_server_rejected" (any other refusal). With "unconfirmed": "authorization_server_unavailable" (it could not be reached, did not answer in time, answered with a server error, or sent an answer too long to read), "authorization_server_redirected" (it answered with a redirect, which is not followed), "authorization_server_invalid_response" (its answer could not be understood) or "internal_error" (an error at Anthropic, so it is not known whether the request was sent). Values may be added over time; treat an unrecognized value according to outcome.

    - `id: optional string`

      Unique identifier for the activity e.g. 'activity_abcd1234'

    - `correlation_id: optional string or null`

      An opaque identifier customers can quote when contacting Anthropic support about this request.

    - `created_at: optional string`

      When this activity occurred.

      format: date-time

    - `identity_assertion_issuer: optional string or null`

      The issuer the authorization server was asked to trust: Claude's issuer for the organization in "claude" mode, or the issuer of the organization's identity provider in "sso" mode. Always present when outcome is "success"; otherwise only when the request may have reached the authorization server.

    - `mcp_server_name: optional string or null`

      The MCP server's display name at the time of the request, when available.

    - `organization_id: optional string or null`

      Organization ID this activity is associated with

    - `organization_uuid: optional string or null`

      Organization UUID where the activity occurred. Null when the activity is not tied to an organization (for example, login and logout events or calls to the Compliance API).

  - `McpServerManagedAuthTokenExchanged object`

    A user attempted to obtain an access token for an MCP server via enterprise managed authorization (auto-connect). This event reports the outcomes of attempted token exchanges. Repeated failures with the same cause may be reported once until the cause changes, and requests refused before a token exchange is attempted are not reported, except the "connector_scope_not_granted" and "identity_assertion_refused" failures described under error_type.

    - `type: optional "mcp_server_managed_auth_token_exchanged"`

      default: mcp_server_managed_auth_token_exchanged

    - `actor: APIActor or UserActor or UnauthenticatedUserActor or 9 more`

      - `APIActor object`

        - `type: optional "api_actor"`

          default: api_actor

        - `api_key_id: string`

        - `ip_address: string`

        - `user_agent: string`

      - `UserActor object`

        - `type: optional "user_actor"`

          default: user_actor

        - `email_address: string`

          format: email

        - `ip_address: string`

        - `user_agent: string`

        - `user_id: string`

      - `UnauthenticatedUserActor object`

        - `type: optional "unauthenticated_user_actor"`

          default: unauthenticated_user_actor

        - `ip_address: string`

        - `user_agent: string`

        - `unauthenticated_email_address: optional string or null`

          format: email

      - `AnthropicActor object`

        - `type: optional "anthropic_actor"`

          default: anthropic_actor

        - `email_address: optional string or null`

          format: email

      - `SystemActor object`

        Automated background processing performed by Anthropic systems, acting
        without a user or customer credential.

        - `type: optional "system_actor"`

          default: system_actor

        - `service: optional string or null`

          Name of the automated process that performed the action, when known.

      - `AgentActor object`

        An agent acting under its own identity rather than a user's.

        - `type: optional "agent_actor"`

          default: agent_actor

        - `agent_id: string`

          The agent's ID, such as "cagt_01HX...".

      - `AdminAPIKeyActor object`

        - `type: optional "admin_api_key_actor"`

          default: admin_api_key_actor

        - `admin_api_key_id: string`

        - `ip_address: string`

        - `user_agent: string`

      - `ServiceAccountActor object`

        - `type: optional "service_account_actor"`

          default: service_account_actor

        - `ip_address: string`

        - `service_account_id: string`

        - `user_agent: string`

      - `ScimDirectorySyncActor object`

        - `type: optional "scim_directory_sync_actor"`

          default: scim_directory_sync_actor

        - `directory_id: string`

        - `workos_event_id: string`

        - `idp_connection_type: optional string or null`

      - `FederatedIdentityActor object`

        A federated external workload authenticated via a verified OIDC token.

        Carries the verified issuer, subject, and audience claims from the
        presented JWT.

        - `type: optional "federated_identity_actor"`

          default: federated_identity_actor

        - `issuer: string`

        - `subject: string`

        - `audience: optional array of string`

        - `ip_address: optional string or null`

        - `user_agent: optional string or null`

      - `FederatedActor object`

        An external identity asserted by a trusted provider — a cloud-provider
        gateway or a customer-registered federation issuer — acting without an
        Anthropic-provisioned account or service account.

        - `type: optional "federated_actor"`

          default: federated_actor

        - `provider: Aws or Azure or Gcp or Oidc`

          - `Aws object`

            Asserting party: the AWS account the organization is bound to.

            - `type: optional "aws"`

              default: aws

            - `account_id: string`

            - `signed_principal: string`

              The AWS-signed ARN of the IAM principal that requested the token.

          - `Azure object`

            Asserting party: the Azure subscription the organization is bound to.

            - `type: optional "azure"`

              default: azure

            - `subscription_id: string`

          - `Gcp object`

            Asserting party: the GCP project the organization is bound to.

            - `type: optional "gcp"`

              default: gcp

            - `project_number: string`

          - `Oidc object`

            Asserting party: a customer-registered OIDC federation issuer.

            - `type: optional "oidc"`

              default: oidc

            - `issuer: optional string or null`

              The federation issuer's URL. Null when the presented credential failed verification.

        - `ip_address: optional string or null`

        - `subject: optional string or null`

          The provider's verified identifier for the caller; its form depends on the provider.

        - `user_agent: optional string or null`

      - `AttestedDeviceActor object`

        An attested mobile device authenticated via Apple App Attest.

        - `type: optional "attested_device_actor"`

          default: attested_device_actor

        - `external_client_id: string`

        - `kid_hash: string`

        - `ip_address: optional string or null`

        - `user_agent: optional string or null`

    - `managed_auth_mode: string`

      The managed-authorization mode used for the exchange: "claude" (Claude-issued auth, where Claude issues the identity assertion) or "sso" (IdP-managed auth, where the organization's identity provider issues it).

    - `mcp_server_id: string`

      The MCP server the exchange was attempted for, e.g. "mcpsrv_01Ab...".

    - `id: optional string`

      Unique identifier for the activity e.g. 'activity_abcd1234'

    - `assertion_jti: optional string or null`

      The JWT ID of the identity assertion presented to the authorization server, when one was issued, for cross-reference with the logs of the identity provider or the authorization server.

    - `authorization_server_issuer: optional string or null`

      The issuer identifier of the authorization server the exchange was attempted against.

    - `correlation_id: optional string or null`

      An opaque identifier customers can quote when contacting Anthropic support about this exchange.

    - `created_at: optional string`

      When this activity occurred.

      format: date-time

    - `error_subtype: optional string or null`

      A more specific classification of the failure, when available. For authorization-server rejections this is the OAuth error code the server returned (for example "invalid_grant"); for identity-provider rejections this is the error code the identity provider returned; for refused identity assertions, which occur with Claude-issued auth unless noted, this is a reason code: "not_org_member" (the user's membership in the organization could not be confirmed), "email_missing" (the user's account has no email address), "email_unsupported" (the user's email address has a non-ASCII character), "audience_not_pinned" (no authorization server is confirmed for the MCP server, for example because its URL was changed; see authorization_server_issuer on mcp_server_managed_auth_updated), "audience_changed" (the authorization server's issuer identifier is no longer the confirmed one), "audience_invalid" (Claude does not issue assertions for that issuer identifier, for example because it is not a plain https URL on a public host name), "audience_anthropic_host" (that issuer identifier is on a host that Anthropic controls) or "connector_on_tunnel" (managed authorization is not available at the MCP server's URL, for example because the server is reached through an MCP tunnel; this can also occur with IdP-managed auth). Values may be added over time; treat an unrecognized value as a generic failure.

    - `error_type: optional string or null`

      A short classification of why the exchange failed, when outcome is "failure". Values include "authorization_server_rejected", "authorization_server_unavailable", "identity_provider_rejected", "sso_session_invalid", "sso_connection_unsupported", "connector_scope_not_granted" and "identity_assertion_refused". The last two are refusals made before a token exchange was attempted: "connector_scope_not_granted" means the organization's role configuration grants no scopes on this connector; "identity_assertion_refused" means no identity assertion could be issued for this user and server (for example, the user's membership in the organization could not be confirmed, or the MCP server's authorization server is not the one an administrator confirmed), and is reported when access the user already had could not be renewed and, depending on the reason, when first connecting; error_subtype names the reason. Values may be added over time; treat an unrecognized value as a generic failure.

    - `mcp_server_name: optional string or null`

      The MCP server's display name at the time of the exchange, when available.

    - `organization_id: optional string or null`

      Organization ID this activity is associated with

    - `organization_uuid: optional string or null`

      Organization UUID where the activity occurred. Null when the activity is not tied to an organization (for example, login and logout events or calls to the Compliance API).

    - `outcome: optional string or null`

      Whether the token exchange succeeded ("success") or was rejected ("failure").

  - `McpServerManagedAuthUpdated object`

    An MCP server's enterprise managed authorization (auto-connect) settings were set, changed, or cleared, including when they were supplied while the server was being added or edited. Fields without a "previous_" prefix describe the settings after the change and are null when the server has no managed authorization settings afterwards; "previous_" fields describe the settings before the change and are null when the server had none before (always the case for a newly added server).

    - `type: optional "mcp_server_managed_auth_updated"`

      default: mcp_server_managed_auth_updated

    - `actor: APIActor or UserActor or UnauthenticatedUserActor or 9 more`

      - `APIActor object`

        - `type: optional "api_actor"`

          default: api_actor

        - `api_key_id: string`

        - `ip_address: string`

        - `user_agent: string`

      - `UserActor object`

        - `type: optional "user_actor"`

          default: user_actor

        - `email_address: string`

          format: email

        - `ip_address: string`

        - `user_agent: string`

        - `user_id: string`

      - `UnauthenticatedUserActor object`

        - `type: optional "unauthenticated_user_actor"`

          default: unauthenticated_user_actor

        - `ip_address: string`

        - `user_agent: string`

        - `unauthenticated_email_address: optional string or null`

          format: email

      - `AnthropicActor object`

        - `type: optional "anthropic_actor"`

          default: anthropic_actor

        - `email_address: optional string or null`

          format: email

      - `SystemActor object`

        Automated background processing performed by Anthropic systems, acting
        without a user or customer credential.

        - `type: optional "system_actor"`

          default: system_actor

        - `service: optional string or null`

          Name of the automated process that performed the action, when known.

      - `AgentActor object`

        An agent acting under its own identity rather than a user's.

        - `type: optional "agent_actor"`

          default: agent_actor

        - `agent_id: string`

          The agent's ID, such as "cagt_01HX...".

      - `AdminAPIKeyActor object`

        - `type: optional "admin_api_key_actor"`

          default: admin_api_key_actor

        - `admin_api_key_id: string`

        - `ip_address: string`

        - `user_agent: string`

      - `ServiceAccountActor object`

        - `type: optional "service_account_actor"`

          default: service_account_actor

        - `ip_address: string`

        - `service_account_id: string`

        - `user_agent: string`

      - `ScimDirectorySyncActor object`

        - `type: optional "scim_directory_sync_actor"`

          default: scim_directory_sync_actor

        - `directory_id: string`

        - `workos_event_id: string`

        - `idp_connection_type: optional string or null`

      - `FederatedIdentityActor object`

        A federated external workload authenticated via a verified OIDC token.

        Carries the verified issuer, subject, and audience claims from the
        presented JWT.

        - `type: optional "federated_identity_actor"`

          default: federated_identity_actor

        - `issuer: string`

        - `subject: string`

        - `audience: optional array of string`

        - `ip_address: optional string or null`

        - `user_agent: optional string or null`

      - `FederatedActor object`

        An external identity asserted by a trusted provider — a cloud-provider
        gateway or a customer-registered federation issuer — acting without an
        Anthropic-provisioned account or service account.

        - `type: optional "federated_actor"`

          default: federated_actor

        - `provider: Aws or Azure or Gcp or Oidc`

          - `Aws object`

            Asserting party: the AWS account the organization is bound to.

            - `type: optional "aws"`

              default: aws

            - `account_id: string`

            - `signed_principal: string`

              The AWS-signed ARN of the IAM principal that requested the token.

          - `Azure object`

            Asserting party: the Azure subscription the organization is bound to.

            - `type: optional "azure"`

              default: azure

            - `subscription_id: string`

          - `Gcp object`

            Asserting party: the GCP project the organization is bound to.

            - `type: optional "gcp"`

              default: gcp

            - `project_number: string`

          - `Oidc object`

            Asserting party: a customer-registered OIDC federation issuer.

            - `type: optional "oidc"`

              default: oidc

            - `issuer: optional string or null`

              The federation issuer's URL. Null when the presented credential failed verification.

        - `ip_address: optional string or null`

        - `subject: optional string or null`

          The provider's verified identifier for the caller; its form depends on the provider.

        - `user_agent: optional string or null`

      - `AttestedDeviceActor object`

        An attested mobile device authenticated via Apple App Attest.

        - `type: optional "attested_device_actor"`

          default: attested_device_actor

        - `external_client_id: string`

        - `kid_hash: string`

        - `ip_address: optional string or null`

        - `user_agent: optional string or null`

    - `mcp_server_id: string`

      Tagged ID of the MCP server

    - `mcp_server_name: string`

      Display name of the MCP server

    - `id: optional string`

      Unique identifier for the activity e.g. 'activity_abcd1234'

    - `allowed_scopes: optional string or null`

      The OAuth scopes managed authorization may request for the server after the change, as a space-delimited list. Null when no scope restriction is configured (or the server has no managed authorization settings); an empty string when the restriction permits no scopes.

    - `authorization_server_issuer: optional string or null`

      The issuer identifier of the authorization server an administrator has confirmed for the server's managed authorization, after the change. Used with Claude-issued auth (managed_auth_mode "claude"), where identity assertions for the server are issued only to this authorization server. Null when none is confirmed: always in other modes, and with Claude-issued auth, for example, after the server's URL changes, until an administrator confirms one again.

    - `built_in_roles_included: optional boolean or null`

      Whether, after the change, managed authorization extends to members who hold one of the organization's built-in roles (such as User, Admin, or Owner) rather than a custom role, in addition to members whose custom role grants it. This describes whom managed authorization reaches and is reported on every change, independent of how built-in role access is configured.

    - `created_at: optional string`

      When this activity occurred.

      format: date-time

    - `individual_auth_enabled: optional boolean or null`

      Whether members may authorize the server individually, through their own sign-in and consent, after the change.

    - `managed_auth_enabled: optional boolean or null`

      Whether managed authorization is enabled for the server after the change, so that members whose role permits it are authorized with an identity assertion issued on their behalf; managed_auth_mode says who issues it.

    - `managed_auth_mode: optional string or null`

      The managed-authorization mode after the change: who issues the identity assertion presented on members' behalf. "claude" (Claude-issued auth) means Claude; "sso" (IdP-managed auth) means the organization's identity provider. Recorded whenever managed authorization settings exist, whether or not managed authorization is enabled; null when the server has no managed authorization settings after the change.

    - `mcp_server_url: optional string or null`

      Origin (scheme, host and port, the default port omitted) of the MCP server at the time of the change; the path is never included. Null when not available, and on activities recorded before this field was limited to the origin.

    - `organization_id: optional string or null`

      Organization ID this activity is associated with

    - `organization_uuid: optional string or null`

      Organization UUID where the activity occurred. Null when the activity is not tied to an organization (for example, login and logout events or calls to the Compliance API).

    - `partner_tenant_id: optional string or null`

      The organization's tenant ID at the connected service behind the MCP server, as set by an administrator in the Tenant ID field of the server's managed authorization setup, after the change. Used with Claude-issued auth (managed_auth_mode "claude"), where it is included in identity assertions so the connected service can route them to the organization's tenant. Null when none is set, which is always the case in other modes.

    - `previous_allowed_scopes: optional string or null`

      The OAuth scope restriction before the change, as a space-delimited list; null when no scope restriction was configured.

    - `previous_authorization_server_issuer: optional string or null`

      The confirmed authorization server issuer before the change; null when none was confirmed.

    - `previous_built_in_roles_included: optional boolean or null`

      Whether managed authorization extended to members holding one of the organization's built-in roles before the change.

    - `previous_individual_auth_enabled: optional boolean or null`

      Whether members could authorize the server individually before the change.

    - `previous_managed_auth_enabled: optional boolean or null`

      Whether managed authorization was enabled for the server before the change.

    - `previous_partner_tenant_id: optional string or null`

      The tenant ID at the connected service before the change; null when none was set.

  - `McpServerUpdated object`

    An MCP server's configuration was updated.

    - `type: optional "mcp_server_updated"`

      default: mcp_server_updated

    - `actor: APIActor or UserActor or UnauthenticatedUserActor or 9 more`

      - `APIActor object`

        - `type: optional "api_actor"`

          default: api_actor

        - `api_key_id: string`

        - `ip_address: string`

        - `user_agent: string`

      - `UserActor object`

        - `type: optional "user_actor"`

          default: user_actor

        - `email_address: string`

          format: email

        - `ip_address: string`

        - `user_agent: string`

        - `user_id: string`

      - `UnauthenticatedUserActor object`

        - `type: optional "unauthenticated_user_actor"`

          default: unauthenticated_user_actor

        - `ip_address: string`

        - `user_agent: string`

        - `unauthenticated_email_address: optional string or null`

          format: email

      - `AnthropicActor object`

        - `type: optional "anthropic_actor"`

          default: anthropic_actor

        - `email_address: optional string or null`

          format: email

      - `SystemActor object`

        Automated background processing performed by Anthropic systems, acting
        without a user or customer credential.

        - `type: optional "system_actor"`

          default: system_actor

        - `service: optional string or null`

          Name of the automated process that performed the action, when known.

      - `AgentActor object`

        An agent acting under its own identity rather than a user's.

        - `type: optional "agent_actor"`

          default: agent_actor

        - `agent_id: string`

          The agent's ID, such as "cagt_01HX...".

      - `AdminAPIKeyActor object`

        - `type: optional "admin_api_key_actor"`

          default: admin_api_key_actor

        - `admin_api_key_id: string`

        - `ip_address: string`

        - `user_agent: string`

      - `ServiceAccountActor object`

        - `type: optional "service_account_actor"`

          default: service_account_actor

        - `ip_address: string`

        - `service_account_id: string`

        - `user_agent: string`

      - `ScimDirectorySyncActor object`

        - `type: optional "scim_directory_sync_actor"`

          default: scim_directory_sync_actor

        - `directory_id: string`

        - `workos_event_id: string`

        - `idp_connection_type: optional string or null`

      - `FederatedIdentityActor object`

        A federated external workload authenticated via a verified OIDC token.

        Carries the verified issuer, subject, and audience claims from the
        presented JWT.

        - `type: optional "federated_identity_actor"`

          default: federated_identity_actor

        - `issuer: string`

        - `subject: string`

        - `audience: optional array of string`

        - `ip_address: optional string or null`

        - `user_agent: optional string or null`

      - `FederatedActor object`

        An external identity asserted by a trusted provider — a cloud-provider
        gateway or a customer-registered federation issuer — acting without an
        Anthropic-provisioned account or service account.

        - `type: optional "federated_actor"`

          default: federated_actor

        - `provider: Aws or Azure or Gcp or Oidc`

          - `Aws object`

            Asserting party: the AWS account the organization is bound to.

            - `type: optional "aws"`

              default: aws

            - `account_id: string`

            - `signed_principal: string`

              The AWS-signed ARN of the IAM principal that requested the token.

          - `Azure object`

            Asserting party: the Azure subscription the organization is bound to.

            - `type: optional "azure"`

              default: azure

            - `subscription_id: string`

          - `Gcp object`

            Asserting party: the GCP project the organization is bound to.

            - `type: optional "gcp"`

              default: gcp

            - `project_number: string`

          - `Oidc object`

            Asserting party: a customer-registered OIDC federation issuer.

            - `type: optional "oidc"`

              default: oidc

            - `issuer: optional string or null`

              The federation issuer's URL. Null when the presented credential failed verification.

        - `ip_address: optional string or null`

        - `subject: optional string or null`

          The provider's verified identifier for the caller; its form depends on the provider.

        - `user_agent: optional string or null`

      - `AttestedDeviceActor object`

        An attested mobile device authenticated via Apple App Attest.

        - `type: optional "attested_device_actor"`

          default: attested_device_actor

        - `external_client_id: string`

        - `kid_hash: string`

        - `ip_address: optional string or null`

        - `user_agent: optional string or null`

    - `mcp_server_id: string`

      Tagged ID of the MCP server

    - `mcp_server_name: string`

      Display name of the MCP server

    - `id: optional string`

      Unique identifier for the activity e.g. 'activity_abcd1234'

    - `attestations: optional array of object`

      Legal attestations given with this change, such as "safe_for_phi"; empty when the request carried none.

      - `type: string`

        Attestation type, such as "safe_for_phi" (acceptance of the HIPAA notice shown for the change).

      - `content_hash: string`

        Digest of the legal text that was accepted, identifying its version, as the actor's client reported it (not verified against a known document).

    - `created_at: optional string`

      When this activity occurred.

      format: date-time

    - `organization_id: optional string or null`

      Organization ID this activity is associated with

    - `organization_uuid: optional string or null`

      Organization UUID where the activity occurred. Null when the activity is not tied to an organization (for example, login and logout events or calls to the Compliance API).

  - `McpToolPolicyUpdated object`

    The permission restriction for an MCP tool was set or cleared.

    - `type: optional "mcp_tool_policy_updated"`

      default: mcp_tool_policy_updated

    - `actor: APIActor or UserActor or UnauthenticatedUserActor or 9 more`

      - `APIActor object`

        - `type: optional "api_actor"`

          default: api_actor

        - `api_key_id: string`

        - `ip_address: string`

        - `user_agent: string`

      - `UserActor object`

        - `type: optional "user_actor"`

          default: user_actor

        - `email_address: string`

          format: email

        - `ip_address: string`

        - `user_agent: string`

        - `user_id: string`

      - `UnauthenticatedUserActor object`

        - `type: optional "unauthenticated_user_actor"`

          default: unauthenticated_user_actor

        - `ip_address: string`

        - `user_agent: string`

        - `unauthenticated_email_address: optional string or null`

          format: email

      - `AnthropicActor object`

        - `type: optional "anthropic_actor"`

          default: anthropic_actor

        - `email_address: optional string or null`

          format: email

      - `SystemActor object`

        Automated background processing performed by Anthropic systems, acting
        without a user or customer credential.

        - `type: optional "system_actor"`

          default: system_actor

        - `service: optional string or null`

          Name of the automated process that performed the action, when known.

      - `AgentActor object`

        An agent acting under its own identity rather than a user's.

        - `type: optional "agent_actor"`

          default: agent_actor

        - `agent_id: string`

          The agent's ID, such as "cagt_01HX...".

      - `AdminAPIKeyActor object`

        - `type: optional "admin_api_key_actor"`

          default: admin_api_key_actor

        - `admin_api_key_id: string`

        - `ip_address: string`

        - `user_agent: string`

      - `ServiceAccountActor object`

        - `type: optional "service_account_actor"`

          default: service_account_actor

        - `ip_address: string`

        - `service_account_id: string`

        - `user_agent: string`

      - `ScimDirectorySyncActor object`

        - `type: optional "scim_directory_sync_actor"`

          default: scim_directory_sync_actor

        - `directory_id: string`

        - `workos_event_id: string`

        - `idp_connection_type: optional string or null`

      - `FederatedIdentityActor object`

        A federated external workload authenticated via a verified OIDC token.

        Carries the verified issuer, subject, and audience claims from the
        presented JWT.

        - `type: optional "federated_identity_actor"`

          default: federated_identity_actor

        - `issuer: string`

        - `subject: string`

        - `audience: optional array of string`

        - `ip_address: optional string or null`

        - `user_agent: optional string or null`

      - `FederatedActor object`

        An external identity asserted by a trusted provider — a cloud-provider
        gateway or a customer-registered federation issuer — acting without an
        Anthropic-provisioned account or service account.

        - `type: optional "federated_actor"`

          default: federated_actor

        - `provider: Aws or Azure or Gcp or Oidc`

          - `Aws object`

            Asserting party: the AWS account the organization is bound to.

            - `type: optional "aws"`

              default: aws

            - `account_id: string`

            - `signed_principal: string`

              The AWS-signed ARN of the IAM principal that requested the token.

          - `Azure object`

            Asserting party: the Azure subscription the organization is bound to.

            - `type: optional "azure"`

              default: azure

            - `subscription_id: string`

          - `Gcp object`

            Asserting party: the GCP project the organization is bound to.

            - `type: optional "gcp"`

              default: gcp

            - `project_number: string`

          - `Oidc object`

            Asserting party: a customer-registered OIDC federation issuer.

            - `type: optional "oidc"`

              default: oidc

            - `issuer: optional string or null`

              The federation issuer's URL. Null when the presented credential failed verification.

        - `ip_address: optional string or null`

        - `subject: optional string or null`

          The provider's verified identifier for the caller; its form depends on the provider.

        - `user_agent: optional string or null`

      - `AttestedDeviceActor object`

        An attested mobile device authenticated via Apple App Attest.

        - `type: optional "attested_device_actor"`

          default: attested_device_actor

        - `external_client_id: string`

        - `kid_hash: string`

        - `ip_address: optional string or null`

        - `user_agent: optional string or null`

    - `mcp_server_id: string`

      Tagged ID of the MCP server

    - `mcp_server_name: string`

      Display name of the MCP server

    - `tool_name: string`

      Tool name (or '*' for the MCP-server-wide default)

    - `id: optional string`

      Unique identifier for the activity e.g. 'activity_abcd1234'

    - `action: optional "reenabled" or "unspecified" or null`

      "reenabled" when the change lifted the organization-wide block on the server (the block a HIPAA configuration places); unset for any other restriction change.

      - `"reenabled"`

      - `"unspecified"`

    - `attestations: optional array of object`

      Legal attestations given with this change, such as "safe_for_phi"; empty when the request carried none (a server that already carries one is not asked again).

      - `type: string`

        Attestation type, such as "safe_for_phi" (acceptance of the HIPAA notice shown for the change).

      - `content_hash: string`

        Digest of the legal text that was accepted, identifying its version, as the actor's client reported it (not verified against a known document).

    - `created_at: optional string`

      When this activity occurred.

      format: date-time

    - `max_permission: optional string or null`

      New max_permission value ('allow' | 'ask' | 'blocked'), or null when cleared

    - `organization_id: optional string or null`

      Organization ID this activity is associated with

    - `organization_uuid: optional string or null`

      Organization UUID where the activity occurred. Null when the activity is not tied to an organization (for example, login and logout events or calls to the Compliance API).

  - `MeetingAssistantAccessFailed object`

    A request to start or stop the Claude Meetings assistant was refused.

    - `type: optional "meeting_assistant_access_failed"`

      default: meeting_assistant_access_failed

    - `actor: APIActor or UserActor or UnauthenticatedUserActor or 9 more`

      - `APIActor object`

        - `type: optional "api_actor"`

          default: api_actor

        - `api_key_id: string`

        - `ip_address: string`

        - `user_agent: string`

      - `UserActor object`

        - `type: optional "user_actor"`

          default: user_actor

        - `email_address: string`

          format: email

        - `ip_address: string`

        - `user_agent: string`

        - `user_id: string`

      - `UnauthenticatedUserActor object`

        - `type: optional "unauthenticated_user_actor"`

          default: unauthenticated_user_actor

        - `ip_address: string`

        - `user_agent: string`

        - `unauthenticated_email_address: optional string or null`

          format: email

      - `AnthropicActor object`

        - `type: optional "anthropic_actor"`

          default: anthropic_actor

        - `email_address: optional string or null`

          format: email

      - `SystemActor object`

        Automated background processing performed by Anthropic systems, acting
        without a user or customer credential.

        - `type: optional "system_actor"`

          default: system_actor

        - `service: optional string or null`

          Name of the automated process that performed the action, when known.

      - `AgentActor object`

        An agent acting under its own identity rather than a user's.

        - `type: optional "agent_actor"`

          default: agent_actor

        - `agent_id: string`

          The agent's ID, such as "cagt_01HX...".

      - `AdminAPIKeyActor object`

        - `type: optional "admin_api_key_actor"`

          default: admin_api_key_actor

        - `admin_api_key_id: string`

        - `ip_address: string`

        - `user_agent: string`

      - `ServiceAccountActor object`

        - `type: optional "service_account_actor"`

          default: service_account_actor

        - `ip_address: string`

        - `service_account_id: string`

        - `user_agent: string`

      - `ScimDirectorySyncActor object`

        - `type: optional "scim_directory_sync_actor"`

          default: scim_directory_sync_actor

        - `directory_id: string`

        - `workos_event_id: string`

        - `idp_connection_type: optional string or null`

      - `FederatedIdentityActor object`

        A federated external workload authenticated via a verified OIDC token.

        Carries the verified issuer, subject, and audience claims from the
        presented JWT.

        - `type: optional "federated_identity_actor"`

          default: federated_identity_actor

        - `issuer: string`

        - `subject: string`

        - `audience: optional array of string`

        - `ip_address: optional string or null`

        - `user_agent: optional string or null`

      - `FederatedActor object`

        An external identity asserted by a trusted provider — a cloud-provider
        gateway or a customer-registered federation issuer — acting without an
        Anthropic-provisioned account or service account.

        - `type: optional "federated_actor"`

          default: federated_actor

        - `provider: Aws or Azure or Gcp or Oidc`

          - `Aws object`

            Asserting party: the AWS account the organization is bound to.

            - `type: optional "aws"`

              default: aws

            - `account_id: string`

            - `signed_principal: string`

              The AWS-signed ARN of the IAM principal that requested the token.

          - `Azure object`

            Asserting party: the Azure subscription the organization is bound to.

            - `type: optional "azure"`

              default: azure

            - `subscription_id: string`

          - `Gcp object`

            Asserting party: the GCP project the organization is bound to.

            - `type: optional "gcp"`

              default: gcp

            - `project_number: string`

          - `Oidc object`

            Asserting party: a customer-registered OIDC federation issuer.

            - `type: optional "oidc"`

              default: oidc

            - `issuer: optional string or null`

              The federation issuer's URL. Null when the presented credential failed verification.

        - `ip_address: optional string or null`

        - `subject: optional string or null`

          The provider's verified identifier for the caller; its form depends on the provider.

        - `user_agent: optional string or null`

      - `AttestedDeviceActor object`

        An attested mobile device authenticated via Apple App Attest.

        - `type: optional "attested_device_actor"`

          default: attested_device_actor

        - `external_client_id: string`

        - `kid_hash: string`

        - `ip_address: optional string or null`

        - `user_agent: optional string or null`

    - `reason: "external_attendees" or "feature_disabled" or "not_authorized" or 3 more`

      Why the request was refused.

      - `"external_attendees"`

      - `"feature_disabled"`

      - `"not_authorized"`

      - `"restricted_org"`

      - `"unspecified"`

      - `"unverifiable"`

    - `id: optional string`

      Unique identifier for the activity e.g. 'activity_abcd1234'

    - `created_at: optional string`

      When this activity occurred.

      format: date-time

    - `organization_id: optional string or null`

      Organization ID this activity is associated with

    - `organization_uuid: optional string or null`

      Organization UUID where the activity occurred. Null when the activity is not tied to an organization (for example, login and logout events or calls to the Compliance API).

  - `MeetingAssistantStarted object`

    The Claude Meetings assistant was started for a meeting on a member's behalf, to join as a separate participant and write its notes to a Claude project.

    - `type: optional "meeting_assistant_started"`

      default: meeting_assistant_started

    - `actor: APIActor or UserActor or UnauthenticatedUserActor or 9 more`

      - `APIActor object`

        - `type: optional "api_actor"`

          default: api_actor

        - `api_key_id: string`

        - `ip_address: string`

        - `user_agent: string`

      - `UserActor object`

        - `type: optional "user_actor"`

          default: user_actor

        - `email_address: string`

          format: email

        - `ip_address: string`

        - `user_agent: string`

        - `user_id: string`

      - `UnauthenticatedUserActor object`

        - `type: optional "unauthenticated_user_actor"`

          default: unauthenticated_user_actor

        - `ip_address: string`

        - `user_agent: string`

        - `unauthenticated_email_address: optional string or null`

          format: email

      - `AnthropicActor object`

        - `type: optional "anthropic_actor"`

          default: anthropic_actor

        - `email_address: optional string or null`

          format: email

      - `SystemActor object`

        Automated background processing performed by Anthropic systems, acting
        without a user or customer credential.

        - `type: optional "system_actor"`

          default: system_actor

        - `service: optional string or null`

          Name of the automated process that performed the action, when known.

      - `AgentActor object`

        An agent acting under its own identity rather than a user's.

        - `type: optional "agent_actor"`

          default: agent_actor

        - `agent_id: string`

          The agent's ID, such as "cagt_01HX...".

      - `AdminAPIKeyActor object`

        - `type: optional "admin_api_key_actor"`

          default: admin_api_key_actor

        - `admin_api_key_id: string`

        - `ip_address: string`

        - `user_agent: string`

      - `ServiceAccountActor object`

        - `type: optional "service_account_actor"`

          default: service_account_actor

        - `ip_address: string`

        - `service_account_id: string`

        - `user_agent: string`

      - `ScimDirectorySyncActor object`

        - `type: optional "scim_directory_sync_actor"`

          default: scim_directory_sync_actor

        - `directory_id: string`

        - `workos_event_id: string`

        - `idp_connection_type: optional string or null`

      - `FederatedIdentityActor object`

        A federated external workload authenticated via a verified OIDC token.

        Carries the verified issuer, subject, and audience claims from the
        presented JWT.

        - `type: optional "federated_identity_actor"`

          default: federated_identity_actor

        - `issuer: string`

        - `subject: string`

        - `audience: optional array of string`

        - `ip_address: optional string or null`

        - `user_agent: optional string or null`

      - `FederatedActor object`

        An external identity asserted by a trusted provider — a cloud-provider
        gateway or a customer-registered federation issuer — acting without an
        Anthropic-provisioned account or service account.

        - `type: optional "federated_actor"`

          default: federated_actor

        - `provider: Aws or Azure or Gcp or Oidc`

          - `Aws object`

            Asserting party: the AWS account the organization is bound to.

            - `type: optional "aws"`

              default: aws

            - `account_id: string`

            - `signed_principal: string`

              The AWS-signed ARN of the IAM principal that requested the token.

          - `Azure object`

            Asserting party: the Azure subscription the organization is bound to.

            - `type: optional "azure"`

              default: azure

            - `subscription_id: string`

          - `Gcp object`

            Asserting party: the GCP project the organization is bound to.

            - `type: optional "gcp"`

              default: gcp

            - `project_number: string`

          - `Oidc object`

            Asserting party: a customer-registered OIDC federation issuer.

            - `type: optional "oidc"`

              default: oidc

            - `issuer: optional string or null`

              The federation issuer's URL. Null when the presented credential failed verification.

        - `ip_address: optional string or null`

        - `subject: optional string or null`

          The provider's verified identifier for the caller; its form depends on the provider.

        - `user_agent: optional string or null`

      - `AttestedDeviceActor object`

        An attested mobile device authenticated via Apple App Attest.

        - `type: optional "attested_device_actor"`

          default: attested_device_actor

        - `external_client_id: string`

        - `kid_hash: string`

        - `ip_address: optional string or null`

        - `user_agent: optional string or null`

    - `attested_internal: boolean`

      Whether the member's app stated that everyone in the meeting belongs to the organization: the member confirmed it, or the app checked the invitation. Always false for `scheduled` starts and for starts the app sent by itself.

    - `invite_audience: "has_external" or "not_checked" or "unknown" or 2 more`

      What the calendar invitation said about who was invited: `verified_internal`, `has_external`, `unknown` or `not_checked`.

      - `"has_external"`

      - `"not_checked"`

      - `"unknown"`

      - `"unspecified"`

      - `"verified_internal"`

    - `meeting_assistant_id: string`

      Tagged ID of this run of the meeting assistant, e.g. "mtas_01HX...".

    - `start_path: "scheduled" or "session" or "unspecified"`

      How the assistant was asked to join: `session` (sent from the member's own app) or `scheduled` (joined from the member's calendar).

      - `"scheduled"`

      - `"session"`

      - `"unspecified"`

    - `id: optional string`

      Unique identifier for the activity e.g. 'activity_abcd1234'

    - `claude_project_id: optional string or null`

      Tagged ID of the Claude project the meeting's notes are written to, e.g. "claude_proj_01HX..."; absent when the start failed before the assistant was tied to a project.

    - `created_at: optional string`

      When this activity occurred.

      format: date-time

    - `meeting_digest: optional string or null`

      Keyed hash of the meeting's code or ID: the same on every record of this organization that carries it, for that code or ID. This record does not carry the meeting link.

    - `organization_id: optional string or null`

      Organization ID this activity is associated with

    - `organization_uuid: optional string or null`

      Organization UUID where the activity occurred. Null when the activity is not tied to an organization (for example, login and logout events or calls to the Compliance API).

  - `MeetingAssistantStopped object`

    The Claude Meetings assistant was stopped by a member or by the service.

    - `type: optional "meeting_assistant_stopped"`

      default: meeting_assistant_stopped

    - `actor: APIActor or UserActor or UnauthenticatedUserActor or 9 more`

      - `APIActor object`

        - `type: optional "api_actor"`

          default: api_actor

        - `api_key_id: string`

        - `ip_address: string`

        - `user_agent: string`

      - `UserActor object`

        - `type: optional "user_actor"`

          default: user_actor

        - `email_address: string`

          format: email

        - `ip_address: string`

        - `user_agent: string`

        - `user_id: string`

      - `UnauthenticatedUserActor object`

        - `type: optional "unauthenticated_user_actor"`

          default: unauthenticated_user_actor

        - `ip_address: string`

        - `user_agent: string`

        - `unauthenticated_email_address: optional string or null`

          format: email

      - `AnthropicActor object`

        - `type: optional "anthropic_actor"`

          default: anthropic_actor

        - `email_address: optional string or null`

          format: email

      - `SystemActor object`

        Automated background processing performed by Anthropic systems, acting
        without a user or customer credential.

        - `type: optional "system_actor"`

          default: system_actor

        - `service: optional string or null`

          Name of the automated process that performed the action, when known.

      - `AgentActor object`

        An agent acting under its own identity rather than a user's.

        - `type: optional "agent_actor"`

          default: agent_actor

        - `agent_id: string`

          The agent's ID, such as "cagt_01HX...".

      - `AdminAPIKeyActor object`

        - `type: optional "admin_api_key_actor"`

          default: admin_api_key_actor

        - `admin_api_key_id: string`

        - `ip_address: string`

        - `user_agent: string`

      - `ServiceAccountActor object`

        - `type: optional "service_account_actor"`

          default: service_account_actor

        - `ip_address: string`

        - `service_account_id: string`

        - `user_agent: string`

      - `ScimDirectorySyncActor object`

        - `type: optional "scim_directory_sync_actor"`

          default: scim_directory_sync_actor

        - `directory_id: string`

        - `workos_event_id: string`

        - `idp_connection_type: optional string or null`

      - `FederatedIdentityActor object`

        A federated external workload authenticated via a verified OIDC token.

        Carries the verified issuer, subject, and audience claims from the
        presented JWT.

        - `type: optional "federated_identity_actor"`

          default: federated_identity_actor

        - `issuer: string`

        - `subject: string`

        - `audience: optional array of string`

        - `ip_address: optional string or null`

        - `user_agent: optional string or null`

      - `FederatedActor object`

        An external identity asserted by a trusted provider — a cloud-provider
        gateway or a customer-registered federation issuer — acting without an
        Anthropic-provisioned account or service account.

        - `type: optional "federated_actor"`

          default: federated_actor

        - `provider: Aws or Azure or Gcp or Oidc`

          - `Aws object`

            Asserting party: the AWS account the organization is bound to.

            - `type: optional "aws"`

              default: aws

            - `account_id: string`

            - `signed_principal: string`

              The AWS-signed ARN of the IAM principal that requested the token.

          - `Azure object`

            Asserting party: the Azure subscription the organization is bound to.

            - `type: optional "azure"`

              default: azure

            - `subscription_id: string`

          - `Gcp object`

            Asserting party: the GCP project the organization is bound to.

            - `type: optional "gcp"`

              default: gcp

            - `project_number: string`

          - `Oidc object`

            Asserting party: a customer-registered OIDC federation issuer.

            - `type: optional "oidc"`

              default: oidc

            - `issuer: optional string or null`

              The federation issuer's URL. Null when the presented credential failed verification.

        - `ip_address: optional string or null`

        - `subject: optional string or null`

          The provider's verified identifier for the caller; its form depends on the provider.

        - `user_agent: optional string or null`

      - `AttestedDeviceActor object`

        An attested mobile device authenticated via Apple App Attest.

        - `type: optional "attested_device_actor"`

          default: attested_device_actor

        - `external_client_id: string`

        - `kid_hash: string`

        - `ip_address: optional string or null`

        - `user_agent: optional string or null`

    - `meeting_assistant_id: string`

      Tagged ID of the run of the meeting assistant that was stopped, e.g. "mtas_01HX...".

    - `id: optional string`

      Unique identifier for the activity e.g. 'activity_abcd1234'

    - `cause: optional "asked_to_leave" or "participants_not_verified" or "service_ended" or "unspecified" or null`

      Why the service stopped the assistant: `asked_to_leave` when someone in the call asked it to leave, `participants_not_verified` when it found someone outside the organization or could not read the participant list, `service_ended` for its other reasons, or `unspecified` for a reason that has no published value yet; absent when a member stopped it from the app.

      - `"asked_to_leave"`

      - `"participants_not_verified"`

      - `"service_ended"`

      - `"unspecified"`

    - `claude_project_id: optional string or null`

      Tagged ID of the Claude project the meeting's notes are written to, e.g. "claude_proj_01HX..."; absent when the assistant had not yet been tied to a project.

    - `created_at: optional string`

      When this activity occurred.

      format: date-time

    - `meeting_digest: optional string or null`

      Keyed hash of the meeting's code or ID, as on meeting_assistant_started.

    - `organization_id: optional string or null`

      Organization ID this activity is associated with

    - `organization_uuid: optional string or null`

      Organization UUID where the activity occurred. Null when the activity is not tied to an organization (for example, login and logout events or calls to the Compliance API).

  - `MeetingAssistantUpdated object`

    The Claude Meetings assistant joined a meeting, did not join it or left it, was asked to pause or resume, or was told whether to treat an external guest as a colleague in the meeting.

    - `type: optional "meeting_assistant_updated"`

      default: meeting_assistant_updated

    - `action: "ended" or "guest_trust_removed" or "guest_trusted" or 5 more`

      What changed: `joined`, `join_failed`, `ended`, `paused`, `resumed`, `guest_trusted` or `guest_trust_removed`. `paused` and `resumed` record the request, which may not take effect; the actor of `paused` is the system when someone in the meeting asked the assistant itself to pause.

      - `"ended"`

      - `"guest_trust_removed"`

      - `"guest_trusted"`

      - `"join_failed"`

      - `"joined"`

      - `"paused"`

      - `"resumed"`

      - `"unspecified"`

    - `actor: APIActor or UserActor or UnauthenticatedUserActor or 9 more`

      - `APIActor object`

        - `type: optional "api_actor"`

          default: api_actor

        - `api_key_id: string`

        - `ip_address: string`

        - `user_agent: string`

      - `UserActor object`

        - `type: optional "user_actor"`

          default: user_actor

        - `email_address: string`

          format: email

        - `ip_address: string`

        - `user_agent: string`

        - `user_id: string`

      - `UnauthenticatedUserActor object`

        - `type: optional "unauthenticated_user_actor"`

          default: unauthenticated_user_actor

        - `ip_address: string`

        - `user_agent: string`

        - `unauthenticated_email_address: optional string or null`

          format: email

      - `AnthropicActor object`

        - `type: optional "anthropic_actor"`

          default: anthropic_actor

        - `email_address: optional string or null`

          format: email

      - `SystemActor object`

        Automated background processing performed by Anthropic systems, acting
        without a user or customer credential.

        - `type: optional "system_actor"`

          default: system_actor

        - `service: optional string or null`

          Name of the automated process that performed the action, when known.

      - `AgentActor object`

        An agent acting under its own identity rather than a user's.

        - `type: optional "agent_actor"`

          default: agent_actor

        - `agent_id: string`

          The agent's ID, such as "cagt_01HX...".

      - `AdminAPIKeyActor object`

        - `type: optional "admin_api_key_actor"`

          default: admin_api_key_actor

        - `admin_api_key_id: string`

        - `ip_address: string`

        - `user_agent: string`

      - `ServiceAccountActor object`

        - `type: optional "service_account_actor"`

          default: service_account_actor

        - `ip_address: string`

        - `service_account_id: string`

        - `user_agent: string`

      - `ScimDirectorySyncActor object`

        - `type: optional "scim_directory_sync_actor"`

          default: scim_directory_sync_actor

        - `directory_id: string`

        - `workos_event_id: string`

        - `idp_connection_type: optional string or null`

      - `FederatedIdentityActor object`

        A federated external workload authenticated via a verified OIDC token.

        Carries the verified issuer, subject, and audience claims from the
        presented JWT.

        - `type: optional "federated_identity_actor"`

          default: federated_identity_actor

        - `issuer: string`

        - `subject: string`

        - `audience: optional array of string`

        - `ip_address: optional string or null`

        - `user_agent: optional string or null`

      - `FederatedActor object`

        An external identity asserted by a trusted provider — a cloud-provider
        gateway or a customer-registered federation issuer — acting without an
        Anthropic-provisioned account or service account.

        - `type: optional "federated_actor"`

          default: federated_actor

        - `provider: Aws or Azure or Gcp or Oidc`

          - `Aws object`

            Asserting party: the AWS account the organization is bound to.

            - `type: optional "aws"`

              default: aws

            - `account_id: string`

            - `signed_principal: string`

              The AWS-signed ARN of the IAM principal that requested the token.

          - `Azure object`

            Asserting party: the Azure subscription the organization is bound to.

            - `type: optional "azure"`

              default: azure

            - `subscription_id: string`

          - `Gcp object`

            Asserting party: the GCP project the organization is bound to.

            - `type: optional "gcp"`

              default: gcp

            - `project_number: string`

          - `Oidc object`

            Asserting party: a customer-registered OIDC federation issuer.

            - `type: optional "oidc"`

              default: oidc

            - `issuer: optional string or null`

              The federation issuer's URL. Null when the presented credential failed verification.

        - `ip_address: optional string or null`

        - `subject: optional string or null`

          The provider's verified identifier for the caller; its form depends on the provider.

        - `user_agent: optional string or null`

      - `AttestedDeviceActor object`

        An attested mobile device authenticated via Apple App Attest.

        - `type: optional "attested_device_actor"`

          default: attested_device_actor

        - `external_client_id: string`

        - `kid_hash: string`

        - `ip_address: optional string or null`

        - `user_agent: optional string or null`

    - `meeting_assistant_id: string`

      Tagged ID of this run of the meeting assistant, e.g. "mtas_01HX...".

    - `id: optional string`

      Unique identifier for the activity e.g. 'activity_abcd1234'

    - `claude_project_id: optional string or null`

      Tagged ID of the Claude project the meeting's notes are written to, e.g. "claude_proj_01HX..."; absent when the assistant was not tied to a project.

    - `created_at: optional string`

      When this activity occurred.

      format: date-time

    - `join_failure_reason: optional "assistant_error" or "audio_check_failed" or "not_admitted" or 4 more or null`

      Why the assistant did not join; set only when `action` is `join_failed`.

      - `"assistant_error"`

      - `"audio_check_failed"`

      - `"not_admitted"`

      - `"stopped_before_join"`

      - `"unspecified"`

      - `"verification_challenge"`

      - `"wrong_account"`

    - `leave_cause: optional "asked_to_leave" or "meeting_ended" or "meeting_idle" or 6 more or null`

      Why the assistant left; set only when `action` is `ended`.

      - `"asked_to_leave"`

      - `"meeting_ended"`

      - `"meeting_idle"`

      - `"notice_not_posted"`

      - `"participants_not_verified"`

      - `"removed_by_host"`

      - `"service_ended"`

      - `"stop_requested"`

      - `"unspecified"`

    - `meeting_digest: optional string or null`

      Keyed hash of the meeting's code or ID, as on meeting_assistant_started.

    - `organization_id: optional string or null`

      Organization ID this activity is associated with

    - `organization_uuid: optional string or null`

      Organization UUID where the activity occurred. Null when the activity is not tied to an organization (for example, login and logout events or calls to the Compliance API).

    - `trusted_guest_id: optional string or null`

      Tagged ID of the guest, as on meeting_trusted_guest_added; set only when `action` is `guest_trusted` or `guest_trust_removed`, and absent for a guest who has no lasting ID, such as someone who joined by phone.

  - `MeetingNotesDistributed object`

    The Claude Meetings assistant's notes of a meeting were distributed after the meeting, or could not be.

    - `type: optional "meeting_notes_distributed"`

      default: meeting_notes_distributed

    - `actor: APIActor or UserActor or UnauthenticatedUserActor or 9 more`

      - `APIActor object`

        - `type: optional "api_actor"`

          default: api_actor

        - `api_key_id: string`

        - `ip_address: string`

        - `user_agent: string`

      - `UserActor object`

        - `type: optional "user_actor"`

          default: user_actor

        - `email_address: string`

          format: email

        - `ip_address: string`

        - `user_agent: string`

        - `user_id: string`

      - `UnauthenticatedUserActor object`

        - `type: optional "unauthenticated_user_actor"`

          default: unauthenticated_user_actor

        - `ip_address: string`

        - `user_agent: string`

        - `unauthenticated_email_address: optional string or null`

          format: email

      - `AnthropicActor object`

        - `type: optional "anthropic_actor"`

          default: anthropic_actor

        - `email_address: optional string or null`

          format: email

      - `SystemActor object`

        Automated background processing performed by Anthropic systems, acting
        without a user or customer credential.

        - `type: optional "system_actor"`

          default: system_actor

        - `service: optional string or null`

          Name of the automated process that performed the action, when known.

      - `AgentActor object`

        An agent acting under its own identity rather than a user's.

        - `type: optional "agent_actor"`

          default: agent_actor

        - `agent_id: string`

          The agent's ID, such as "cagt_01HX...".

      - `AdminAPIKeyActor object`

        - `type: optional "admin_api_key_actor"`

          default: admin_api_key_actor

        - `admin_api_key_id: string`

        - `ip_address: string`

        - `user_agent: string`

      - `ServiceAccountActor object`

        - `type: optional "service_account_actor"`

          default: service_account_actor

        - `ip_address: string`

        - `service_account_id: string`

        - `user_agent: string`

      - `ScimDirectorySyncActor object`

        - `type: optional "scim_directory_sync_actor"`

          default: scim_directory_sync_actor

        - `directory_id: string`

        - `workos_event_id: string`

        - `idp_connection_type: optional string or null`

      - `FederatedIdentityActor object`

        A federated external workload authenticated via a verified OIDC token.

        Carries the verified issuer, subject, and audience claims from the
        presented JWT.

        - `type: optional "federated_identity_actor"`

          default: federated_identity_actor

        - `issuer: string`

        - `subject: string`

        - `audience: optional array of string`

        - `ip_address: optional string or null`

        - `user_agent: optional string or null`

      - `FederatedActor object`

        An external identity asserted by a trusted provider — a cloud-provider
        gateway or a customer-registered federation issuer — acting without an
        Anthropic-provisioned account or service account.

        - `type: optional "federated_actor"`

          default: federated_actor

        - `provider: Aws or Azure or Gcp or Oidc`

          - `Aws object`

            Asserting party: the AWS account the organization is bound to.

            - `type: optional "aws"`

              default: aws

            - `account_id: string`

            - `signed_principal: string`

              The AWS-signed ARN of the IAM principal that requested the token.

          - `Azure object`

            Asserting party: the Azure subscription the organization is bound to.

            - `type: optional "azure"`

              default: azure

            - `subscription_id: string`

          - `Gcp object`

            Asserting party: the GCP project the organization is bound to.

            - `type: optional "gcp"`

              default: gcp

            - `project_number: string`

          - `Oidc object`

            Asserting party: a customer-registered OIDC federation issuer.

            - `type: optional "oidc"`

              default: oidc

            - `issuer: optional string or null`

              The federation issuer's URL. Null when the presented credential failed verification.

        - `ip_address: optional string or null`

        - `subject: optional string or null`

          The provider's verified identifier for the caller; its form depends on the provider.

        - `user_agent: optional string or null`

      - `AttestedDeviceActor object`

        An attested mobile device authenticated via Apple App Attest.

        - `type: optional "attested_device_actor"`

          default: attested_device_actor

        - `external_client_id: string`

        - `kid_hash: string`

        - `ip_address: optional string or null`

        - `user_agent: optional string or null`

    - `claude_project_id: string`

      Tagged ID of the Claude project the meeting's notes are written to, e.g. "claude_proj_01HX..."; the same project the meeting's other records name.

    - `destination: "email" or "unspecified"`

      Where the notes were sent.

      - `"email"`

      - `"unspecified"`

    - `meeting_assistant_id: string`

      Tagged ID of the run of the meeting assistant whose notes these are, e.g. "mtas_01HX...".

    - `outcome: "failed" or "not_sent" or "sent" or "unspecified"`

      Whether they were sent.

      - `"failed"`

      - `"not_sent"`

      - `"sent"`

      - `"unspecified"`

    - `visibility: "owner_only" or "recipients" or "unspecified"`

      Who the notes were addressed to.

      - `"owner_only"`

      - `"recipients"`

      - `"unspecified"`

    - `id: optional string`

      Unique identifier for the activity e.g. 'activity_abcd1234'

    - `created_at: optional string`

      When this activity occurred.

      format: date-time

    - `organization_id: optional string or null`

      Organization ID this activity is associated with

    - `organization_uuid: optional string or null`

      Organization UUID where the activity occurred. Null when the activity is not tied to an organization (for example, login and logout events or calls to the Compliance API).

    - `recipient_count: optional number or null`

      How many people the notes were sent to.

  - `MeetingTrustedGuestAdded object`

    A member added an external guest to their list of trusted guests for meetings.

    - `type: optional "meeting_trusted_guest_added"`

      default: meeting_trusted_guest_added

    - `actor: APIActor or UserActor or UnauthenticatedUserActor or 9 more`

      - `APIActor object`

        - `type: optional "api_actor"`

          default: api_actor

        - `api_key_id: string`

        - `ip_address: string`

        - `user_agent: string`

      - `UserActor object`

        - `type: optional "user_actor"`

          default: user_actor

        - `email_address: string`

          format: email

        - `ip_address: string`

        - `user_agent: string`

        - `user_id: string`

      - `UnauthenticatedUserActor object`

        - `type: optional "unauthenticated_user_actor"`

          default: unauthenticated_user_actor

        - `ip_address: string`

        - `user_agent: string`

        - `unauthenticated_email_address: optional string or null`

          format: email

      - `AnthropicActor object`

        - `type: optional "anthropic_actor"`

          default: anthropic_actor

        - `email_address: optional string or null`

          format: email

      - `SystemActor object`

        Automated background processing performed by Anthropic systems, acting
        without a user or customer credential.

        - `type: optional "system_actor"`

          default: system_actor

        - `service: optional string or null`

          Name of the automated process that performed the action, when known.

      - `AgentActor object`

        An agent acting under its own identity rather than a user's.

        - `type: optional "agent_actor"`

          default: agent_actor

        - `agent_id: string`

          The agent's ID, such as "cagt_01HX...".

      - `AdminAPIKeyActor object`

        - `type: optional "admin_api_key_actor"`

          default: admin_api_key_actor

        - `admin_api_key_id: string`

        - `ip_address: string`

        - `user_agent: string`

      - `ServiceAccountActor object`

        - `type: optional "service_account_actor"`

          default: service_account_actor

        - `ip_address: string`

        - `service_account_id: string`

        - `user_agent: string`

      - `ScimDirectorySyncActor object`

        - `type: optional "scim_directory_sync_actor"`

          default: scim_directory_sync_actor

        - `directory_id: string`

        - `workos_event_id: string`

        - `idp_connection_type: optional string or null`

      - `FederatedIdentityActor object`

        A federated external workload authenticated via a verified OIDC token.

        Carries the verified issuer, subject, and audience claims from the
        presented JWT.

        - `type: optional "federated_identity_actor"`

          default: federated_identity_actor

        - `issuer: string`

        - `subject: string`

        - `audience: optional array of string`

        - `ip_address: optional string or null`

        - `user_agent: optional string or null`

      - `FederatedActor object`

        An external identity asserted by a trusted provider — a cloud-provider
        gateway or a customer-registered federation issuer — acting without an
        Anthropic-provisioned account or service account.

        - `type: optional "federated_actor"`

          default: federated_actor

        - `provider: Aws or Azure or Gcp or Oidc`

          - `Aws object`

            Asserting party: the AWS account the organization is bound to.

            - `type: optional "aws"`

              default: aws

            - `account_id: string`

            - `signed_principal: string`

              The AWS-signed ARN of the IAM principal that requested the token.

          - `Azure object`

            Asserting party: the Azure subscription the organization is bound to.

            - `type: optional "azure"`

              default: azure

            - `subscription_id: string`

          - `Gcp object`

            Asserting party: the GCP project the organization is bound to.

            - `type: optional "gcp"`

              default: gcp

            - `project_number: string`

          - `Oidc object`

            Asserting party: a customer-registered OIDC federation issuer.

            - `type: optional "oidc"`

              default: oidc

            - `issuer: optional string or null`

              The federation issuer's URL. Null when the presented credential failed verification.

        - `ip_address: optional string or null`

        - `subject: optional string or null`

          The provider's verified identifier for the caller; its form depends on the provider.

        - `user_agent: optional string or null`

      - `AttestedDeviceActor object`

        An attested mobile device authenticated via Apple App Attest.

        - `type: optional "attested_device_actor"`

          default: attested_device_actor

        - `external_client_id: string`

        - `kid_hash: string`

        - `ip_address: optional string or null`

        - `user_agent: optional string or null`

    - `trusted_guest_id: string`

      Tagged ID of the guest, e.g. "mttg_01HX...": the same for every record of the same guest in this organization.

    - `id: optional string`

      Unique identifier for the activity e.g. 'activity_abcd1234'

    - `created_at: optional string`

      When this activity occurred.

      format: date-time

    - `organization_id: optional string or null`

      Organization ID this activity is associated with

    - `organization_uuid: optional string or null`

      Organization UUID where the activity occurred. Null when the activity is not tied to an organization (for example, login and logout events or calls to the Compliance API).

  - `MeetingTrustedGuestRemoved object`

    A member removed an external guest from their list of trusted guests for meetings.

    - `type: optional "meeting_trusted_guest_removed"`

      default: meeting_trusted_guest_removed

    - `actor: APIActor or UserActor or UnauthenticatedUserActor or 9 more`

      - `APIActor object`

        - `type: optional "api_actor"`

          default: api_actor

        - `api_key_id: string`

        - `ip_address: string`

        - `user_agent: string`

      - `UserActor object`

        - `type: optional "user_actor"`

          default: user_actor

        - `email_address: string`

          format: email

        - `ip_address: string`

        - `user_agent: string`

        - `user_id: string`

      - `UnauthenticatedUserActor object`

        - `type: optional "unauthenticated_user_actor"`

          default: unauthenticated_user_actor

        - `ip_address: string`

        - `user_agent: string`

        - `unauthenticated_email_address: optional string or null`

          format: email

      - `AnthropicActor object`

        - `type: optional "anthropic_actor"`

          default: anthropic_actor

        - `email_address: optional string or null`

          format: email

      - `SystemActor object`

        Automated background processing performed by Anthropic systems, acting
        without a user or customer credential.

        - `type: optional "system_actor"`

          default: system_actor

        - `service: optional string or null`

          Name of the automated process that performed the action, when known.

      - `AgentActor object`

        An agent acting under its own identity rather than a user's.

        - `type: optional "agent_actor"`

          default: agent_actor

        - `agent_id: string`

          The agent's ID, such as "cagt_01HX...".

      - `AdminAPIKeyActor object`

        - `type: optional "admin_api_key_actor"`

          default: admin_api_key_actor

        - `admin_api_key_id: string`

        - `ip_address: string`

        - `user_agent: string`

      - `ServiceAccountActor object`

        - `type: optional "service_account_actor"`

          default: service_account_actor

        - `ip_address: string`

        - `service_account_id: string`

        - `user_agent: string`

      - `ScimDirectorySyncActor object`

        - `type: optional "scim_directory_sync_actor"`

          default: scim_directory_sync_actor

        - `directory_id: string`

        - `workos_event_id: string`

        - `idp_connection_type: optional string or null`

      - `FederatedIdentityActor object`

        A federated external workload authenticated via a verified OIDC token.

        Carries the verified issuer, subject, and audience claims from the
        presented JWT.

        - `type: optional "federated_identity_actor"`

          default: federated_identity_actor

        - `issuer: string`

        - `subject: string`

        - `audience: optional array of string`

        - `ip_address: optional string or null`

        - `user_agent: optional string or null`

      - `FederatedActor object`

        An external identity asserted by a trusted provider — a cloud-provider
        gateway or a customer-registered federation issuer — acting without an
        Anthropic-provisioned account or service account.

        - `type: optional "federated_actor"`

          default: federated_actor

        - `provider: Aws or Azure or Gcp or Oidc`

          - `Aws object`

            Asserting party: the AWS account the organization is bound to.

            - `type: optional "aws"`

              default: aws

            - `account_id: string`

            - `signed_principal: string`

              The AWS-signed ARN of the IAM principal that requested the token.

          - `Azure object`

            Asserting party: the Azure subscription the organization is bound to.

            - `type: optional "azure"`

              default: azure

            - `subscription_id: string`

          - `Gcp object`

            Asserting party: the GCP project the organization is bound to.

            - `type: optional "gcp"`

              default: gcp

            - `project_number: string`

          - `Oidc object`

            Asserting party: a customer-registered OIDC federation issuer.

            - `type: optional "oidc"`

              default: oidc

            - `issuer: optional string or null`

              The federation issuer's URL. Null when the presented credential failed verification.

        - `ip_address: optional string or null`

        - `subject: optional string or null`

          The provider's verified identifier for the caller; its form depends on the provider.

        - `user_agent: optional string or null`

      - `AttestedDeviceActor object`

        An attested mobile device authenticated via Apple App Attest.

        - `type: optional "attested_device_actor"`

          default: attested_device_actor

        - `external_client_id: string`

        - `kid_hash: string`

        - `ip_address: optional string or null`

        - `user_agent: optional string or null`

    - `trusted_guest_id: string`

      Tagged ID of the guest, as on meeting_trusted_guest_added.

    - `id: optional string`

      Unique identifier for the activity e.g. 'activity_abcd1234'

    - `created_at: optional string`

      When this activity occurred.

      format: date-time

    - `organization_id: optional string or null`

      Organization ID this activity is associated with

    - `organization_uuid: optional string or null`

      Organization UUID where the activity occurred. Null when the activity is not tied to an organization (for example, login and logout events or calls to the Compliance API).

  - `OrgAnalyticsAPICapabilityUpdated object`

    Organization analytics_api capability was enabled or disabled.

    - `type: optional "org_analytics_api_capability_updated"`

      default: org_analytics_api_capability_updated

    - `actor: APIActor or UserActor or UnauthenticatedUserActor or 9 more`

      - `APIActor object`

        - `type: optional "api_actor"`

          default: api_actor

        - `api_key_id: string`

        - `ip_address: string`

        - `user_agent: string`

      - `UserActor object`

        - `type: optional "user_actor"`

          default: user_actor

        - `email_address: string`

          format: email

        - `ip_address: string`

        - `user_agent: string`

        - `user_id: string`

      - `UnauthenticatedUserActor object`

        - `type: optional "unauthenticated_user_actor"`

          default: unauthenticated_user_actor

        - `ip_address: string`

        - `user_agent: string`

        - `unauthenticated_email_address: optional string or null`

          format: email

      - `AnthropicActor object`

        - `type: optional "anthropic_actor"`

          default: anthropic_actor

        - `email_address: optional string or null`

          format: email

      - `SystemActor object`

        Automated background processing performed by Anthropic systems, acting
        without a user or customer credential.

        - `type: optional "system_actor"`

          default: system_actor

        - `service: optional string or null`

          Name of the automated process that performed the action, when known.

      - `AgentActor object`

        An agent acting under its own identity rather than a user's.

        - `type: optional "agent_actor"`

          default: agent_actor

        - `agent_id: string`

          The agent's ID, such as "cagt_01HX...".

      - `AdminAPIKeyActor object`

        - `type: optional "admin_api_key_actor"`

          default: admin_api_key_actor

        - `admin_api_key_id: string`

        - `ip_address: string`

        - `user_agent: string`

      - `ServiceAccountActor object`

        - `type: optional "service_account_actor"`

          default: service_account_actor

        - `ip_address: string`

        - `service_account_id: string`

        - `user_agent: string`

      - `ScimDirectorySyncActor object`

        - `type: optional "scim_directory_sync_actor"`

          default: scim_directory_sync_actor

        - `directory_id: string`

        - `workos_event_id: string`

        - `idp_connection_type: optional string or null`

      - `FederatedIdentityActor object`

        A federated external workload authenticated via a verified OIDC token.

        Carries the verified issuer, subject, and audience claims from the
        presented JWT.

        - `type: optional "federated_identity_actor"`

          default: federated_identity_actor

        - `issuer: string`

        - `subject: string`

        - `audience: optional array of string`

        - `ip_address: optional string or null`

        - `user_agent: optional string or null`

      - `FederatedActor object`

        An external identity asserted by a trusted provider — a cloud-provider
        gateway or a customer-registered federation issuer — acting without an
        Anthropic-provisioned account or service account.

        - `type: optional "federated_actor"`

          default: federated_actor

        - `provider: Aws or Azure or Gcp or Oidc`

          - `Aws object`

            Asserting party: the AWS account the organization is bound to.

            - `type: optional "aws"`

              default: aws

            - `account_id: string`

            - `signed_principal: string`

              The AWS-signed ARN of the IAM principal that requested the token.

          - `Azure object`

            Asserting party: the Azure subscription the organization is bound to.

            - `type: optional "azure"`

              default: azure

            - `subscription_id: string`

          - `Gcp object`

            Asserting party: the GCP project the organization is bound to.

            - `type: optional "gcp"`

              default: gcp

            - `project_number: string`

          - `Oidc object`

            Asserting party: a customer-registered OIDC federation issuer.

            - `type: optional "oidc"`

              default: oidc

            - `issuer: optional string or null`

              The federation issuer's URL. Null when the presented credential failed verification.

        - `ip_address: optional string or null`

        - `subject: optional string or null`

          The provider's verified identifier for the caller; its form depends on the provider.

        - `user_agent: optional string or null`

      - `AttestedDeviceActor object`

        An attested mobile device authenticated via Apple App Attest.

        - `type: optional "attested_device_actor"`

          default: attested_device_actor

        - `external_client_id: string`

        - `kid_hash: string`

        - `ip_address: optional string or null`

        - `user_agent: optional string or null`

    - `id: optional string`

      Unique identifier for the activity e.g. 'activity_abcd1234'

    - `created_at: optional string`

      When this activity occurred.

      format: date-time

    - `current_value: optional boolean or null`

      Whether the analytics API capability is enabled immediately after this change

    - `organization_id: optional string or null`

      Organization ID this activity is associated with

    - `organization_uuid: optional string or null`

      Organization UUID where the activity occurred. Null when the activity is not tied to an organization (for example, login and logout events or calls to the Compliance API).

    - `previous_value: optional boolean or null`

      Whether the analytics API capability was enabled immediately before this change

  - `OrgBanAppealSubmitted object`

    A member asked Anthropic to review a ban on the organization.

    - `type: optional "org_ban_appeal_submitted"`

      default: org_ban_appeal_submitted

    - `actor: APIActor or UserActor or UnauthenticatedUserActor or 9 more`

      - `APIActor object`

        - `type: optional "api_actor"`

          default: api_actor

        - `api_key_id: string`

        - `ip_address: string`

        - `user_agent: string`

      - `UserActor object`

        - `type: optional "user_actor"`

          default: user_actor

        - `email_address: string`

          format: email

        - `ip_address: string`

        - `user_agent: string`

        - `user_id: string`

      - `UnauthenticatedUserActor object`

        - `type: optional "unauthenticated_user_actor"`

          default: unauthenticated_user_actor

        - `ip_address: string`

        - `user_agent: string`

        - `unauthenticated_email_address: optional string or null`

          format: email

      - `AnthropicActor object`

        - `type: optional "anthropic_actor"`

          default: anthropic_actor

        - `email_address: optional string or null`

          format: email

      - `SystemActor object`

        Automated background processing performed by Anthropic systems, acting
        without a user or customer credential.

        - `type: optional "system_actor"`

          default: system_actor

        - `service: optional string or null`

          Name of the automated process that performed the action, when known.

      - `AgentActor object`

        An agent acting under its own identity rather than a user's.

        - `type: optional "agent_actor"`

          default: agent_actor

        - `agent_id: string`

          The agent's ID, such as "cagt_01HX...".

      - `AdminAPIKeyActor object`

        - `type: optional "admin_api_key_actor"`

          default: admin_api_key_actor

        - `admin_api_key_id: string`

        - `ip_address: string`

        - `user_agent: string`

      - `ServiceAccountActor object`

        - `type: optional "service_account_actor"`

          default: service_account_actor

        - `ip_address: string`

        - `service_account_id: string`

        - `user_agent: string`

      - `ScimDirectorySyncActor object`

        - `type: optional "scim_directory_sync_actor"`

          default: scim_directory_sync_actor

        - `directory_id: string`

        - `workos_event_id: string`

        - `idp_connection_type: optional string or null`

      - `FederatedIdentityActor object`

        A federated external workload authenticated via a verified OIDC token.

        Carries the verified issuer, subject, and audience claims from the
        presented JWT.

        - `type: optional "federated_identity_actor"`

          default: federated_identity_actor

        - `issuer: string`

        - `subject: string`

        - `audience: optional array of string`

        - `ip_address: optional string or null`

        - `user_agent: optional string or null`

      - `FederatedActor object`

        An external identity asserted by a trusted provider — a cloud-provider
        gateway or a customer-registered federation issuer — acting without an
        Anthropic-provisioned account or service account.

        - `type: optional "federated_actor"`

          default: federated_actor

        - `provider: Aws or Azure or Gcp or Oidc`

          - `Aws object`

            Asserting party: the AWS account the organization is bound to.

            - `type: optional "aws"`

              default: aws

            - `account_id: string`

            - `signed_principal: string`

              The AWS-signed ARN of the IAM principal that requested the token.

          - `Azure object`

            Asserting party: the Azure subscription the organization is bound to.

            - `type: optional "azure"`

              default: azure

            - `subscription_id: string`

          - `Gcp object`

            Asserting party: the GCP project the organization is bound to.

            - `type: optional "gcp"`

              default: gcp

            - `project_number: string`

          - `Oidc object`

            Asserting party: a customer-registered OIDC federation issuer.

            - `type: optional "oidc"`

              default: oidc

            - `issuer: optional string or null`

              The federation issuer's URL. Null when the presented credential failed verification.

        - `ip_address: optional string or null`

        - `subject: optional string or null`

          The provider's verified identifier for the caller; its form depends on the provider.

        - `user_agent: optional string or null`

      - `AttestedDeviceActor object`

        An attested mobile device authenticated via Apple App Attest.

        - `type: optional "attested_device_actor"`

          default: attested_device_actor

        - `external_client_id: string`

        - `kid_hash: string`

        - `ip_address: optional string or null`

        - `user_agent: optional string or null`

    - `id: optional string`

      Unique identifier for the activity e.g. 'activity_abcd1234'

    - `created_at: optional string`

      When this activity occurred.

      format: date-time

    - `organization_id: optional string or null`

      Organization ID this activity is associated with

    - `organization_uuid: optional string or null`

      Organization UUID where the activity occurred. Null when the activity is not tied to an organization (for example, login and logout events or calls to the Compliance API).

  - `OrgBulkDeleteInitiated object`

    Organization bulk deletion was initiated.

    - `type: optional "org_bulk_delete_initiated"`

      default: org_bulk_delete_initiated

    - `actor: APIActor or UserActor or UnauthenticatedUserActor or 9 more`

      - `APIActor object`

        - `type: optional "api_actor"`

          default: api_actor

        - `api_key_id: string`

        - `ip_address: string`

        - `user_agent: string`

      - `UserActor object`

        - `type: optional "user_actor"`

          default: user_actor

        - `email_address: string`

          format: email

        - `ip_address: string`

        - `user_agent: string`

        - `user_id: string`

      - `UnauthenticatedUserActor object`

        - `type: optional "unauthenticated_user_actor"`

          default: unauthenticated_user_actor

        - `ip_address: string`

        - `user_agent: string`

        - `unauthenticated_email_address: optional string or null`

          format: email

      - `AnthropicActor object`

        - `type: optional "anthropic_actor"`

          default: anthropic_actor

        - `email_address: optional string or null`

          format: email

      - `SystemActor object`

        Automated background processing performed by Anthropic systems, acting
        without a user or customer credential.

        - `type: optional "system_actor"`

          default: system_actor

        - `service: optional string or null`

          Name of the automated process that performed the action, when known.

      - `AgentActor object`

        An agent acting under its own identity rather than a user's.

        - `type: optional "agent_actor"`

          default: agent_actor

        - `agent_id: string`

          The agent's ID, such as "cagt_01HX...".

      - `AdminAPIKeyActor object`

        - `type: optional "admin_api_key_actor"`

          default: admin_api_key_actor

        - `admin_api_key_id: string`

        - `ip_address: string`

        - `user_agent: string`

      - `ServiceAccountActor object`

        - `type: optional "service_account_actor"`

          default: service_account_actor

        - `ip_address: string`

        - `service_account_id: string`

        - `user_agent: string`

      - `ScimDirectorySyncActor object`

        - `type: optional "scim_directory_sync_actor"`

          default: scim_directory_sync_actor

        - `directory_id: string`

        - `workos_event_id: string`

        - `idp_connection_type: optional string or null`

      - `FederatedIdentityActor object`

        A federated external workload authenticated via a verified OIDC token.

        Carries the verified issuer, subject, and audience claims from the
        presented JWT.

        - `type: optional "federated_identity_actor"`

          default: federated_identity_actor

        - `issuer: string`

        - `subject: string`

        - `audience: optional array of string`

        - `ip_address: optional string or null`

        - `user_agent: optional string or null`

      - `FederatedActor object`

        An external identity asserted by a trusted provider — a cloud-provider
        gateway or a customer-registered federation issuer — acting without an
        Anthropic-provisioned account or service account.

        - `type: optional "federated_actor"`

          default: federated_actor

        - `provider: Aws or Azure or Gcp or Oidc`

          - `Aws object`

            Asserting party: the AWS account the organization is bound to.

            - `type: optional "aws"`

              default: aws

            - `account_id: string`

            - `signed_principal: string`

              The AWS-signed ARN of the IAM principal that requested the token.

          - `Azure object`

            Asserting party: the Azure subscription the organization is bound to.

            - `type: optional "azure"`

              default: azure

            - `subscription_id: string`

          - `Gcp object`

            Asserting party: the GCP project the organization is bound to.

            - `type: optional "gcp"`

              default: gcp

            - `project_number: string`

          - `Oidc object`

            Asserting party: a customer-registered OIDC federation issuer.

            - `type: optional "oidc"`

              default: oidc

            - `issuer: optional string or null`

              The federation issuer's URL. Null when the presented credential failed verification.

        - `ip_address: optional string or null`

        - `subject: optional string or null`

          The provider's verified identifier for the caller; its form depends on the provider.

        - `user_agent: optional string or null`

      - `AttestedDeviceActor object`

        An attested mobile device authenticated via Apple App Attest.

        - `type: optional "attested_device_actor"`

          default: attested_device_actor

        - `external_client_id: string`

        - `kid_hash: string`

        - `ip_address: optional string or null`

        - `user_agent: optional string or null`

    - `id: optional string`

      Unique identifier for the activity e.g. 'activity_abcd1234'

    - `created_at: optional string`

      When this activity occurred.

      format: date-time

    - `organization_id: optional string or null`

      Organization ID this activity is associated with

    - `organization_uuid: optional string or null`

      Organization UUID where the activity occurred. Null when the activity is not tied to an organization (for example, login and logout events or calls to the Compliance API).

  - `OrgCapabilityGrantAdded object`

    A capability grant was added to a workspace, a role, or a cloud account linked in the Verification Portal.

    - `type: optional "org_capability_grant_added"`

      default: org_capability_grant_added

    - `actor: APIActor or UserActor or UnauthenticatedUserActor or 9 more`

      - `APIActor object`

        - `type: optional "api_actor"`

          default: api_actor

        - `api_key_id: string`

        - `ip_address: string`

        - `user_agent: string`

      - `UserActor object`

        - `type: optional "user_actor"`

          default: user_actor

        - `email_address: string`

          format: email

        - `ip_address: string`

        - `user_agent: string`

        - `user_id: string`

      - `UnauthenticatedUserActor object`

        - `type: optional "unauthenticated_user_actor"`

          default: unauthenticated_user_actor

        - `ip_address: string`

        - `user_agent: string`

        - `unauthenticated_email_address: optional string or null`

          format: email

      - `AnthropicActor object`

        - `type: optional "anthropic_actor"`

          default: anthropic_actor

        - `email_address: optional string or null`

          format: email

      - `SystemActor object`

        Automated background processing performed by Anthropic systems, acting
        without a user or customer credential.

        - `type: optional "system_actor"`

          default: system_actor

        - `service: optional string or null`

          Name of the automated process that performed the action, when known.

      - `AgentActor object`

        An agent acting under its own identity rather than a user's.

        - `type: optional "agent_actor"`

          default: agent_actor

        - `agent_id: string`

          The agent's ID, such as "cagt_01HX...".

      - `AdminAPIKeyActor object`

        - `type: optional "admin_api_key_actor"`

          default: admin_api_key_actor

        - `admin_api_key_id: string`

        - `ip_address: string`

        - `user_agent: string`

      - `ServiceAccountActor object`

        - `type: optional "service_account_actor"`

          default: service_account_actor

        - `ip_address: string`

        - `service_account_id: string`

        - `user_agent: string`

      - `ScimDirectorySyncActor object`

        - `type: optional "scim_directory_sync_actor"`

          default: scim_directory_sync_actor

        - `directory_id: string`

        - `workos_event_id: string`

        - `idp_connection_type: optional string or null`

      - `FederatedIdentityActor object`

        A federated external workload authenticated via a verified OIDC token.

        Carries the verified issuer, subject, and audience claims from the
        presented JWT.

        - `type: optional "federated_identity_actor"`

          default: federated_identity_actor

        - `issuer: string`

        - `subject: string`

        - `audience: optional array of string`

        - `ip_address: optional string or null`

        - `user_agent: optional string or null`

      - `FederatedActor object`

        An external identity asserted by a trusted provider — a cloud-provider
        gateway or a customer-registered federation issuer — acting without an
        Anthropic-provisioned account or service account.

        - `type: optional "federated_actor"`

          default: federated_actor

        - `provider: Aws or Azure or Gcp or Oidc`

          - `Aws object`

            Asserting party: the AWS account the organization is bound to.

            - `type: optional "aws"`

              default: aws

            - `account_id: string`

            - `signed_principal: string`

              The AWS-signed ARN of the IAM principal that requested the token.

          - `Azure object`

            Asserting party: the Azure subscription the organization is bound to.

            - `type: optional "azure"`

              default: azure

            - `subscription_id: string`

          - `Gcp object`

            Asserting party: the GCP project the organization is bound to.

            - `type: optional "gcp"`

              default: gcp

            - `project_number: string`

          - `Oidc object`

            Asserting party: a customer-registered OIDC federation issuer.

            - `type: optional "oidc"`

              default: oidc

            - `issuer: optional string or null`

              The federation issuer's URL. Null when the presented credential failed verification.

        - `ip_address: optional string or null`

        - `subject: optional string or null`

          The provider's verified identifier for the caller; its form depends on the provider.

        - `user_agent: optional string or null`

      - `AttestedDeviceActor object`

        An attested mobile device authenticated via Apple App Attest.

        - `type: optional "attested_device_actor"`

          default: attested_device_actor

        - `external_client_id: string`

        - `kid_hash: string`

        - `ip_address: optional string or null`

        - `user_agent: optional string or null`

    - `grant_type: string`

      The type of capability grant that was added.

    - `principal_id: string`

      The principal the grant was added to: the tagged ID of a workspace or role, an AWS account ID, or a Google Cloud project number.

    - `principal_type: "aws_account" or "google_cloud_project" or "rbac_role" or 2 more`

      The kind of principal the grant was added to (values may be added over time).

      - `"aws_account"`

      - `"google_cloud_project"`

      - `"rbac_role"`

      - `"unspecified"`

      - `"workspace"`

    - `id: optional string`

      Unique identifier for the activity e.g. 'activity_abcd1234'

    - `created_at: optional string`

      When this activity occurred.

      format: date-time

    - `organization_id: optional string or null`

      Organization ID this activity is associated with

    - `organization_uuid: optional string or null`

      Organization UUID where the activity occurred. Null when the activity is not tied to an organization (for example, login and logout events or calls to the Compliance API).

  - `OrgCapabilityGrantRemoved object`

    A capability grant was removed from a workspace, a role, or a cloud account linked in the Verification Portal.

    - `type: optional "org_capability_grant_removed"`

      default: org_capability_grant_removed

    - `actor: APIActor or UserActor or UnauthenticatedUserActor or 9 more`

      - `APIActor object`

        - `type: optional "api_actor"`

          default: api_actor

        - `api_key_id: string`

        - `ip_address: string`

        - `user_agent: string`

      - `UserActor object`

        - `type: optional "user_actor"`

          default: user_actor

        - `email_address: string`

          format: email

        - `ip_address: string`

        - `user_agent: string`

        - `user_id: string`

      - `UnauthenticatedUserActor object`

        - `type: optional "unauthenticated_user_actor"`

          default: unauthenticated_user_actor

        - `ip_address: string`

        - `user_agent: string`

        - `unauthenticated_email_address: optional string or null`

          format: email

      - `AnthropicActor object`

        - `type: optional "anthropic_actor"`

          default: anthropic_actor

        - `email_address: optional string or null`

          format: email

      - `SystemActor object`

        Automated background processing performed by Anthropic systems, acting
        without a user or customer credential.

        - `type: optional "system_actor"`

          default: system_actor

        - `service: optional string or null`

          Name of the automated process that performed the action, when known.

      - `AgentActor object`

        An agent acting under its own identity rather than a user's.

        - `type: optional "agent_actor"`

          default: agent_actor

        - `agent_id: string`

          The agent's ID, such as "cagt_01HX...".

      - `AdminAPIKeyActor object`

        - `type: optional "admin_api_key_actor"`

          default: admin_api_key_actor

        - `admin_api_key_id: string`

        - `ip_address: string`

        - `user_agent: string`

      - `ServiceAccountActor object`

        - `type: optional "service_account_actor"`

          default: service_account_actor

        - `ip_address: string`

        - `service_account_id: string`

        - `user_agent: string`

      - `ScimDirectorySyncActor object`

        - `type: optional "scim_directory_sync_actor"`

          default: scim_directory_sync_actor

        - `directory_id: string`

        - `workos_event_id: string`

        - `idp_connection_type: optional string or null`

      - `FederatedIdentityActor object`

        A federated external workload authenticated via a verified OIDC token.

        Carries the verified issuer, subject, and audience claims from the
        presented JWT.

        - `type: optional "federated_identity_actor"`

          default: federated_identity_actor

        - `issuer: string`

        - `subject: string`

        - `audience: optional array of string`

        - `ip_address: optional string or null`

        - `user_agent: optional string or null`

      - `FederatedActor object`

        An external identity asserted by a trusted provider — a cloud-provider
        gateway or a customer-registered federation issuer — acting without an
        Anthropic-provisioned account or service account.

        - `type: optional "federated_actor"`

          default: federated_actor

        - `provider: Aws or Azure or Gcp or Oidc`

          - `Aws object`

            Asserting party: the AWS account the organization is bound to.

            - `type: optional "aws"`

              default: aws

            - `account_id: string`

            - `signed_principal: string`

              The AWS-signed ARN of the IAM principal that requested the token.

          - `Azure object`

            Asserting party: the Azure subscription the organization is bound to.

            - `type: optional "azure"`

              default: azure

            - `subscription_id: string`

          - `Gcp object`

            Asserting party: the GCP project the organization is bound to.

            - `type: optional "gcp"`

              default: gcp

            - `project_number: string`

          - `Oidc object`

            Asserting party: a customer-registered OIDC federation issuer.

            - `type: optional "oidc"`

              default: oidc

            - `issuer: optional string or null`

              The federation issuer's URL. Null when the presented credential failed verification.

        - `ip_address: optional string or null`

        - `subject: optional string or null`

          The provider's verified identifier for the caller; its form depends on the provider.

        - `user_agent: optional string or null`

      - `AttestedDeviceActor object`

        An attested mobile device authenticated via Apple App Attest.

        - `type: optional "attested_device_actor"`

          default: attested_device_actor

        - `external_client_id: string`

        - `kid_hash: string`

        - `ip_address: optional string or null`

        - `user_agent: optional string or null`

    - `grant_type: string`

      The type of capability grant that was removed.

    - `principal_id: string`

      The principal the grant was removed from: the tagged ID of a workspace or role, an AWS account ID, or a Google Cloud project number.

    - `principal_type: "aws_account" or "google_cloud_project" or "rbac_role" or 2 more`

      The kind of principal the grant was removed from (values may be added over time).

      - `"aws_account"`

      - `"google_cloud_project"`

      - `"rbac_role"`

      - `"unspecified"`

      - `"workspace"`

    - `id: optional string`

      Unique identifier for the activity e.g. 'activity_abcd1234'

    - `created_at: optional string`

      When this activity occurred.

      format: date-time

    - `organization_id: optional string or null`

      Organization ID this activity is associated with

    - `organization_uuid: optional string or null`

      Organization UUID where the activity occurred. Null when the activity is not tied to an organization (for example, login and logout events or calls to the Compliance API).

  - `OrgChatCoworkUnifiedDisabled object`

    The organization's setting for the unified Chat and Cowork experience was turned off.

    - `type: optional "org_chat_cowork_unified_disabled"`

      default: org_chat_cowork_unified_disabled

    - `actor: APIActor or UserActor or UnauthenticatedUserActor or 9 more`

      - `APIActor object`

        - `type: optional "api_actor"`

          default: api_actor

        - `api_key_id: string`

        - `ip_address: string`

        - `user_agent: string`

      - `UserActor object`

        - `type: optional "user_actor"`

          default: user_actor

        - `email_address: string`

          format: email

        - `ip_address: string`

        - `user_agent: string`

        - `user_id: string`

      - `UnauthenticatedUserActor object`

        - `type: optional "unauthenticated_user_actor"`

          default: unauthenticated_user_actor

        - `ip_address: string`

        - `user_agent: string`

        - `unauthenticated_email_address: optional string or null`

          format: email

      - `AnthropicActor object`

        - `type: optional "anthropic_actor"`

          default: anthropic_actor

        - `email_address: optional string or null`

          format: email

      - `SystemActor object`

        Automated background processing performed by Anthropic systems, acting
        without a user or customer credential.

        - `type: optional "system_actor"`

          default: system_actor

        - `service: optional string or null`

          Name of the automated process that performed the action, when known.

      - `AgentActor object`

        An agent acting under its own identity rather than a user's.

        - `type: optional "agent_actor"`

          default: agent_actor

        - `agent_id: string`

          The agent's ID, such as "cagt_01HX...".

      - `AdminAPIKeyActor object`

        - `type: optional "admin_api_key_actor"`

          default: admin_api_key_actor

        - `admin_api_key_id: string`

        - `ip_address: string`

        - `user_agent: string`

      - `ServiceAccountActor object`

        - `type: optional "service_account_actor"`

          default: service_account_actor

        - `ip_address: string`

        - `service_account_id: string`

        - `user_agent: string`

      - `ScimDirectorySyncActor object`

        - `type: optional "scim_directory_sync_actor"`

          default: scim_directory_sync_actor

        - `directory_id: string`

        - `workos_event_id: string`

        - `idp_connection_type: optional string or null`

      - `FederatedIdentityActor object`

        A federated external workload authenticated via a verified OIDC token.

        Carries the verified issuer, subject, and audience claims from the
        presented JWT.

        - `type: optional "federated_identity_actor"`

          default: federated_identity_actor

        - `issuer: string`

        - `subject: string`

        - `audience: optional array of string`

        - `ip_address: optional string or null`

        - `user_agent: optional string or null`

      - `FederatedActor object`

        An external identity asserted by a trusted provider — a cloud-provider
        gateway or a customer-registered federation issuer — acting without an
        Anthropic-provisioned account or service account.

        - `type: optional "federated_actor"`

          default: federated_actor

        - `provider: Aws or Azure or Gcp or Oidc`

          - `Aws object`

            Asserting party: the AWS account the organization is bound to.

            - `type: optional "aws"`

              default: aws

            - `account_id: string`

            - `signed_principal: string`

              The AWS-signed ARN of the IAM principal that requested the token.

          - `Azure object`

            Asserting party: the Azure subscription the organization is bound to.

            - `type: optional "azure"`

              default: azure

            - `subscription_id: string`

          - `Gcp object`

            Asserting party: the GCP project the organization is bound to.

            - `type: optional "gcp"`

              default: gcp

            - `project_number: string`

          - `Oidc object`

            Asserting party: a customer-registered OIDC federation issuer.

            - `type: optional "oidc"`

              default: oidc

            - `issuer: optional string or null`

              The federation issuer's URL. Null when the presented credential failed verification.

        - `ip_address: optional string or null`

        - `subject: optional string or null`

          The provider's verified identifier for the caller; its form depends on the provider.

        - `user_agent: optional string or null`

      - `AttestedDeviceActor object`

        An attested mobile device authenticated via Apple App Attest.

        - `type: optional "attested_device_actor"`

          default: attested_device_actor

        - `external_client_id: string`

        - `kid_hash: string`

        - `ip_address: optional string or null`

        - `user_agent: optional string or null`

    - `id: optional string`

      Unique identifier for the activity e.g. 'activity_abcd1234'

    - `created_at: optional string`

      When this activity occurred.

      format: date-time

    - `current_value: optional boolean or null`

      Setting value immediately after this change

    - `organization_id: optional string or null`

      Organization ID this activity is associated with

    - `organization_uuid: optional string or null`

      Organization UUID where the activity occurred. Null when the activity is not tied to an organization (for example, login and logout events or calls to the Compliance API).

    - `previous_value: optional boolean or null`

      Setting value immediately before this change

  - `OrgChatCoworkUnifiedEnabled object`

    The organization's setting for the unified Chat and Cowork experience was turned on.

    - `type: optional "org_chat_cowork_unified_enabled"`

      default: org_chat_cowork_unified_enabled

    - `actor: APIActor or UserActor or UnauthenticatedUserActor or 9 more`

      - `APIActor object`

        - `type: optional "api_actor"`

          default: api_actor

        - `api_key_id: string`

        - `ip_address: string`

        - `user_agent: string`

      - `UserActor object`

        - `type: optional "user_actor"`

          default: user_actor

        - `email_address: string`

          format: email

        - `ip_address: string`

        - `user_agent: string`

        - `user_id: string`

      - `UnauthenticatedUserActor object`

        - `type: optional "unauthenticated_user_actor"`

          default: unauthenticated_user_actor

        - `ip_address: string`

        - `user_agent: string`

        - `unauthenticated_email_address: optional string or null`

          format: email

      - `AnthropicActor object`

        - `type: optional "anthropic_actor"`

          default: anthropic_actor

        - `email_address: optional string or null`

          format: email

      - `SystemActor object`

        Automated background processing performed by Anthropic systems, acting
        without a user or customer credential.

        - `type: optional "system_actor"`

          default: system_actor

        - `service: optional string or null`

          Name of the automated process that performed the action, when known.

      - `AgentActor object`

        An agent acting under its own identity rather than a user's.

        - `type: optional "agent_actor"`

          default: agent_actor

        - `agent_id: string`

          The agent's ID, such as "cagt_01HX...".

      - `AdminAPIKeyActor object`

        - `type: optional "admin_api_key_actor"`

          default: admin_api_key_actor

        - `admin_api_key_id: string`

        - `ip_address: string`

        - `user_agent: string`

      - `ServiceAccountActor object`

        - `type: optional "service_account_actor"`

          default: service_account_actor

        - `ip_address: string`

        - `service_account_id: string`

        - `user_agent: string`

      - `ScimDirectorySyncActor object`

        - `type: optional "scim_directory_sync_actor"`

          default: scim_directory_sync_actor

        - `directory_id: string`

        - `workos_event_id: string`

        - `idp_connection_type: optional string or null`

      - `FederatedIdentityActor object`

        A federated external workload authenticated via a verified OIDC token.

        Carries the verified issuer, subject, and audience claims from the
        presented JWT.

        - `type: optional "federated_identity_actor"`

          default: federated_identity_actor

        - `issuer: string`

        - `subject: string`

        - `audience: optional array of string`

        - `ip_address: optional string or null`

        - `user_agent: optional string or null`

      - `FederatedActor object`

        An external identity asserted by a trusted provider — a cloud-provider
        gateway or a customer-registered federation issuer — acting without an
        Anthropic-provisioned account or service account.

        - `type: optional "federated_actor"`

          default: federated_actor

        - `provider: Aws or Azure or Gcp or Oidc`

          - `Aws object`

            Asserting party: the AWS account the organization is bound to.

            - `type: optional "aws"`

              default: aws

            - `account_id: string`

            - `signed_principal: string`

              The AWS-signed ARN of the IAM principal that requested the token.

          - `Azure object`

            Asserting party: the Azure subscription the organization is bound to.

            - `type: optional "azure"`

              default: azure

            - `subscription_id: string`

          - `Gcp object`

            Asserting party: the GCP project the organization is bound to.

            - `type: optional "gcp"`

              default: gcp

            - `project_number: string`

          - `Oidc object`

            Asserting party: a customer-registered OIDC federation issuer.

            - `type: optional "oidc"`

              default: oidc

            - `issuer: optional string or null`

              The federation issuer's URL. Null when the presented credential failed verification.

        - `ip_address: optional string or null`

        - `subject: optional string or null`

          The provider's verified identifier for the caller; its form depends on the provider.

        - `user_agent: optional string or null`

      - `AttestedDeviceActor object`

        An attested mobile device authenticated via Apple App Attest.

        - `type: optional "attested_device_actor"`

          default: attested_device_actor

        - `external_client_id: string`

        - `kid_hash: string`

        - `ip_address: optional string or null`

        - `user_agent: optional string or null`

    - `id: optional string`

      Unique identifier for the activity e.g. 'activity_abcd1234'

    - `created_at: optional string`

      When this activity occurred.

      format: date-time

    - `current_value: optional boolean or null`

      Setting value immediately after this change

    - `organization_id: optional string or null`

      Organization ID this activity is associated with

    - `organization_uuid: optional string or null`

      Organization UUID where the activity occurred. Null when the activity is not tied to an organization (for example, login and logout events or calls to the Compliance API).

    - `previous_value: optional boolean or null`

      Setting value immediately before this change

  - `OrgClaudeCodeDataSharingDisabled object`

    Organization Claude Code data sharing was disabled.

    - `type: optional "org_claude_code_data_sharing_disabled"`

      default: org_claude_code_data_sharing_disabled

    - `actor: APIActor or UserActor or UnauthenticatedUserActor or 9 more`

      - `APIActor object`

        - `type: optional "api_actor"`

          default: api_actor

        - `api_key_id: string`

        - `ip_address: string`

        - `user_agent: string`

      - `UserActor object`

        - `type: optional "user_actor"`

          default: user_actor

        - `email_address: string`

          format: email

        - `ip_address: string`

        - `user_agent: string`

        - `user_id: string`

      - `UnauthenticatedUserActor object`

        - `type: optional "unauthenticated_user_actor"`

          default: unauthenticated_user_actor

        - `ip_address: string`

        - `user_agent: string`

        - `unauthenticated_email_address: optional string or null`

          format: email

      - `AnthropicActor object`

        - `type: optional "anthropic_actor"`

          default: anthropic_actor

        - `email_address: optional string or null`

          format: email

      - `SystemActor object`

        Automated background processing performed by Anthropic systems, acting
        without a user or customer credential.

        - `type: optional "system_actor"`

          default: system_actor

        - `service: optional string or null`

          Name of the automated process that performed the action, when known.

      - `AgentActor object`

        An agent acting under its own identity rather than a user's.

        - `type: optional "agent_actor"`

          default: agent_actor

        - `agent_id: string`

          The agent's ID, such as "cagt_01HX...".

      - `AdminAPIKeyActor object`

        - `type: optional "admin_api_key_actor"`

          default: admin_api_key_actor

        - `admin_api_key_id: string`

        - `ip_address: string`

        - `user_agent: string`

      - `ServiceAccountActor object`

        - `type: optional "service_account_actor"`

          default: service_account_actor

        - `ip_address: string`

        - `service_account_id: string`

        - `user_agent: string`

      - `ScimDirectorySyncActor object`

        - `type: optional "scim_directory_sync_actor"`

          default: scim_directory_sync_actor

        - `directory_id: string`

        - `workos_event_id: string`

        - `idp_connection_type: optional string or null`

      - `FederatedIdentityActor object`

        A federated external workload authenticated via a verified OIDC token.

        Carries the verified issuer, subject, and audience claims from the
        presented JWT.

        - `type: optional "federated_identity_actor"`

          default: federated_identity_actor

        - `issuer: string`

        - `subject: string`

        - `audience: optional array of string`

        - `ip_address: optional string or null`

        - `user_agent: optional string or null`

      - `FederatedActor object`

        An external identity asserted by a trusted provider — a cloud-provider
        gateway or a customer-registered federation issuer — acting without an
        Anthropic-provisioned account or service account.

        - `type: optional "federated_actor"`

          default: federated_actor

        - `provider: Aws or Azure or Gcp or Oidc`

          - `Aws object`

            Asserting party: the AWS account the organization is bound to.

            - `type: optional "aws"`

              default: aws

            - `account_id: string`

            - `signed_principal: string`

              The AWS-signed ARN of the IAM principal that requested the token.

          - `Azure object`

            Asserting party: the Azure subscription the organization is bound to.

            - `type: optional "azure"`

              default: azure

            - `subscription_id: string`

          - `Gcp object`

            Asserting party: the GCP project the organization is bound to.

            - `type: optional "gcp"`

              default: gcp

            - `project_number: string`

          - `Oidc object`

            Asserting party: a customer-registered OIDC federation issuer.

            - `type: optional "oidc"`

              default: oidc

            - `issuer: optional string or null`

              The federation issuer's URL. Null when the presented credential failed verification.

        - `ip_address: optional string or null`

        - `subject: optional string or null`

          The provider's verified identifier for the caller; its form depends on the provider.

        - `user_agent: optional string or null`

      - `AttestedDeviceActor object`

        An attested mobile device authenticated via Apple App Attest.

        - `type: optional "attested_device_actor"`

          default: attested_device_actor

        - `external_client_id: string`

        - `kid_hash: string`

        - `ip_address: optional string or null`

        - `user_agent: optional string or null`

    - `id: optional string`

      Unique identifier for the activity e.g. 'activity_abcd1234'

    - `created_at: optional string`

      When this activity occurred.

      format: date-time

    - `current_value: optional boolean or null`

      Setting value immediately after this change

    - `organization_id: optional string or null`

      Organization ID this activity is associated with

    - `organization_uuid: optional string or null`

      Organization UUID where the activity occurred. Null when the activity is not tied to an organization (for example, login and logout events or calls to the Compliance API).

    - `previous_value: optional boolean or null`

      Setting value immediately before this change

  - `OrgClaudeCodeDataSharingEnabled object`

    Organization Claude Code data sharing was enabled.

    - `type: optional "org_claude_code_data_sharing_enabled"`

      default: org_claude_code_data_sharing_enabled

    - `actor: APIActor or UserActor or UnauthenticatedUserActor or 9 more`

      - `APIActor object`

        - `type: optional "api_actor"`

          default: api_actor

        - `api_key_id: string`

        - `ip_address: string`

        - `user_agent: string`

      - `UserActor object`

        - `type: optional "user_actor"`

          default: user_actor

        - `email_address: string`

          format: email

        - `ip_address: string`

        - `user_agent: string`

        - `user_id: string`

      - `UnauthenticatedUserActor object`

        - `type: optional "unauthenticated_user_actor"`

          default: unauthenticated_user_actor

        - `ip_address: string`

        - `user_agent: string`

        - `unauthenticated_email_address: optional string or null`

          format: email

      - `AnthropicActor object`

        - `type: optional "anthropic_actor"`

          default: anthropic_actor

        - `email_address: optional string or null`

          format: email

      - `SystemActor object`

        Automated background processing performed by Anthropic systems, acting
        without a user or customer credential.

        - `type: optional "system_actor"`

          default: system_actor

        - `service: optional string or null`

          Name of the automated process that performed the action, when known.

      - `AgentActor object`

        An agent acting under its own identity rather than a user's.

        - `type: optional "agent_actor"`

          default: agent_actor

        - `agent_id: string`

          The agent's ID, such as "cagt_01HX...".

      - `AdminAPIKeyActor object`

        - `type: optional "admin_api_key_actor"`

          default: admin_api_key_actor

        - `admin_api_key_id: string`

        - `ip_address: string`

        - `user_agent: string`

      - `ServiceAccountActor object`

        - `type: optional "service_account_actor"`

          default: service_account_actor

        - `ip_address: string`

        - `service_account_id: string`

        - `user_agent: string`

      - `ScimDirectorySyncActor object`

        - `type: optional "scim_directory_sync_actor"`

          default: scim_directory_sync_actor

        - `directory_id: string`

        - `workos_event_id: string`

        - `idp_connection_type: optional string or null`

      - `FederatedIdentityActor object`

        A federated external workload authenticated via a verified OIDC token.

        Carries the verified issuer, subject, and audience claims from the
        presented JWT.

        - `type: optional "federated_identity_actor"`

          default: federated_identity_actor

        - `issuer: string`

        - `subject: string`

        - `audience: optional array of string`

        - `ip_address: optional string or null`

        - `user_agent: optional string or null`

      - `FederatedActor object`

        An external identity asserted by a trusted provider — a cloud-provider
        gateway or a customer-registered federation issuer — acting without an
        Anthropic-provisioned account or service account.

        - `type: optional "federated_actor"`

          default: federated_actor

        - `provider: Aws or Azure or Gcp or Oidc`

          - `Aws object`

            Asserting party: the AWS account the organization is bound to.

            - `type: optional "aws"`

              default: aws

            - `account_id: string`

            - `signed_principal: string`

              The AWS-signed ARN of the IAM principal that requested the token.

          - `Azure object`

            Asserting party: the Azure subscription the organization is bound to.

            - `type: optional "azure"`

              default: azure

            - `subscription_id: string`

          - `Gcp object`

            Asserting party: the GCP project the organization is bound to.

            - `type: optional "gcp"`

              default: gcp

            - `project_number: string`

          - `Oidc object`

            Asserting party: a customer-registered OIDC federation issuer.

            - `type: optional "oidc"`

              default: oidc

            - `issuer: optional string or null`

              The federation issuer's URL. Null when the presented credential failed verification.

        - `ip_address: optional string or null`

        - `subject: optional string or null`

          The provider's verified identifier for the caller; its form depends on the provider.

        - `user_agent: optional string or null`

      - `AttestedDeviceActor object`

        An attested mobile device authenticated via Apple App Attest.

        - `type: optional "attested_device_actor"`

          default: attested_device_actor

        - `external_client_id: string`

        - `kid_hash: string`

        - `ip_address: optional string or null`

        - `user_agent: optional string or null`

    - `id: optional string`

      Unique identifier for the activity e.g. 'activity_abcd1234'

    - `created_at: optional string`

      When this activity occurred.

      format: date-time

    - `current_value: optional boolean or null`

      Setting value immediately after this change

    - `organization_id: optional string or null`

      Organization ID this activity is associated with

    - `organization_uuid: optional string or null`

      Organization UUID where the activity occurred. Null when the activity is not tied to an organization (for example, login and logout events or calls to the Compliance API).

    - `previous_value: optional boolean or null`

      Setting value immediately before this change

  - `OrgClaudeCodeDesktopDisabled object`

    Organization Claude Code Desktop was disabled.

    - `type: optional "org_claude_code_desktop_disabled"`

      default: org_claude_code_desktop_disabled

    - `actor: APIActor or UserActor or UnauthenticatedUserActor or 9 more`

      - `APIActor object`

        - `type: optional "api_actor"`

          default: api_actor

        - `api_key_id: string`

        - `ip_address: string`

        - `user_agent: string`

      - `UserActor object`

        - `type: optional "user_actor"`

          default: user_actor

        - `email_address: string`

          format: email

        - `ip_address: string`

        - `user_agent: string`

        - `user_id: string`

      - `UnauthenticatedUserActor object`

        - `type: optional "unauthenticated_user_actor"`

          default: unauthenticated_user_actor

        - `ip_address: string`

        - `user_agent: string`

        - `unauthenticated_email_address: optional string or null`

          format: email

      - `AnthropicActor object`

        - `type: optional "anthropic_actor"`

          default: anthropic_actor

        - `email_address: optional string or null`

          format: email

      - `SystemActor object`

        Automated background processing performed by Anthropic systems, acting
        without a user or customer credential.

        - `type: optional "system_actor"`

          default: system_actor

        - `service: optional string or null`

          Name of the automated process that performed the action, when known.

      - `AgentActor object`

        An agent acting under its own identity rather than a user's.

        - `type: optional "agent_actor"`

          default: agent_actor

        - `agent_id: string`

          The agent's ID, such as "cagt_01HX...".

      - `AdminAPIKeyActor object`

        - `type: optional "admin_api_key_actor"`

          default: admin_api_key_actor

        - `admin_api_key_id: string`

        - `ip_address: string`

        - `user_agent: string`

      - `ServiceAccountActor object`

        - `type: optional "service_account_actor"`

          default: service_account_actor

        - `ip_address: string`

        - `service_account_id: string`

        - `user_agent: string`

      - `ScimDirectorySyncActor object`

        - `type: optional "scim_directory_sync_actor"`

          default: scim_directory_sync_actor

        - `directory_id: string`

        - `workos_event_id: string`

        - `idp_connection_type: optional string or null`

      - `FederatedIdentityActor object`

        A federated external workload authenticated via a verified OIDC token.

        Carries the verified issuer, subject, and audience claims from the
        presented JWT.

        - `type: optional "federated_identity_actor"`

          default: federated_identity_actor

        - `issuer: string`

        - `subject: string`

        - `audience: optional array of string`

        - `ip_address: optional string or null`

        - `user_agent: optional string or null`

      - `FederatedActor object`

        An external identity asserted by a trusted provider — a cloud-provider
        gateway or a customer-registered federation issuer — acting without an
        Anthropic-provisioned account or service account.

        - `type: optional "federated_actor"`

          default: federated_actor

        - `provider: Aws or Azure or Gcp or Oidc`

          - `Aws object`

            Asserting party: the AWS account the organization is bound to.

            - `type: optional "aws"`

              default: aws

            - `account_id: string`

            - `signed_principal: string`

              The AWS-signed ARN of the IAM principal that requested the token.

          - `Azure object`

            Asserting party: the Azure subscription the organization is bound to.

            - `type: optional "azure"`

              default: azure

            - `subscription_id: string`

          - `Gcp object`

            Asserting party: the GCP project the organization is bound to.

            - `type: optional "gcp"`

              default: gcp

            - `project_number: string`

          - `Oidc object`

            Asserting party: a customer-registered OIDC federation issuer.

            - `type: optional "oidc"`

              default: oidc

            - `issuer: optional string or null`

              The federation issuer's URL. Null when the presented credential failed verification.

        - `ip_address: optional string or null`

        - `subject: optional string or null`

          The provider's verified identifier for the caller; its form depends on the provider.

        - `user_agent: optional string or null`

      - `AttestedDeviceActor object`

        An attested mobile device authenticated via Apple App Attest.

        - `type: optional "attested_device_actor"`

          default: attested_device_actor

        - `external_client_id: string`

        - `kid_hash: string`

        - `ip_address: optional string or null`

        - `user_agent: optional string or null`

    - `id: optional string`

      Unique identifier for the activity e.g. 'activity_abcd1234'

    - `created_at: optional string`

      When this activity occurred.

      format: date-time

    - `current_value: optional boolean or null`

      Setting value immediately after this change

    - `organization_id: optional string or null`

      Organization ID this activity is associated with

    - `organization_uuid: optional string or null`

      Organization UUID where the activity occurred. Null when the activity is not tied to an organization (for example, login and logout events or calls to the Compliance API).

    - `previous_value: optional boolean or null`

      Setting value immediately before this change

  - `OrgClaudeCodeDesktopEnabled object`

    Organization Claude Code Desktop was enabled.

    - `type: optional "org_claude_code_desktop_enabled"`

      default: org_claude_code_desktop_enabled

    - `actor: APIActor or UserActor or UnauthenticatedUserActor or 9 more`

      - `APIActor object`

        - `type: optional "api_actor"`

          default: api_actor

        - `api_key_id: string`

        - `ip_address: string`

        - `user_agent: string`

      - `UserActor object`

        - `type: optional "user_actor"`

          default: user_actor

        - `email_address: string`

          format: email

        - `ip_address: string`

        - `user_agent: string`

        - `user_id: string`

      - `UnauthenticatedUserActor object`

        - `type: optional "unauthenticated_user_actor"`

          default: unauthenticated_user_actor

        - `ip_address: string`

        - `user_agent: string`

        - `unauthenticated_email_address: optional string or null`

          format: email

      - `AnthropicActor object`

        - `type: optional "anthropic_actor"`

          default: anthropic_actor

        - `email_address: optional string or null`

          format: email

      - `SystemActor object`

        Automated background processing performed by Anthropic systems, acting
        without a user or customer credential.

        - `type: optional "system_actor"`

          default: system_actor

        - `service: optional string or null`

          Name of the automated process that performed the action, when known.

      - `AgentActor object`

        An agent acting under its own identity rather than a user's.

        - `type: optional "agent_actor"`

          default: agent_actor

        - `agent_id: string`

          The agent's ID, such as "cagt_01HX...".

      - `AdminAPIKeyActor object`

        - `type: optional "admin_api_key_actor"`

          default: admin_api_key_actor

        - `admin_api_key_id: string`

        - `ip_address: string`

        - `user_agent: string`

      - `ServiceAccountActor object`

        - `type: optional "service_account_actor"`

          default: service_account_actor

        - `ip_address: string`

        - `service_account_id: string`

        - `user_agent: string`

      - `ScimDirectorySyncActor object`

        - `type: optional "scim_directory_sync_actor"`

          default: scim_directory_sync_actor

        - `directory_id: string`

        - `workos_event_id: string`

        - `idp_connection_type: optional string or null`

      - `FederatedIdentityActor object`

        A federated external workload authenticated via a verified OIDC token.

        Carries the verified issuer, subject, and audience claims from the
        presented JWT.

        - `type: optional "federated_identity_actor"`

          default: federated_identity_actor

        - `issuer: string`

        - `subject: string`

        - `audience: optional array of string`

        - `ip_address: optional string or null`

        - `user_agent: optional string or null`

      - `FederatedActor object`

        An external identity asserted by a trusted provider — a cloud-provider
        gateway or a customer-registered federation issuer — acting without an
        Anthropic-provisioned account or service account.

        - `type: optional "federated_actor"`

          default: federated_actor

        - `provider: Aws or Azure or Gcp or Oidc`

          - `Aws object`

            Asserting party: the AWS account the organization is bound to.

            - `type: optional "aws"`

              default: aws

            - `account_id: string`

            - `signed_principal: string`

              The AWS-signed ARN of the IAM principal that requested the token.

          - `Azure object`

            Asserting party: the Azure subscription the organization is bound to.

            - `type: optional "azure"`

              default: azure

            - `subscription_id: string`

          - `Gcp object`

            Asserting party: the GCP project the organization is bound to.

            - `type: optional "gcp"`

              default: gcp

            - `project_number: string`

          - `Oidc object`

            Asserting party: a customer-registered OIDC federation issuer.

            - `type: optional "oidc"`

              default: oidc

            - `issuer: optional string or null`

              The federation issuer's URL. Null when the presented credential failed verification.

        - `ip_address: optional string or null`

        - `subject: optional string or null`

          The provider's verified identifier for the caller; its form depends on the provider.

        - `user_agent: optional string or null`

      - `AttestedDeviceActor object`

        An attested mobile device authenticated via Apple App Attest.

        - `type: optional "attested_device_actor"`

          default: attested_device_actor

        - `external_client_id: string`

        - `kid_hash: string`

        - `ip_address: optional string or null`

        - `user_agent: optional string or null`

    - `id: optional string`

      Unique identifier for the activity e.g. 'activity_abcd1234'

    - `created_at: optional string`

      When this activity occurred.

      format: date-time

    - `current_value: optional boolean or null`

      Setting value immediately after this change

    - `organization_id: optional string or null`

      Organization ID this activity is associated with

    - `organization_uuid: optional string or null`

      Organization UUID where the activity occurred. Null when the activity is not tied to an organization (for example, login and logout events or calls to the Compliance API).

    - `previous_value: optional boolean or null`

      Setting value immediately before this change

  - `OrgClaudeCodeManagedSettingsAssignmentDeactivated object`

    A group with an assigned Claude Code managed-settings profile was deleted, so the profile no longer applies through that group.

    - `type: optional "org_claude_code_managed_settings_assignment_deactivated"`

      default: org_claude_code_managed_settings_assignment_deactivated

    - `actor: APIActor or UserActor or UnauthenticatedUserActor or 9 more`

      - `APIActor object`

        - `type: optional "api_actor"`

          default: api_actor

        - `api_key_id: string`

        - `ip_address: string`

        - `user_agent: string`

      - `UserActor object`

        - `type: optional "user_actor"`

          default: user_actor

        - `email_address: string`

          format: email

        - `ip_address: string`

        - `user_agent: string`

        - `user_id: string`

      - `UnauthenticatedUserActor object`

        - `type: optional "unauthenticated_user_actor"`

          default: unauthenticated_user_actor

        - `ip_address: string`

        - `user_agent: string`

        - `unauthenticated_email_address: optional string or null`

          format: email

      - `AnthropicActor object`

        - `type: optional "anthropic_actor"`

          default: anthropic_actor

        - `email_address: optional string or null`

          format: email

      - `SystemActor object`

        Automated background processing performed by Anthropic systems, acting
        without a user or customer credential.

        - `type: optional "system_actor"`

          default: system_actor

        - `service: optional string or null`

          Name of the automated process that performed the action, when known.

      - `AgentActor object`

        An agent acting under its own identity rather than a user's.

        - `type: optional "agent_actor"`

          default: agent_actor

        - `agent_id: string`

          The agent's ID, such as "cagt_01HX...".

      - `AdminAPIKeyActor object`

        - `type: optional "admin_api_key_actor"`

          default: admin_api_key_actor

        - `admin_api_key_id: string`

        - `ip_address: string`

        - `user_agent: string`

      - `ServiceAccountActor object`

        - `type: optional "service_account_actor"`

          default: service_account_actor

        - `ip_address: string`

        - `service_account_id: string`

        - `user_agent: string`

      - `ScimDirectorySyncActor object`

        - `type: optional "scim_directory_sync_actor"`

          default: scim_directory_sync_actor

        - `directory_id: string`

        - `workos_event_id: string`

        - `idp_connection_type: optional string or null`

      - `FederatedIdentityActor object`

        A federated external workload authenticated via a verified OIDC token.

        Carries the verified issuer, subject, and audience claims from the
        presented JWT.

        - `type: optional "federated_identity_actor"`

          default: federated_identity_actor

        - `issuer: string`

        - `subject: string`

        - `audience: optional array of string`

        - `ip_address: optional string or null`

        - `user_agent: optional string or null`

      - `FederatedActor object`

        An external identity asserted by a trusted provider — a cloud-provider
        gateway or a customer-registered federation issuer — acting without an
        Anthropic-provisioned account or service account.

        - `type: optional "federated_actor"`

          default: federated_actor

        - `provider: Aws or Azure or Gcp or Oidc`

          - `Aws object`

            Asserting party: the AWS account the organization is bound to.

            - `type: optional "aws"`

              default: aws

            - `account_id: string`

            - `signed_principal: string`

              The AWS-signed ARN of the IAM principal that requested the token.

          - `Azure object`

            Asserting party: the Azure subscription the organization is bound to.

            - `type: optional "azure"`

              default: azure

            - `subscription_id: string`

          - `Gcp object`

            Asserting party: the GCP project the organization is bound to.

            - `type: optional "gcp"`

              default: gcp

            - `project_number: string`

          - `Oidc object`

            Asserting party: a customer-registered OIDC federation issuer.

            - `type: optional "oidc"`

              default: oidc

            - `issuer: optional string or null`

              The federation issuer's URL. Null when the presented credential failed verification.

        - `ip_address: optional string or null`

        - `subject: optional string or null`

          The provider's verified identifier for the caller; its form depends on the provider.

        - `user_agent: optional string or null`

      - `AttestedDeviceActor object`

        An attested mobile device authenticated via Apple App Attest.

        - `type: optional "attested_device_actor"`

          default: attested_device_actor

        - `external_client_id: string`

        - `kid_hash: string`

        - `ip_address: optional string or null`

        - `user_agent: optional string or null`

    - `group_id: string`

      Tagged ID (rbac_group_...) of the deleted group.

    - `profile_id: string`

      Tagged ID (cmsp_...) of the profile that was assigned to the group.

    - `id: optional string`

      Unique identifier for the activity e.g. 'activity_abcd1234'

    - `created_at: optional string`

      When this activity occurred.

      format: date-time

    - `organization_id: optional string or null`

      Organization ID this activity is associated with

    - `organization_uuid: optional string or null`

      Organization UUID where the activity occurred. Null when the activity is not tied to an organization (for example, login and logout events or calls to the Compliance API).

    - `rank: optional number or null`

      The group's place in the ranked list of assignments, where 0 is first.

  - `OrgClaudeCodeManagedSettingsAssignmentsUpdated object`

    The organization's Claude Code group-based managed-settings assignment list was replaced: the ranked mapping of user groups to settings profiles, and the optional catch-all profile for users in no listed group.

    - `type: optional "org_claude_code_managed_settings_assignments_updated"`

      default: org_claude_code_managed_settings_assignments_updated

    - `actor: APIActor or UserActor or UnauthenticatedUserActor or 9 more`

      - `APIActor object`

        - `type: optional "api_actor"`

          default: api_actor

        - `api_key_id: string`

        - `ip_address: string`

        - `user_agent: string`

      - `UserActor object`

        - `type: optional "user_actor"`

          default: user_actor

        - `email_address: string`

          format: email

        - `ip_address: string`

        - `user_agent: string`

        - `user_id: string`

      - `UnauthenticatedUserActor object`

        - `type: optional "unauthenticated_user_actor"`

          default: unauthenticated_user_actor

        - `ip_address: string`

        - `user_agent: string`

        - `unauthenticated_email_address: optional string or null`

          format: email

      - `AnthropicActor object`

        - `type: optional "anthropic_actor"`

          default: anthropic_actor

        - `email_address: optional string or null`

          format: email

      - `SystemActor object`

        Automated background processing performed by Anthropic systems, acting
        without a user or customer credential.

        - `type: optional "system_actor"`

          default: system_actor

        - `service: optional string or null`

          Name of the automated process that performed the action, when known.

      - `AgentActor object`

        An agent acting under its own identity rather than a user's.

        - `type: optional "agent_actor"`

          default: agent_actor

        - `agent_id: string`

          The agent's ID, such as "cagt_01HX...".

      - `AdminAPIKeyActor object`

        - `type: optional "admin_api_key_actor"`

          default: admin_api_key_actor

        - `admin_api_key_id: string`

        - `ip_address: string`

        - `user_agent: string`

      - `ServiceAccountActor object`

        - `type: optional "service_account_actor"`

          default: service_account_actor

        - `ip_address: string`

        - `service_account_id: string`

        - `user_agent: string`

      - `ScimDirectorySyncActor object`

        - `type: optional "scim_directory_sync_actor"`

          default: scim_directory_sync_actor

        - `directory_id: string`

        - `workos_event_id: string`

        - `idp_connection_type: optional string or null`

      - `FederatedIdentityActor object`

        A federated external workload authenticated via a verified OIDC token.

        Carries the verified issuer, subject, and audience claims from the
        presented JWT.

        - `type: optional "federated_identity_actor"`

          default: federated_identity_actor

        - `issuer: string`

        - `subject: string`

        - `audience: optional array of string`

        - `ip_address: optional string or null`

        - `user_agent: optional string or null`

      - `FederatedActor object`

        An external identity asserted by a trusted provider — a cloud-provider
        gateway or a customer-registered federation issuer — acting without an
        Anthropic-provisioned account or service account.

        - `type: optional "federated_actor"`

          default: federated_actor

        - `provider: Aws or Azure or Gcp or Oidc`

          - `Aws object`

            Asserting party: the AWS account the organization is bound to.

            - `type: optional "aws"`

              default: aws

            - `account_id: string`

            - `signed_principal: string`

              The AWS-signed ARN of the IAM principal that requested the token.

          - `Azure object`

            Asserting party: the Azure subscription the organization is bound to.

            - `type: optional "azure"`

              default: azure

            - `subscription_id: string`

          - `Gcp object`

            Asserting party: the GCP project the organization is bound to.

            - `type: optional "gcp"`

              default: gcp

            - `project_number: string`

          - `Oidc object`

            Asserting party: a customer-registered OIDC federation issuer.

            - `type: optional "oidc"`

              default: oidc

            - `issuer: optional string or null`

              The federation issuer's URL. Null when the presented credential failed verification.

        - `ip_address: optional string or null`

        - `subject: optional string or null`

          The provider's verified identifier for the caller; its form depends on the provider.

        - `user_agent: optional string or null`

      - `AttestedDeviceActor object`

        An attested mobile device authenticated via Apple App Attest.

        - `type: optional "attested_device_actor"`

          default: attested_device_actor

        - `external_client_id: string`

        - `kid_hash: string`

        - `ip_address: optional string or null`

        - `user_agent: optional string or null`

    - `id: optional string`

      Unique identifier for the activity e.g. 'activity_abcd1234'

    - `catch_all_profile_id: optional string or null`

      Tagged ID (cmsp_...) of the profile applied to users in no listed group; unset when the list has no catch-all.

    - `created_at: optional string`

      When this activity occurred.

      format: date-time

    - `current_list_etag: optional string or null`

      The assignment list's version tag immediately after this change.

    - `organization_id: optional string or null`

      Organization ID this activity is associated with

    - `organization_uuid: optional string or null`

      Organization UUID where the activity occurred. Null when the activity is not tied to an organization (for example, login and logout events or calls to the Compliance API).

    - `previous_list_etag: optional string or null`

      The assignment list's version tag immediately before this change.

    - `ranked: optional array of object`

      The new ranked list, in rank order.

      - `group_id: string`

        Tagged ID (rbac_group_...) of the user group.

      - `profile_id: string`

        Tagged ID (cmsp_...) of the settings profile.

  - `OrgClaudeCodeManagedSettingsModeUpdated object`

    The organization's Claude Code managed-settings serving mode was switched between the single organization-wide settings document and group-based profiles.

    - `type: optional "org_claude_code_managed_settings_mode_updated"`

      default: org_claude_code_managed_settings_mode_updated

    - `actor: APIActor or UserActor or UnauthenticatedUserActor or 9 more`

      - `APIActor object`

        - `type: optional "api_actor"`

          default: api_actor

        - `api_key_id: string`

        - `ip_address: string`

        - `user_agent: string`

      - `UserActor object`

        - `type: optional "user_actor"`

          default: user_actor

        - `email_address: string`

          format: email

        - `ip_address: string`

        - `user_agent: string`

        - `user_id: string`

      - `UnauthenticatedUserActor object`

        - `type: optional "unauthenticated_user_actor"`

          default: unauthenticated_user_actor

        - `ip_address: string`

        - `user_agent: string`

        - `unauthenticated_email_address: optional string or null`

          format: email

      - `AnthropicActor object`

        - `type: optional "anthropic_actor"`

          default: anthropic_actor

        - `email_address: optional string or null`

          format: email

      - `SystemActor object`

        Automated background processing performed by Anthropic systems, acting
        without a user or customer credential.

        - `type: optional "system_actor"`

          default: system_actor

        - `service: optional string or null`

          Name of the automated process that performed the action, when known.

      - `AgentActor object`

        An agent acting under its own identity rather than a user's.

        - `type: optional "agent_actor"`

          default: agent_actor

        - `agent_id: string`

          The agent's ID, such as "cagt_01HX...".

      - `AdminAPIKeyActor object`

        - `type: optional "admin_api_key_actor"`

          default: admin_api_key_actor

        - `admin_api_key_id: string`

        - `ip_address: string`

        - `user_agent: string`

      - `ServiceAccountActor object`

        - `type: optional "service_account_actor"`

          default: service_account_actor

        - `ip_address: string`

        - `service_account_id: string`

        - `user_agent: string`

      - `ScimDirectorySyncActor object`

        - `type: optional "scim_directory_sync_actor"`

          default: scim_directory_sync_actor

        - `directory_id: string`

        - `workos_event_id: string`

        - `idp_connection_type: optional string or null`

      - `FederatedIdentityActor object`

        A federated external workload authenticated via a verified OIDC token.

        Carries the verified issuer, subject, and audience claims from the
        presented JWT.

        - `type: optional "federated_identity_actor"`

          default: federated_identity_actor

        - `issuer: string`

        - `subject: string`

        - `audience: optional array of string`

        - `ip_address: optional string or null`

        - `user_agent: optional string or null`

      - `FederatedActor object`

        An external identity asserted by a trusted provider — a cloud-provider
        gateway or a customer-registered federation issuer — acting without an
        Anthropic-provisioned account or service account.

        - `type: optional "federated_actor"`

          default: federated_actor

        - `provider: Aws or Azure or Gcp or Oidc`

          - `Aws object`

            Asserting party: the AWS account the organization is bound to.

            - `type: optional "aws"`

              default: aws

            - `account_id: string`

            - `signed_principal: string`

              The AWS-signed ARN of the IAM principal that requested the token.

          - `Azure object`

            Asserting party: the Azure subscription the organization is bound to.

            - `type: optional "azure"`

              default: azure

            - `subscription_id: string`

          - `Gcp object`

            Asserting party: the GCP project the organization is bound to.

            - `type: optional "gcp"`

              default: gcp

            - `project_number: string`

          - `Oidc object`

            Asserting party: a customer-registered OIDC federation issuer.

            - `type: optional "oidc"`

              default: oidc

            - `issuer: optional string or null`

              The federation issuer's URL. Null when the presented credential failed verification.

        - `ip_address: optional string or null`

        - `subject: optional string or null`

          The provider's verified identifier for the caller; its form depends on the provider.

        - `user_agent: optional string or null`

      - `AttestedDeviceActor object`

        An attested mobile device authenticated via Apple App Attest.

        - `type: optional "attested_device_actor"`

          default: attested_device_actor

        - `external_client_id: string`

        - `kid_hash: string`

        - `ip_address: optional string or null`

        - `user_agent: optional string or null`

    - `current_mode: "group_based" or "org_level" or "unspecified"`

      The serving mode immediately after this change.

      - `"group_based"`

      - `"org_level"`

      - `"unspecified"`

    - `previous_mode: "group_based" or "org_level" or "unspecified"`

      The serving mode immediately before this change.

      - `"group_based"`

      - `"org_level"`

      - `"unspecified"`

    - `id: optional string`

      Unique identifier for the activity e.g. 'activity_abcd1234'

    - `created_at: optional string`

      When this activity occurred.

      format: date-time

    - `organization_id: optional string or null`

      Organization ID this activity is associated with

    - `organization_uuid: optional string or null`

      Organization UUID where the activity occurred. Null when the activity is not tied to an organization (for example, login and logout events or calls to the Compliance API).

  - `OrgClaudeCodeManagedSettingsProfileCreated object`

    A Claude Code managed-settings profile was created for the organization. Profile contents are referenced by identifier and version; the settings document itself is not part of the activity record.

    - `type: optional "org_claude_code_managed_settings_profile_created"`

      default: org_claude_code_managed_settings_profile_created

    - `actor: APIActor or UserActor or UnauthenticatedUserActor or 9 more`

      - `APIActor object`

        - `type: optional "api_actor"`

          default: api_actor

        - `api_key_id: string`

        - `ip_address: string`

        - `user_agent: string`

      - `UserActor object`

        - `type: optional "user_actor"`

          default: user_actor

        - `email_address: string`

          format: email

        - `ip_address: string`

        - `user_agent: string`

        - `user_id: string`

      - `UnauthenticatedUserActor object`

        - `type: optional "unauthenticated_user_actor"`

          default: unauthenticated_user_actor

        - `ip_address: string`

        - `user_agent: string`

        - `unauthenticated_email_address: optional string or null`

          format: email

      - `AnthropicActor object`

        - `type: optional "anthropic_actor"`

          default: anthropic_actor

        - `email_address: optional string or null`

          format: email

      - `SystemActor object`

        Automated background processing performed by Anthropic systems, acting
        without a user or customer credential.

        - `type: optional "system_actor"`

          default: system_actor

        - `service: optional string or null`

          Name of the automated process that performed the action, when known.

      - `AgentActor object`

        An agent acting under its own identity rather than a user's.

        - `type: optional "agent_actor"`

          default: agent_actor

        - `agent_id: string`

          The agent's ID, such as "cagt_01HX...".

      - `AdminAPIKeyActor object`

        - `type: optional "admin_api_key_actor"`

          default: admin_api_key_actor

        - `admin_api_key_id: string`

        - `ip_address: string`

        - `user_agent: string`

      - `ServiceAccountActor object`

        - `type: optional "service_account_actor"`

          default: service_account_actor

        - `ip_address: string`

        - `service_account_id: string`

        - `user_agent: string`

      - `ScimDirectorySyncActor object`

        - `type: optional "scim_directory_sync_actor"`

          default: scim_directory_sync_actor

        - `directory_id: string`

        - `workos_event_id: string`

        - `idp_connection_type: optional string or null`

      - `FederatedIdentityActor object`

        A federated external workload authenticated via a verified OIDC token.

        Carries the verified issuer, subject, and audience claims from the
        presented JWT.

        - `type: optional "federated_identity_actor"`

          default: federated_identity_actor

        - `issuer: string`

        - `subject: string`

        - `audience: optional array of string`

        - `ip_address: optional string or null`

        - `user_agent: optional string or null`

      - `FederatedActor object`

        An external identity asserted by a trusted provider — a cloud-provider
        gateway or a customer-registered federation issuer — acting without an
        Anthropic-provisioned account or service account.

        - `type: optional "federated_actor"`

          default: federated_actor

        - `provider: Aws or Azure or Gcp or Oidc`

          - `Aws object`

            Asserting party: the AWS account the organization is bound to.

            - `type: optional "aws"`

              default: aws

            - `account_id: string`

            - `signed_principal: string`

              The AWS-signed ARN of the IAM principal that requested the token.

          - `Azure object`

            Asserting party: the Azure subscription the organization is bound to.

            - `type: optional "azure"`

              default: azure

            - `subscription_id: string`

          - `Gcp object`

            Asserting party: the GCP project the organization is bound to.

            - `type: optional "gcp"`

              default: gcp

            - `project_number: string`

          - `Oidc object`

            Asserting party: a customer-registered OIDC federation issuer.

            - `type: optional "oidc"`

              default: oidc

            - `issuer: optional string or null`

              The federation issuer's URL. Null when the presented credential failed verification.

        - `ip_address: optional string or null`

        - `subject: optional string or null`

          The provider's verified identifier for the caller; its form depends on the provider.

        - `user_agent: optional string or null`

      - `AttestedDeviceActor object`

        An attested mobile device authenticated via Apple App Attest.

        - `type: optional "attested_device_actor"`

          default: attested_device_actor

        - `external_client_id: string`

        - `kid_hash: string`

        - `ip_address: optional string or null`

        - `user_agent: optional string or null`

    - `current_version: number`

      The profile's initial version number.

    - `profile_id: string`

      Tagged ID (cmsp_...) of the created profile.

    - `id: optional string`

      Unique identifier for the activity e.g. 'activity_abcd1234'

    - `attestations: optional array of object`

      Legal attestations given with this change, such as "safe_for_phi"; empty when the request carried none.

      - `type: string`

        Attestation type, such as "safe_for_phi" (acceptance of the HIPAA notice shown for the change).

      - `content_hash: string`

        Digest of the legal text that was accepted, identifying its version, as the actor's client reported it (not verified against a known document).

    - `created_at: optional string`

      When this activity occurred.

      format: date-time

    - `organization_id: optional string or null`

      Organization ID this activity is associated with

    - `organization_uuid: optional string or null`

      Organization UUID where the activity occurred. Null when the activity is not tied to an organization (for example, login and logout events or calls to the Compliance API).

  - `OrgClaudeCodeManagedSettingsProfileDeleted object`

    A Claude Code managed-settings profile was deleted.

    - `type: optional "org_claude_code_managed_settings_profile_deleted"`

      default: org_claude_code_managed_settings_profile_deleted

    - `actor: APIActor or UserActor or UnauthenticatedUserActor or 9 more`

      - `APIActor object`

        - `type: optional "api_actor"`

          default: api_actor

        - `api_key_id: string`

        - `ip_address: string`

        - `user_agent: string`

      - `UserActor object`

        - `type: optional "user_actor"`

          default: user_actor

        - `email_address: string`

          format: email

        - `ip_address: string`

        - `user_agent: string`

        - `user_id: string`

      - `UnauthenticatedUserActor object`

        - `type: optional "unauthenticated_user_actor"`

          default: unauthenticated_user_actor

        - `ip_address: string`

        - `user_agent: string`

        - `unauthenticated_email_address: optional string or null`

          format: email

      - `AnthropicActor object`

        - `type: optional "anthropic_actor"`

          default: anthropic_actor

        - `email_address: optional string or null`

          format: email

      - `SystemActor object`

        Automated background processing performed by Anthropic systems, acting
        without a user or customer credential.

        - `type: optional "system_actor"`

          default: system_actor

        - `service: optional string or null`

          Name of the automated process that performed the action, when known.

      - `AgentActor object`

        An agent acting under its own identity rather than a user's.

        - `type: optional "agent_actor"`

          default: agent_actor

        - `agent_id: string`

          The agent's ID, such as "cagt_01HX...".

      - `AdminAPIKeyActor object`

        - `type: optional "admin_api_key_actor"`

          default: admin_api_key_actor

        - `admin_api_key_id: string`

        - `ip_address: string`

        - `user_agent: string`

      - `ServiceAccountActor object`

        - `type: optional "service_account_actor"`

          default: service_account_actor

        - `ip_address: string`

        - `service_account_id: string`

        - `user_agent: string`

      - `ScimDirectorySyncActor object`

        - `type: optional "scim_directory_sync_actor"`

          default: scim_directory_sync_actor

        - `directory_id: string`

        - `workos_event_id: string`

        - `idp_connection_type: optional string or null`

      - `FederatedIdentityActor object`

        A federated external workload authenticated via a verified OIDC token.

        Carries the verified issuer, subject, and audience claims from the
        presented JWT.

        - `type: optional "federated_identity_actor"`

          default: federated_identity_actor

        - `issuer: string`

        - `subject: string`

        - `audience: optional array of string`

        - `ip_address: optional string or null`

        - `user_agent: optional string or null`

      - `FederatedActor object`

        An external identity asserted by a trusted provider — a cloud-provider
        gateway or a customer-registered federation issuer — acting without an
        Anthropic-provisioned account or service account.

        - `type: optional "federated_actor"`

          default: federated_actor

        - `provider: Aws or Azure or Gcp or Oidc`

          - `Aws object`

            Asserting party: the AWS account the organization is bound to.

            - `type: optional "aws"`

              default: aws

            - `account_id: string`

            - `signed_principal: string`

              The AWS-signed ARN of the IAM principal that requested the token.

          - `Azure object`

            Asserting party: the Azure subscription the organization is bound to.

            - `type: optional "azure"`

              default: azure

            - `subscription_id: string`

          - `Gcp object`

            Asserting party: the GCP project the organization is bound to.

            - `type: optional "gcp"`

              default: gcp

            - `project_number: string`

          - `Oidc object`

            Asserting party: a customer-registered OIDC federation issuer.

            - `type: optional "oidc"`

              default: oidc

            - `issuer: optional string or null`

              The federation issuer's URL. Null when the presented credential failed verification.

        - `ip_address: optional string or null`

        - `subject: optional string or null`

          The provider's verified identifier for the caller; its form depends on the provider.

        - `user_agent: optional string or null`

      - `AttestedDeviceActor object`

        An attested mobile device authenticated via Apple App Attest.

        - `type: optional "attested_device_actor"`

          default: attested_device_actor

        - `external_client_id: string`

        - `kid_hash: string`

        - `ip_address: optional string or null`

        - `user_agent: optional string or null`

    - `current_version: number`

      The version number the deletion recorded.

    - `previous_version: number`

      The profile's last live version number before the deletion.

    - `profile_id: string`

      Tagged ID (cmsp_...) of the deleted profile.

    - `id: optional string`

      Unique identifier for the activity e.g. 'activity_abcd1234'

    - `created_at: optional string`

      When this activity occurred.

      format: date-time

    - `organization_id: optional string or null`

      Organization ID this activity is associated with

    - `organization_uuid: optional string or null`

      Organization UUID where the activity occurred. Null when the activity is not tied to an organization (for example, login and logout events or calls to the Compliance API).

  - `OrgClaudeCodeManagedSettingsProfileUpdated object`

    A Claude Code managed-settings profile was updated (renamed, or its settings document replaced). Profile contents are referenced by identifier and version; the settings document itself is not part of the activity record.

    - `type: optional "org_claude_code_managed_settings_profile_updated"`

      default: org_claude_code_managed_settings_profile_updated

    - `actor: APIActor or UserActor or UnauthenticatedUserActor or 9 more`

      - `APIActor object`

        - `type: optional "api_actor"`

          default: api_actor

        - `api_key_id: string`

        - `ip_address: string`

        - `user_agent: string`

      - `UserActor object`

        - `type: optional "user_actor"`

          default: user_actor

        - `email_address: string`

          format: email

        - `ip_address: string`

        - `user_agent: string`

        - `user_id: string`

      - `UnauthenticatedUserActor object`

        - `type: optional "unauthenticated_user_actor"`

          default: unauthenticated_user_actor

        - `ip_address: string`

        - `user_agent: string`

        - `unauthenticated_email_address: optional string or null`

          format: email

      - `AnthropicActor object`

        - `type: optional "anthropic_actor"`

          default: anthropic_actor

        - `email_address: optional string or null`

          format: email

      - `SystemActor object`

        Automated background processing performed by Anthropic systems, acting
        without a user or customer credential.

        - `type: optional "system_actor"`

          default: system_actor

        - `service: optional string or null`

          Name of the automated process that performed the action, when known.

      - `AgentActor object`

        An agent acting under its own identity rather than a user's.

        - `type: optional "agent_actor"`

          default: agent_actor

        - `agent_id: string`

          The agent's ID, such as "cagt_01HX...".

      - `AdminAPIKeyActor object`

        - `type: optional "admin_api_key_actor"`

          default: admin_api_key_actor

        - `admin_api_key_id: string`

        - `ip_address: string`

        - `user_agent: string`

      - `ServiceAccountActor object`

        - `type: optional "service_account_actor"`

          default: service_account_actor

        - `ip_address: string`

        - `service_account_id: string`

        - `user_agent: string`

      - `ScimDirectorySyncActor object`

        - `type: optional "scim_directory_sync_actor"`

          default: scim_directory_sync_actor

        - `directory_id: string`

        - `workos_event_id: string`

        - `idp_connection_type: optional string or null`

      - `FederatedIdentityActor object`

        A federated external workload authenticated via a verified OIDC token.

        Carries the verified issuer, subject, and audience claims from the
        presented JWT.

        - `type: optional "federated_identity_actor"`

          default: federated_identity_actor

        - `issuer: string`

        - `subject: string`

        - `audience: optional array of string`

        - `ip_address: optional string or null`

        - `user_agent: optional string or null`

      - `FederatedActor object`

        An external identity asserted by a trusted provider — a cloud-provider
        gateway or a customer-registered federation issuer — acting without an
        Anthropic-provisioned account or service account.

        - `type: optional "federated_actor"`

          default: federated_actor

        - `provider: Aws or Azure or Gcp or Oidc`

          - `Aws object`

            Asserting party: the AWS account the organization is bound to.

            - `type: optional "aws"`

              default: aws

            - `account_id: string`

            - `signed_principal: string`

              The AWS-signed ARN of the IAM principal that requested the token.

          - `Azure object`

            Asserting party: the Azure subscription the organization is bound to.

            - `type: optional "azure"`

              default: azure

            - `subscription_id: string`

          - `Gcp object`

            Asserting party: the GCP project the organization is bound to.

            - `type: optional "gcp"`

              default: gcp

            - `project_number: string`

          - `Oidc object`

            Asserting party: a customer-registered OIDC federation issuer.

            - `type: optional "oidc"`

              default: oidc

            - `issuer: optional string or null`

              The federation issuer's URL. Null when the presented credential failed verification.

        - `ip_address: optional string or null`

        - `subject: optional string or null`

          The provider's verified identifier for the caller; its form depends on the provider.

        - `user_agent: optional string or null`

      - `AttestedDeviceActor object`

        An attested mobile device authenticated via Apple App Attest.

        - `type: optional "attested_device_actor"`

          default: attested_device_actor

        - `external_client_id: string`

        - `kid_hash: string`

        - `ip_address: optional string or null`

        - `user_agent: optional string or null`

    - `current_version: number`

      The profile's version number immediately after this change.

    - `previous_version: number`

      The profile's version number immediately before this change.

    - `profile_id: string`

      Tagged ID (cmsp_...) of the updated profile.

    - `id: optional string`

      Unique identifier for the activity e.g. 'activity_abcd1234'

    - `attestations: optional array of object`

      Legal attestations given with this change, such as "safe_for_phi"; empty when the request carried none.

      - `type: string`

        Attestation type, such as "safe_for_phi" (acceptance of the HIPAA notice shown for the change).

      - `content_hash: string`

        Digest of the legal text that was accepted, identifying its version, as the actor's client reported it (not verified against a known document).

    - `created_at: optional string`

      When this activity occurred.

      format: date-time

    - `organization_id: optional string or null`

      Organization ID this activity is associated with

    - `organization_uuid: optional string or null`

      Organization UUID where the activity occurred. Null when the activity is not tied to an organization (for example, login and logout events or calls to the Compliance API).

    - `updated_fields: optional array of string`

      Which fields the update carried: "name", "settings", or both. A field written with its existing value is still listed; this records what the request wrote, not a value diff.

  - `OrgClaudeCodeZeroDataRetentionDisabled object`

    A primary owner disabled zero data retention for Claude Code, so Claude Code content is retained according to the organization's data retention settings.

    - `type: optional "org_claude_code_zero_data_retention_disabled"`

      default: org_claude_code_zero_data_retention_disabled

    - `actor: APIActor or UserActor or UnauthenticatedUserActor or 9 more`

      - `APIActor object`

        - `type: optional "api_actor"`

          default: api_actor

        - `api_key_id: string`

        - `ip_address: string`

        - `user_agent: string`

      - `UserActor object`

        - `type: optional "user_actor"`

          default: user_actor

        - `email_address: string`

          format: email

        - `ip_address: string`

        - `user_agent: string`

        - `user_id: string`

      - `UnauthenticatedUserActor object`

        - `type: optional "unauthenticated_user_actor"`

          default: unauthenticated_user_actor

        - `ip_address: string`

        - `user_agent: string`

        - `unauthenticated_email_address: optional string or null`

          format: email

      - `AnthropicActor object`

        - `type: optional "anthropic_actor"`

          default: anthropic_actor

        - `email_address: optional string or null`

          format: email

      - `SystemActor object`

        Automated background processing performed by Anthropic systems, acting
        without a user or customer credential.

        - `type: optional "system_actor"`

          default: system_actor

        - `service: optional string or null`

          Name of the automated process that performed the action, when known.

      - `AgentActor object`

        An agent acting under its own identity rather than a user's.

        - `type: optional "agent_actor"`

          default: agent_actor

        - `agent_id: string`

          The agent's ID, such as "cagt_01HX...".

      - `AdminAPIKeyActor object`

        - `type: optional "admin_api_key_actor"`

          default: admin_api_key_actor

        - `admin_api_key_id: string`

        - `ip_address: string`

        - `user_agent: string`

      - `ServiceAccountActor object`

        - `type: optional "service_account_actor"`

          default: service_account_actor

        - `ip_address: string`

        - `service_account_id: string`

        - `user_agent: string`

      - `ScimDirectorySyncActor object`

        - `type: optional "scim_directory_sync_actor"`

          default: scim_directory_sync_actor

        - `directory_id: string`

        - `workos_event_id: string`

        - `idp_connection_type: optional string or null`

      - `FederatedIdentityActor object`

        A federated external workload authenticated via a verified OIDC token.

        Carries the verified issuer, subject, and audience claims from the
        presented JWT.

        - `type: optional "federated_identity_actor"`

          default: federated_identity_actor

        - `issuer: string`

        - `subject: string`

        - `audience: optional array of string`

        - `ip_address: optional string or null`

        - `user_agent: optional string or null`

      - `FederatedActor object`

        An external identity asserted by a trusted provider — a cloud-provider
        gateway or a customer-registered federation issuer — acting without an
        Anthropic-provisioned account or service account.

        - `type: optional "federated_actor"`

          default: federated_actor

        - `provider: Aws or Azure or Gcp or Oidc`

          - `Aws object`

            Asserting party: the AWS account the organization is bound to.

            - `type: optional "aws"`

              default: aws

            - `account_id: string`

            - `signed_principal: string`

              The AWS-signed ARN of the IAM principal that requested the token.

          - `Azure object`

            Asserting party: the Azure subscription the organization is bound to.

            - `type: optional "azure"`

              default: azure

            - `subscription_id: string`

          - `Gcp object`

            Asserting party: the GCP project the organization is bound to.

            - `type: optional "gcp"`

              default: gcp

            - `project_number: string`

          - `Oidc object`

            Asserting party: a customer-registered OIDC federation issuer.

            - `type: optional "oidc"`

              default: oidc

            - `issuer: optional string or null`

              The federation issuer's URL. Null when the presented credential failed verification.

        - `ip_address: optional string or null`

        - `subject: optional string or null`

          The provider's verified identifier for the caller; its form depends on the provider.

        - `user_agent: optional string or null`

      - `AttestedDeviceActor object`

        An attested mobile device authenticated via Apple App Attest.

        - `type: optional "attested_device_actor"`

          default: attested_device_actor

        - `external_client_id: string`

        - `kid_hash: string`

        - `ip_address: optional string or null`

        - `user_agent: optional string or null`

    - `id: optional string`

      Unique identifier for the activity e.g. 'activity_abcd1234'

    - `created_at: optional string`

      When this activity occurred.

      format: date-time

    - `organization_id: optional string or null`

      Organization ID this activity is associated with

    - `organization_uuid: optional string or null`

      Organization UUID where the activity occurred. Null when the activity is not tied to an organization (for example, login and logout events or calls to the Compliance API).

  - `OrgComplianceAPISettingsUpdated object`

    Organization compliance API settings were updated.

    - `type: optional "org_compliance_api_settings_updated"`

      default: org_compliance_api_settings_updated

    - `actor: APIActor or UserActor or UnauthenticatedUserActor or 9 more`

      - `APIActor object`

        - `type: optional "api_actor"`

          default: api_actor

        - `api_key_id: string`

        - `ip_address: string`

        - `user_agent: string`

      - `UserActor object`

        - `type: optional "user_actor"`

          default: user_actor

        - `email_address: string`

          format: email

        - `ip_address: string`

        - `user_agent: string`

        - `user_id: string`

      - `UnauthenticatedUserActor object`

        - `type: optional "unauthenticated_user_actor"`

          default: unauthenticated_user_actor

        - `ip_address: string`

        - `user_agent: string`

        - `unauthenticated_email_address: optional string or null`

          format: email

      - `AnthropicActor object`

        - `type: optional "anthropic_actor"`

          default: anthropic_actor

        - `email_address: optional string or null`

          format: email

      - `SystemActor object`

        Automated background processing performed by Anthropic systems, acting
        without a user or customer credential.

        - `type: optional "system_actor"`

          default: system_actor

        - `service: optional string or null`

          Name of the automated process that performed the action, when known.

      - `AgentActor object`

        An agent acting under its own identity rather than a user's.

        - `type: optional "agent_actor"`

          default: agent_actor

        - `agent_id: string`

          The agent's ID, such as "cagt_01HX...".

      - `AdminAPIKeyActor object`

        - `type: optional "admin_api_key_actor"`

          default: admin_api_key_actor

        - `admin_api_key_id: string`

        - `ip_address: string`

        - `user_agent: string`

      - `ServiceAccountActor object`

        - `type: optional "service_account_actor"`

          default: service_account_actor

        - `ip_address: string`

        - `service_account_id: string`

        - `user_agent: string`

      - `ScimDirectorySyncActor object`

        - `type: optional "scim_directory_sync_actor"`

          default: scim_directory_sync_actor

        - `directory_id: string`

        - `workos_event_id: string`

        - `idp_connection_type: optional string or null`

      - `FederatedIdentityActor object`

        A federated external workload authenticated via a verified OIDC token.

        Carries the verified issuer, subject, and audience claims from the
        presented JWT.

        - `type: optional "federated_identity_actor"`

          default: federated_identity_actor

        - `issuer: string`

        - `subject: string`

        - `audience: optional array of string`

        - `ip_address: optional string or null`

        - `user_agent: optional string or null`

      - `FederatedActor object`

        An external identity asserted by a trusted provider — a cloud-provider
        gateway or a customer-registered federation issuer — acting without an
        Anthropic-provisioned account or service account.

        - `type: optional "federated_actor"`

          default: federated_actor

        - `provider: Aws or Azure or Gcp or Oidc`

          - `Aws object`

            Asserting party: the AWS account the organization is bound to.

            - `type: optional "aws"`

              default: aws

            - `account_id: string`

            - `signed_principal: string`

              The AWS-signed ARN of the IAM principal that requested the token.

          - `Azure object`

            Asserting party: the Azure subscription the organization is bound to.

            - `type: optional "azure"`

              default: azure

            - `subscription_id: string`

          - `Gcp object`

            Asserting party: the GCP project the organization is bound to.

            - `type: optional "gcp"`

              default: gcp

            - `project_number: string`

          - `Oidc object`

            Asserting party: a customer-registered OIDC federation issuer.

            - `type: optional "oidc"`

              default: oidc

            - `issuer: optional string or null`

              The federation issuer's URL. Null when the presented credential failed verification.

        - `ip_address: optional string or null`

        - `subject: optional string or null`

          The provider's verified identifier for the caller; its form depends on the provider.

        - `user_agent: optional string or null`

      - `AttestedDeviceActor object`

        An attested mobile device authenticated via Apple App Attest.

        - `type: optional "attested_device_actor"`

          default: attested_device_actor

        - `external_client_id: string`

        - `kid_hash: string`

        - `ip_address: optional string or null`

        - `user_agent: optional string or null`

    - `id: optional string`

      Unique identifier for the activity e.g. 'activity_abcd1234'

    - `compliance_api_enabled: optional boolean or null`

      Whether the compliance API is enabled for the organization after this change.

    - `compliance_api_logging_enabled: optional boolean or null`

      Whether compliance activity logging is enabled for the organization after this change.

    - `created_at: optional string`

      When this activity occurred.

      format: date-time

    - `organization_id: optional string or null`

      Organization ID this activity is associated with

    - `organization_uuid: optional string or null`

      Organization UUID where the activity occurred. Null when the activity is not tied to an organization (for example, login and logout events or calls to the Compliance API).

  - `OrgConnectorDomainGuardUpdated object`

    Enterprise admin changed whether connectors are restricted to verified domains.

    - `type: optional "org_connector_domain_guard_updated"`

      default: org_connector_domain_guard_updated

    - `actor: APIActor or UserActor or UnauthenticatedUserActor or 9 more`

      - `APIActor object`

        - `type: optional "api_actor"`

          default: api_actor

        - `api_key_id: string`

        - `ip_address: string`

        - `user_agent: string`

      - `UserActor object`

        - `type: optional "user_actor"`

          default: user_actor

        - `email_address: string`

          format: email

        - `ip_address: string`

        - `user_agent: string`

        - `user_id: string`

      - `UnauthenticatedUserActor object`

        - `type: optional "unauthenticated_user_actor"`

          default: unauthenticated_user_actor

        - `ip_address: string`

        - `user_agent: string`

        - `unauthenticated_email_address: optional string or null`

          format: email

      - `AnthropicActor object`

        - `type: optional "anthropic_actor"`

          default: anthropic_actor

        - `email_address: optional string or null`

          format: email

      - `SystemActor object`

        Automated background processing performed by Anthropic systems, acting
        without a user or customer credential.

        - `type: optional "system_actor"`

          default: system_actor

        - `service: optional string or null`

          Name of the automated process that performed the action, when known.

      - `AgentActor object`

        An agent acting under its own identity rather than a user's.

        - `type: optional "agent_actor"`

          default: agent_actor

        - `agent_id: string`

          The agent's ID, such as "cagt_01HX...".

      - `AdminAPIKeyActor object`

        - `type: optional "admin_api_key_actor"`

          default: admin_api_key_actor

        - `admin_api_key_id: string`

        - `ip_address: string`

        - `user_agent: string`

      - `ServiceAccountActor object`

        - `type: optional "service_account_actor"`

          default: service_account_actor

        - `ip_address: string`

        - `service_account_id: string`

        - `user_agent: string`

      - `ScimDirectorySyncActor object`

        - `type: optional "scim_directory_sync_actor"`

          default: scim_directory_sync_actor

        - `directory_id: string`

        - `workos_event_id: string`

        - `idp_connection_type: optional string or null`

      - `FederatedIdentityActor object`

        A federated external workload authenticated via a verified OIDC token.

        Carries the verified issuer, subject, and audience claims from the
        presented JWT.

        - `type: optional "federated_identity_actor"`

          default: federated_identity_actor

        - `issuer: string`

        - `subject: string`

        - `audience: optional array of string`

        - `ip_address: optional string or null`

        - `user_agent: optional string or null`

      - `FederatedActor object`

        An external identity asserted by a trusted provider — a cloud-provider
        gateway or a customer-registered federation issuer — acting without an
        Anthropic-provisioned account or service account.

        - `type: optional "federated_actor"`

          default: federated_actor

        - `provider: Aws or Azure or Gcp or Oidc`

          - `Aws object`

            Asserting party: the AWS account the organization is bound to.

            - `type: optional "aws"`

              default: aws

            - `account_id: string`

            - `signed_principal: string`

              The AWS-signed ARN of the IAM principal that requested the token.

          - `Azure object`

            Asserting party: the Azure subscription the organization is bound to.

            - `type: optional "azure"`

              default: azure

            - `subscription_id: string`

          - `Gcp object`

            Asserting party: the GCP project the organization is bound to.

            - `type: optional "gcp"`

              default: gcp

            - `project_number: string`

          - `Oidc object`

            Asserting party: a customer-registered OIDC federation issuer.

            - `type: optional "oidc"`

              default: oidc

            - `issuer: optional string or null`

              The federation issuer's URL. Null when the presented credential failed verification.

        - `ip_address: optional string or null`

        - `subject: optional string or null`

          The provider's verified identifier for the caller; its form depends on the provider.

        - `user_agent: optional string or null`

      - `AttestedDeviceActor object`

        An attested mobile device authenticated via Apple App Attest.

        - `type: optional "attested_device_actor"`

          default: attested_device_actor

        - `external_client_id: string`

        - `kid_hash: string`

        - `ip_address: optional string or null`

        - `user_agent: optional string or null`

    - `enforced: boolean`

    - `id: optional string`

      Unique identifier for the activity e.g. 'activity_abcd1234'

    - `created_at: optional string`

      When this activity occurred.

      format: date-time

    - `organization_id: optional string or null`

      Organization ID this activity is associated with

    - `organization_uuid: optional string or null`

      Organization UUID where the activity occurred. Null when the activity is not tied to an organization (for example, login and logout events or calls to the Compliance API).

  - `OrgCoworkActWithoutAskingModeDisabled object`

    The "Act without asking" mode in Cowork was disabled for the organization, so members can no longer let Claude act without asking for approval.

    - `type: optional "org_cowork_act_without_asking_mode_disabled"`

      default: org_cowork_act_without_asking_mode_disabled

    - `actor: APIActor or UserActor or UnauthenticatedUserActor or 9 more`

      - `APIActor object`

        - `type: optional "api_actor"`

          default: api_actor

        - `api_key_id: string`

        - `ip_address: string`

        - `user_agent: string`

      - `UserActor object`

        - `type: optional "user_actor"`

          default: user_actor

        - `email_address: string`

          format: email

        - `ip_address: string`

        - `user_agent: string`

        - `user_id: string`

      - `UnauthenticatedUserActor object`

        - `type: optional "unauthenticated_user_actor"`

          default: unauthenticated_user_actor

        - `ip_address: string`

        - `user_agent: string`

        - `unauthenticated_email_address: optional string or null`

          format: email

      - `AnthropicActor object`

        - `type: optional "anthropic_actor"`

          default: anthropic_actor

        - `email_address: optional string or null`

          format: email

      - `SystemActor object`

        Automated background processing performed by Anthropic systems, acting
        without a user or customer credential.

        - `type: optional "system_actor"`

          default: system_actor

        - `service: optional string or null`

          Name of the automated process that performed the action, when known.

      - `AgentActor object`

        An agent acting under its own identity rather than a user's.

        - `type: optional "agent_actor"`

          default: agent_actor

        - `agent_id: string`

          The agent's ID, such as "cagt_01HX...".

      - `AdminAPIKeyActor object`

        - `type: optional "admin_api_key_actor"`

          default: admin_api_key_actor

        - `admin_api_key_id: string`

        - `ip_address: string`

        - `user_agent: string`

      - `ServiceAccountActor object`

        - `type: optional "service_account_actor"`

          default: service_account_actor

        - `ip_address: string`

        - `service_account_id: string`

        - `user_agent: string`

      - `ScimDirectorySyncActor object`

        - `type: optional "scim_directory_sync_actor"`

          default: scim_directory_sync_actor

        - `directory_id: string`

        - `workos_event_id: string`

        - `idp_connection_type: optional string or null`

      - `FederatedIdentityActor object`

        A federated external workload authenticated via a verified OIDC token.

        Carries the verified issuer, subject, and audience claims from the
        presented JWT.

        - `type: optional "federated_identity_actor"`

          default: federated_identity_actor

        - `issuer: string`

        - `subject: string`

        - `audience: optional array of string`

        - `ip_address: optional string or null`

        - `user_agent: optional string or null`

      - `FederatedActor object`

        An external identity asserted by a trusted provider — a cloud-provider
        gateway or a customer-registered federation issuer — acting without an
        Anthropic-provisioned account or service account.

        - `type: optional "federated_actor"`

          default: federated_actor

        - `provider: Aws or Azure or Gcp or Oidc`

          - `Aws object`

            Asserting party: the AWS account the organization is bound to.

            - `type: optional "aws"`

              default: aws

            - `account_id: string`

            - `signed_principal: string`

              The AWS-signed ARN of the IAM principal that requested the token.

          - `Azure object`

            Asserting party: the Azure subscription the organization is bound to.

            - `type: optional "azure"`

              default: azure

            - `subscription_id: string`

          - `Gcp object`

            Asserting party: the GCP project the organization is bound to.

            - `type: optional "gcp"`

              default: gcp

            - `project_number: string`

          - `Oidc object`

            Asserting party: a customer-registered OIDC federation issuer.

            - `type: optional "oidc"`

              default: oidc

            - `issuer: optional string or null`

              The federation issuer's URL. Null when the presented credential failed verification.

        - `ip_address: optional string or null`

        - `subject: optional string or null`

          The provider's verified identifier for the caller; its form depends on the provider.

        - `user_agent: optional string or null`

      - `AttestedDeviceActor object`

        An attested mobile device authenticated via Apple App Attest.

        - `type: optional "attested_device_actor"`

          default: attested_device_actor

        - `external_client_id: string`

        - `kid_hash: string`

        - `ip_address: optional string or null`

        - `user_agent: optional string or null`

    - `id: optional string`

      Unique identifier for the activity e.g. 'activity_abcd1234'

    - `created_at: optional string`

      When this activity occurred.

      format: date-time

    - `organization_id: optional string or null`

      Organization ID this activity is associated with

    - `organization_uuid: optional string or null`

      Organization UUID where the activity occurred. Null when the activity is not tied to an organization (for example, login and logout events or calls to the Compliance API).

  - `OrgCoworkActWithoutAskingModeEnabled object`

    The "Act without asking" mode in Cowork was enabled for the organization, allowing members to let Claude act without asking for approval.

    - `type: optional "org_cowork_act_without_asking_mode_enabled"`

      default: org_cowork_act_without_asking_mode_enabled

    - `actor: APIActor or UserActor or UnauthenticatedUserActor or 9 more`

      - `APIActor object`

        - `type: optional "api_actor"`

          default: api_actor

        - `api_key_id: string`

        - `ip_address: string`

        - `user_agent: string`

      - `UserActor object`

        - `type: optional "user_actor"`

          default: user_actor

        - `email_address: string`

          format: email

        - `ip_address: string`

        - `user_agent: string`

        - `user_id: string`

      - `UnauthenticatedUserActor object`

        - `type: optional "unauthenticated_user_actor"`

          default: unauthenticated_user_actor

        - `ip_address: string`

        - `user_agent: string`

        - `unauthenticated_email_address: optional string or null`

          format: email

      - `AnthropicActor object`

        - `type: optional "anthropic_actor"`

          default: anthropic_actor

        - `email_address: optional string or null`

          format: email

      - `SystemActor object`

        Automated background processing performed by Anthropic systems, acting
        without a user or customer credential.

        - `type: optional "system_actor"`

          default: system_actor

        - `service: optional string or null`

          Name of the automated process that performed the action, when known.

      - `AgentActor object`

        An agent acting under its own identity rather than a user's.

        - `type: optional "agent_actor"`

          default: agent_actor

        - `agent_id: string`

          The agent's ID, such as "cagt_01HX...".

      - `AdminAPIKeyActor object`

        - `type: optional "admin_api_key_actor"`

          default: admin_api_key_actor

        - `admin_api_key_id: string`

        - `ip_address: string`

        - `user_agent: string`

      - `ServiceAccountActor object`

        - `type: optional "service_account_actor"`

          default: service_account_actor

        - `ip_address: string`

        - `service_account_id: string`

        - `user_agent: string`

      - `ScimDirectorySyncActor object`

        - `type: optional "scim_directory_sync_actor"`

          default: scim_directory_sync_actor

        - `directory_id: string`

        - `workos_event_id: string`

        - `idp_connection_type: optional string or null`

      - `FederatedIdentityActor object`

        A federated external workload authenticated via a verified OIDC token.

        Carries the verified issuer, subject, and audience claims from the
        presented JWT.

        - `type: optional "federated_identity_actor"`

          default: federated_identity_actor

        - `issuer: string`

        - `subject: string`

        - `audience: optional array of string`

        - `ip_address: optional string or null`

        - `user_agent: optional string or null`

      - `FederatedActor object`

        An external identity asserted by a trusted provider — a cloud-provider
        gateway or a customer-registered federation issuer — acting without an
        Anthropic-provisioned account or service account.

        - `type: optional "federated_actor"`

          default: federated_actor

        - `provider: Aws or Azure or Gcp or Oidc`

          - `Aws object`

            Asserting party: the AWS account the organization is bound to.

            - `type: optional "aws"`

              default: aws

            - `account_id: string`

            - `signed_principal: string`

              The AWS-signed ARN of the IAM principal that requested the token.

          - `Azure object`

            Asserting party: the Azure subscription the organization is bound to.

            - `type: optional "azure"`

              default: azure

            - `subscription_id: string`

          - `Gcp object`

            Asserting party: the GCP project the organization is bound to.

            - `type: optional "gcp"`

              default: gcp

            - `project_number: string`

          - `Oidc object`

            Asserting party: a customer-registered OIDC federation issuer.

            - `type: optional "oidc"`

              default: oidc

            - `issuer: optional string or null`

              The federation issuer's URL. Null when the presented credential failed verification.

        - `ip_address: optional string or null`

        - `subject: optional string or null`

          The provider's verified identifier for the caller; its form depends on the provider.

        - `user_agent: optional string or null`

      - `AttestedDeviceActor object`

        An attested mobile device authenticated via Apple App Attest.

        - `type: optional "attested_device_actor"`

          default: attested_device_actor

        - `external_client_id: string`

        - `kid_hash: string`

        - `ip_address: optional string or null`

        - `user_agent: optional string or null`

    - `id: optional string`

      Unique identifier for the activity e.g. 'activity_abcd1234'

    - `created_at: optional string`

      When this activity occurred.

      format: date-time

    - `organization_id: optional string or null`

      Organization ID this activity is associated with

    - `organization_uuid: optional string or null`

      Organization UUID where the activity occurred. Null when the activity is not tied to an organization (for example, login and logout events or calls to the Compliance API).

  - `OrgCoworkAgentDisabled object`

    Organization Cowork Agent was disabled.

    - `type: optional "org_cowork_agent_disabled"`

      default: org_cowork_agent_disabled

    - `actor: APIActor or UserActor or UnauthenticatedUserActor or 9 more`

      - `APIActor object`

        - `type: optional "api_actor"`

          default: api_actor

        - `api_key_id: string`

        - `ip_address: string`

        - `user_agent: string`

      - `UserActor object`

        - `type: optional "user_actor"`

          default: user_actor

        - `email_address: string`

          format: email

        - `ip_address: string`

        - `user_agent: string`

        - `user_id: string`

      - `UnauthenticatedUserActor object`

        - `type: optional "unauthenticated_user_actor"`

          default: unauthenticated_user_actor

        - `ip_address: string`

        - `user_agent: string`

        - `unauthenticated_email_address: optional string or null`

          format: email

      - `AnthropicActor object`

        - `type: optional "anthropic_actor"`

          default: anthropic_actor

        - `email_address: optional string or null`

          format: email

      - `SystemActor object`

        Automated background processing performed by Anthropic systems, acting
        without a user or customer credential.

        - `type: optional "system_actor"`

          default: system_actor

        - `service: optional string or null`

          Name of the automated process that performed the action, when known.

      - `AgentActor object`

        An agent acting under its own identity rather than a user's.

        - `type: optional "agent_actor"`

          default: agent_actor

        - `agent_id: string`

          The agent's ID, such as "cagt_01HX...".

      - `AdminAPIKeyActor object`

        - `type: optional "admin_api_key_actor"`

          default: admin_api_key_actor

        - `admin_api_key_id: string`

        - `ip_address: string`

        - `user_agent: string`

      - `ServiceAccountActor object`

        - `type: optional "service_account_actor"`

          default: service_account_actor

        - `ip_address: string`

        - `service_account_id: string`

        - `user_agent: string`

      - `ScimDirectorySyncActor object`

        - `type: optional "scim_directory_sync_actor"`

          default: scim_directory_sync_actor

        - `directory_id: string`

        - `workos_event_id: string`

        - `idp_connection_type: optional string or null`

      - `FederatedIdentityActor object`

        A federated external workload authenticated via a verified OIDC token.

        Carries the verified issuer, subject, and audience claims from the
        presented JWT.

        - `type: optional "federated_identity_actor"`

          default: federated_identity_actor

        - `issuer: string`

        - `subject: string`

        - `audience: optional array of string`

        - `ip_address: optional string or null`

        - `user_agent: optional string or null`

      - `FederatedActor object`

        An external identity asserted by a trusted provider — a cloud-provider
        gateway or a customer-registered federation issuer — acting without an
        Anthropic-provisioned account or service account.

        - `type: optional "federated_actor"`

          default: federated_actor

        - `provider: Aws or Azure or Gcp or Oidc`

          - `Aws object`

            Asserting party: the AWS account the organization is bound to.

            - `type: optional "aws"`

              default: aws

            - `account_id: string`

            - `signed_principal: string`

              The AWS-signed ARN of the IAM principal that requested the token.

          - `Azure object`

            Asserting party: the Azure subscription the organization is bound to.

            - `type: optional "azure"`

              default: azure

            - `subscription_id: string`

          - `Gcp object`

            Asserting party: the GCP project the organization is bound to.

            - `type: optional "gcp"`

              default: gcp

            - `project_number: string`

          - `Oidc object`

            Asserting party: a customer-registered OIDC federation issuer.

            - `type: optional "oidc"`

              default: oidc

            - `issuer: optional string or null`

              The federation issuer's URL. Null when the presented credential failed verification.

        - `ip_address: optional string or null`

        - `subject: optional string or null`

          The provider's verified identifier for the caller; its form depends on the provider.

        - `user_agent: optional string or null`

      - `AttestedDeviceActor object`

        An attested mobile device authenticated via Apple App Attest.

        - `type: optional "attested_device_actor"`

          default: attested_device_actor

        - `external_client_id: string`

        - `kid_hash: string`

        - `ip_address: optional string or null`

        - `user_agent: optional string or null`

    - `id: optional string`

      Unique identifier for the activity e.g. 'activity_abcd1234'

    - `created_at: optional string`

      When this activity occurred.

      format: date-time

    - `current_value: optional boolean or null`

      Setting value immediately after this change

    - `organization_id: optional string or null`

      Organization ID this activity is associated with

    - `organization_uuid: optional string or null`

      Organization UUID where the activity occurred. Null when the activity is not tied to an organization (for example, login and logout events or calls to the Compliance API).

    - `previous_value: optional boolean or null`

      Setting value immediately before this change

  - `OrgCoworkAgentEnabled object`

    Organization Cowork Agent was enabled.

    - `type: optional "org_cowork_agent_enabled"`

      default: org_cowork_agent_enabled

    - `actor: APIActor or UserActor or UnauthenticatedUserActor or 9 more`

      - `APIActor object`

        - `type: optional "api_actor"`

          default: api_actor

        - `api_key_id: string`

        - `ip_address: string`

        - `user_agent: string`

      - `UserActor object`

        - `type: optional "user_actor"`

          default: user_actor

        - `email_address: string`

          format: email

        - `ip_address: string`

        - `user_agent: string`

        - `user_id: string`

      - `UnauthenticatedUserActor object`

        - `type: optional "unauthenticated_user_actor"`

          default: unauthenticated_user_actor

        - `ip_address: string`

        - `user_agent: string`

        - `unauthenticated_email_address: optional string or null`

          format: email

      - `AnthropicActor object`

        - `type: optional "anthropic_actor"`

          default: anthropic_actor

        - `email_address: optional string or null`

          format: email

      - `SystemActor object`

        Automated background processing performed by Anthropic systems, acting
        without a user or customer credential.

        - `type: optional "system_actor"`

          default: system_actor

        - `service: optional string or null`

          Name of the automated process that performed the action, when known.

      - `AgentActor object`

        An agent acting under its own identity rather than a user's.

        - `type: optional "agent_actor"`

          default: agent_actor

        - `agent_id: string`

          The agent's ID, such as "cagt_01HX...".

      - `AdminAPIKeyActor object`

        - `type: optional "admin_api_key_actor"`

          default: admin_api_key_actor

        - `admin_api_key_id: string`

        - `ip_address: string`

        - `user_agent: string`

      - `ServiceAccountActor object`

        - `type: optional "service_account_actor"`

          default: service_account_actor

        - `ip_address: string`

        - `service_account_id: string`

        - `user_agent: string`

      - `ScimDirectorySyncActor object`

        - `type: optional "scim_directory_sync_actor"`

          default: scim_directory_sync_actor

        - `directory_id: string`

        - `workos_event_id: string`

        - `idp_connection_type: optional string or null`

      - `FederatedIdentityActor object`

        A federated external workload authenticated via a verified OIDC token.

        Carries the verified issuer, subject, and audience claims from the
        presented JWT.

        - `type: optional "federated_identity_actor"`

          default: federated_identity_actor

        - `issuer: string`

        - `subject: string`

        - `audience: optional array of string`

        - `ip_address: optional string or null`

        - `user_agent: optional string or null`

      - `FederatedActor object`

        An external identity asserted by a trusted provider — a cloud-provider
        gateway or a customer-registered federation issuer — acting without an
        Anthropic-provisioned account or service account.

        - `type: optional "federated_actor"`

          default: federated_actor

        - `provider: Aws or Azure or Gcp or Oidc`

          - `Aws object`

            Asserting party: the AWS account the organization is bound to.

            - `type: optional "aws"`

              default: aws

            - `account_id: string`

            - `signed_principal: string`

              The AWS-signed ARN of the IAM principal that requested the token.

          - `Azure object`

            Asserting party: the Azure subscription the organization is bound to.

            - `type: optional "azure"`

              default: azure

            - `subscription_id: string`

          - `Gcp object`

            Asserting party: the GCP project the organization is bound to.

            - `type: optional "gcp"`

              default: gcp

            - `project_number: string`

          - `Oidc object`

            Asserting party: a customer-registered OIDC federation issuer.

            - `type: optional "oidc"`

              default: oidc

            - `issuer: optional string or null`

              The federation issuer's URL. Null when the presented credential failed verification.

        - `ip_address: optional string or null`

        - `subject: optional string or null`

          The provider's verified identifier for the caller; its form depends on the provider.

        - `user_agent: optional string or null`

      - `AttestedDeviceActor object`

        An attested mobile device authenticated via Apple App Attest.

        - `type: optional "attested_device_actor"`

          default: attested_device_actor

        - `external_client_id: string`

        - `kid_hash: string`

        - `ip_address: optional string or null`

        - `user_agent: optional string or null`

    - `id: optional string`

      Unique identifier for the activity e.g. 'activity_abcd1234'

    - `created_at: optional string`

      When this activity occurred.

      format: date-time

    - `current_value: optional boolean or null`

      Setting value immediately after this change

    - `organization_id: optional string or null`

      Organization ID this activity is associated with

    - `organization_uuid: optional string or null`

      Organization UUID where the activity occurred. Null when the activity is not tied to an organization (for example, login and logout events or calls to the Compliance API).

    - `previous_value: optional boolean or null`

      Setting value immediately before this change

  - `OrgCoworkAutoModeDisabled object`

    The "Auto" permission mode in Cowork was disabled for the organization, so members can no longer let Claude approve its own actions after a safety check.

    - `type: optional "org_cowork_auto_mode_disabled"`

      default: org_cowork_auto_mode_disabled

    - `actor: APIActor or UserActor or UnauthenticatedUserActor or 9 more`

      - `APIActor object`

        - `type: optional "api_actor"`

          default: api_actor

        - `api_key_id: string`

        - `ip_address: string`

        - `user_agent: string`

      - `UserActor object`

        - `type: optional "user_actor"`

          default: user_actor

        - `email_address: string`

          format: email

        - `ip_address: string`

        - `user_agent: string`

        - `user_id: string`

      - `UnauthenticatedUserActor object`

        - `type: optional "unauthenticated_user_actor"`

          default: unauthenticated_user_actor

        - `ip_address: string`

        - `user_agent: string`

        - `unauthenticated_email_address: optional string or null`

          format: email

      - `AnthropicActor object`

        - `type: optional "anthropic_actor"`

          default: anthropic_actor

        - `email_address: optional string or null`

          format: email

      - `SystemActor object`

        Automated background processing performed by Anthropic systems, acting
        without a user or customer credential.

        - `type: optional "system_actor"`

          default: system_actor

        - `service: optional string or null`

          Name of the automated process that performed the action, when known.

      - `AgentActor object`

        An agent acting under its own identity rather than a user's.

        - `type: optional "agent_actor"`

          default: agent_actor

        - `agent_id: string`

          The agent's ID, such as "cagt_01HX...".

      - `AdminAPIKeyActor object`

        - `type: optional "admin_api_key_actor"`

          default: admin_api_key_actor

        - `admin_api_key_id: string`

        - `ip_address: string`

        - `user_agent: string`

      - `ServiceAccountActor object`

        - `type: optional "service_account_actor"`

          default: service_account_actor

        - `ip_address: string`

        - `service_account_id: string`

        - `user_agent: string`

      - `ScimDirectorySyncActor object`

        - `type: optional "scim_directory_sync_actor"`

          default: scim_directory_sync_actor

        - `directory_id: string`

        - `workos_event_id: string`

        - `idp_connection_type: optional string or null`

      - `FederatedIdentityActor object`

        A federated external workload authenticated via a verified OIDC token.

        Carries the verified issuer, subject, and audience claims from the
        presented JWT.

        - `type: optional "federated_identity_actor"`

          default: federated_identity_actor

        - `issuer: string`

        - `subject: string`

        - `audience: optional array of string`

        - `ip_address: optional string or null`

        - `user_agent: optional string or null`

      - `FederatedActor object`

        An external identity asserted by a trusted provider — a cloud-provider
        gateway or a customer-registered federation issuer — acting without an
        Anthropic-provisioned account or service account.

        - `type: optional "federated_actor"`

          default: federated_actor

        - `provider: Aws or Azure or Gcp or Oidc`

          - `Aws object`

            Asserting party: the AWS account the organization is bound to.

            - `type: optional "aws"`

              default: aws

            - `account_id: string`

            - `signed_principal: string`

              The AWS-signed ARN of the IAM principal that requested the token.

          - `Azure object`

            Asserting party: the Azure subscription the organization is bound to.

            - `type: optional "azure"`

              default: azure

            - `subscription_id: string`

          - `Gcp object`

            Asserting party: the GCP project the organization is bound to.

            - `type: optional "gcp"`

              default: gcp

            - `project_number: string`

          - `Oidc object`

            Asserting party: a customer-registered OIDC federation issuer.

            - `type: optional "oidc"`

              default: oidc

            - `issuer: optional string or null`

              The federation issuer's URL. Null when the presented credential failed verification.

        - `ip_address: optional string or null`

        - `subject: optional string or null`

          The provider's verified identifier for the caller; its form depends on the provider.

        - `user_agent: optional string or null`

      - `AttestedDeviceActor object`

        An attested mobile device authenticated via Apple App Attest.

        - `type: optional "attested_device_actor"`

          default: attested_device_actor

        - `external_client_id: string`

        - `kid_hash: string`

        - `ip_address: optional string or null`

        - `user_agent: optional string or null`

    - `id: optional string`

      Unique identifier for the activity e.g. 'activity_abcd1234'

    - `created_at: optional string`

      When this activity occurred.

      format: date-time

    - `organization_id: optional string or null`

      Organization ID this activity is associated with

    - `organization_uuid: optional string or null`

      Organization UUID where the activity occurred. Null when the activity is not tied to an organization (for example, login and logout events or calls to the Compliance API).

  - `OrgCoworkAutoModeEnabled object`

    The "Auto" permission mode in Cowork was enabled for the organization, allowing members to let Claude approve its own actions after a safety check.

    - `type: optional "org_cowork_auto_mode_enabled"`

      default: org_cowork_auto_mode_enabled

    - `actor: APIActor or UserActor or UnauthenticatedUserActor or 9 more`

      - `APIActor object`

        - `type: optional "api_actor"`

          default: api_actor

        - `api_key_id: string`

        - `ip_address: string`

        - `user_agent: string`

      - `UserActor object`

        - `type: optional "user_actor"`

          default: user_actor

        - `email_address: string`

          format: email

        - `ip_address: string`

        - `user_agent: string`

        - `user_id: string`

      - `UnauthenticatedUserActor object`

        - `type: optional "unauthenticated_user_actor"`

          default: unauthenticated_user_actor

        - `ip_address: string`

        - `user_agent: string`

        - `unauthenticated_email_address: optional string or null`

          format: email

      - `AnthropicActor object`

        - `type: optional "anthropic_actor"`

          default: anthropic_actor

        - `email_address: optional string or null`

          format: email

      - `SystemActor object`

        Automated background processing performed by Anthropic systems, acting
        without a user or customer credential.

        - `type: optional "system_actor"`

          default: system_actor

        - `service: optional string or null`

          Name of the automated process that performed the action, when known.

      - `AgentActor object`

        An agent acting under its own identity rather than a user's.

        - `type: optional "agent_actor"`

          default: agent_actor

        - `agent_id: string`

          The agent's ID, such as "cagt_01HX...".

      - `AdminAPIKeyActor object`

        - `type: optional "admin_api_key_actor"`

          default: admin_api_key_actor

        - `admin_api_key_id: string`

        - `ip_address: string`

        - `user_agent: string`

      - `ServiceAccountActor object`

        - `type: optional "service_account_actor"`

          default: service_account_actor

        - `ip_address: string`

        - `service_account_id: string`

        - `user_agent: string`

      - `ScimDirectorySyncActor object`

        - `type: optional "scim_directory_sync_actor"`

          default: scim_directory_sync_actor

        - `directory_id: string`

        - `workos_event_id: string`

        - `idp_connection_type: optional string or null`

      - `FederatedIdentityActor object`

        A federated external workload authenticated via a verified OIDC token.

        Carries the verified issuer, subject, and audience claims from the
        presented JWT.

        - `type: optional "federated_identity_actor"`

          default: federated_identity_actor

        - `issuer: string`

        - `subject: string`

        - `audience: optional array of string`

        - `ip_address: optional string or null`

        - `user_agent: optional string or null`

      - `FederatedActor object`

        An external identity asserted by a trusted provider — a cloud-provider
        gateway or a customer-registered federation issuer — acting without an
        Anthropic-provisioned account or service account.

        - `type: optional "federated_actor"`

          default: federated_actor

        - `provider: Aws or Azure or Gcp or Oidc`

          - `Aws object`

            Asserting party: the AWS account the organization is bound to.

            - `type: optional "aws"`

              default: aws

            - `account_id: string`

            - `signed_principal: string`

              The AWS-signed ARN of the IAM principal that requested the token.

          - `Azure object`

            Asserting party: the Azure subscription the organization is bound to.

            - `type: optional "azure"`

              default: azure

            - `subscription_id: string`

          - `Gcp object`

            Asserting party: the GCP project the organization is bound to.

            - `type: optional "gcp"`

              default: gcp

            - `project_number: string`

          - `Oidc object`

            Asserting party: a customer-registered OIDC federation issuer.

            - `type: optional "oidc"`

              default: oidc

            - `issuer: optional string or null`

              The federation issuer's URL. Null when the presented credential failed verification.

        - `ip_address: optional string or null`

        - `subject: optional string or null`

          The provider's verified identifier for the caller; its form depends on the provider.

        - `user_agent: optional string or null`

      - `AttestedDeviceActor object`

        An attested mobile device authenticated via Apple App Attest.

        - `type: optional "attested_device_actor"`

          default: attested_device_actor

        - `external_client_id: string`

        - `kid_hash: string`

        - `ip_address: optional string or null`

        - `user_agent: optional string or null`

    - `id: optional string`

      Unique identifier for the activity e.g. 'activity_abcd1234'

    - `created_at: optional string`

      When this activity occurred.

      format: date-time

    - `organization_id: optional string or null`

      Organization ID this activity is associated with

    - `organization_uuid: optional string or null`

      Organization UUID where the activity occurred. Null when the activity is not tied to an organization (for example, login and logout events or calls to the Compliance API).

  - `OrgCoworkBrowserPaneDisabled object`

    The in-app browser in Cowork was disabled for the organization, so Claude can no longer open or use websites in a browser pane during members' Cowork sessions.

    - `type: optional "org_cowork_browser_pane_disabled"`

      default: org_cowork_browser_pane_disabled

    - `actor: APIActor or UserActor or UnauthenticatedUserActor or 9 more`

      - `APIActor object`

        - `type: optional "api_actor"`

          default: api_actor

        - `api_key_id: string`

        - `ip_address: string`

        - `user_agent: string`

      - `UserActor object`

        - `type: optional "user_actor"`

          default: user_actor

        - `email_address: string`

          format: email

        - `ip_address: string`

        - `user_agent: string`

        - `user_id: string`

      - `UnauthenticatedUserActor object`

        - `type: optional "unauthenticated_user_actor"`

          default: unauthenticated_user_actor

        - `ip_address: string`

        - `user_agent: string`

        - `unauthenticated_email_address: optional string or null`

          format: email

      - `AnthropicActor object`

        - `type: optional "anthropic_actor"`

          default: anthropic_actor

        - `email_address: optional string or null`

          format: email

      - `SystemActor object`

        Automated background processing performed by Anthropic systems, acting
        without a user or customer credential.

        - `type: optional "system_actor"`

          default: system_actor

        - `service: optional string or null`

          Name of the automated process that performed the action, when known.

      - `AgentActor object`

        An agent acting under its own identity rather than a user's.

        - `type: optional "agent_actor"`

          default: agent_actor

        - `agent_id: string`

          The agent's ID, such as "cagt_01HX...".

      - `AdminAPIKeyActor object`

        - `type: optional "admin_api_key_actor"`

          default: admin_api_key_actor

        - `admin_api_key_id: string`

        - `ip_address: string`

        - `user_agent: string`

      - `ServiceAccountActor object`

        - `type: optional "service_account_actor"`

          default: service_account_actor

        - `ip_address: string`

        - `service_account_id: string`

        - `user_agent: string`

      - `ScimDirectorySyncActor object`

        - `type: optional "scim_directory_sync_actor"`

          default: scim_directory_sync_actor

        - `directory_id: string`

        - `workos_event_id: string`

        - `idp_connection_type: optional string or null`

      - `FederatedIdentityActor object`

        A federated external workload authenticated via a verified OIDC token.

        Carries the verified issuer, subject, and audience claims from the
        presented JWT.

        - `type: optional "federated_identity_actor"`

          default: federated_identity_actor

        - `issuer: string`

        - `subject: string`

        - `audience: optional array of string`

        - `ip_address: optional string or null`

        - `user_agent: optional string or null`

      - `FederatedActor object`

        An external identity asserted by a trusted provider — a cloud-provider
        gateway or a customer-registered federation issuer — acting without an
        Anthropic-provisioned account or service account.

        - `type: optional "federated_actor"`

          default: federated_actor

        - `provider: Aws or Azure or Gcp or Oidc`

          - `Aws object`

            Asserting party: the AWS account the organization is bound to.

            - `type: optional "aws"`

              default: aws

            - `account_id: string`

            - `signed_principal: string`

              The AWS-signed ARN of the IAM principal that requested the token.

          - `Azure object`

            Asserting party: the Azure subscription the organization is bound to.

            - `type: optional "azure"`

              default: azure

            - `subscription_id: string`

          - `Gcp object`

            Asserting party: the GCP project the organization is bound to.

            - `type: optional "gcp"`

              default: gcp

            - `project_number: string`

          - `Oidc object`

            Asserting party: a customer-registered OIDC federation issuer.

            - `type: optional "oidc"`

              default: oidc

            - `issuer: optional string or null`

              The federation issuer's URL. Null when the presented credential failed verification.

        - `ip_address: optional string or null`

        - `subject: optional string or null`

          The provider's verified identifier for the caller; its form depends on the provider.

        - `user_agent: optional string or null`

      - `AttestedDeviceActor object`

        An attested mobile device authenticated via Apple App Attest.

        - `type: optional "attested_device_actor"`

          default: attested_device_actor

        - `external_client_id: string`

        - `kid_hash: string`

        - `ip_address: optional string or null`

        - `user_agent: optional string or null`

    - `id: optional string`

      Unique identifier for the activity e.g. 'activity_abcd1234'

    - `created_at: optional string`

      When this activity occurred.

      format: date-time

    - `organization_id: optional string or null`

      Organization ID this activity is associated with

    - `organization_uuid: optional string or null`

      Organization UUID where the activity occurred. Null when the activity is not tied to an organization (for example, login and logout events or calls to the Compliance API).

  - `OrgCoworkBrowserPaneEnabled object`

    The in-app browser in Cowork was enabled for the organization, letting Claude open and use websites in a browser pane during members' Cowork sessions.

    - `type: optional "org_cowork_browser_pane_enabled"`

      default: org_cowork_browser_pane_enabled

    - `actor: APIActor or UserActor or UnauthenticatedUserActor or 9 more`

      - `APIActor object`

        - `type: optional "api_actor"`

          default: api_actor

        - `api_key_id: string`

        - `ip_address: string`

        - `user_agent: string`

      - `UserActor object`

        - `type: optional "user_actor"`

          default: user_actor

        - `email_address: string`

          format: email

        - `ip_address: string`

        - `user_agent: string`

        - `user_id: string`

      - `UnauthenticatedUserActor object`

        - `type: optional "unauthenticated_user_actor"`

          default: unauthenticated_user_actor

        - `ip_address: string`

        - `user_agent: string`

        - `unauthenticated_email_address: optional string or null`

          format: email

      - `AnthropicActor object`

        - `type: optional "anthropic_actor"`

          default: anthropic_actor

        - `email_address: optional string or null`

          format: email

      - `SystemActor object`

        Automated background processing performed by Anthropic systems, acting
        without a user or customer credential.

        - `type: optional "system_actor"`

          default: system_actor

        - `service: optional string or null`

          Name of the automated process that performed the action, when known.

      - `AgentActor object`

        An agent acting under its own identity rather than a user's.

        - `type: optional "agent_actor"`

          default: agent_actor

        - `agent_id: string`

          The agent's ID, such as "cagt_01HX...".

      - `AdminAPIKeyActor object`

        - `type: optional "admin_api_key_actor"`

          default: admin_api_key_actor

        - `admin_api_key_id: string`

        - `ip_address: string`

        - `user_agent: string`

      - `ServiceAccountActor object`

        - `type: optional "service_account_actor"`

          default: service_account_actor

        - `ip_address: string`

        - `service_account_id: string`

        - `user_agent: string`

      - `ScimDirectorySyncActor object`

        - `type: optional "scim_directory_sync_actor"`

          default: scim_directory_sync_actor

        - `directory_id: string`

        - `workos_event_id: string`

        - `idp_connection_type: optional string or null`

      - `FederatedIdentityActor object`

        A federated external workload authenticated via a verified OIDC token.

        Carries the verified issuer, subject, and audience claims from the
        presented JWT.

        - `type: optional "federated_identity_actor"`

          default: federated_identity_actor

        - `issuer: string`

        - `subject: string`

        - `audience: optional array of string`

        - `ip_address: optional string or null`

        - `user_agent: optional string or null`

      - `FederatedActor object`

        An external identity asserted by a trusted provider — a cloud-provider
        gateway or a customer-registered federation issuer — acting without an
        Anthropic-provisioned account or service account.

        - `type: optional "federated_actor"`

          default: federated_actor

        - `provider: Aws or Azure or Gcp or Oidc`

          - `Aws object`

            Asserting party: the AWS account the organization is bound to.

            - `type: optional "aws"`

              default: aws

            - `account_id: string`

            - `signed_principal: string`

              The AWS-signed ARN of the IAM principal that requested the token.

          - `Azure object`

            Asserting party: the Azure subscription the organization is bound to.

            - `type: optional "azure"`

              default: azure

            - `subscription_id: string`

          - `Gcp object`

            Asserting party: the GCP project the organization is bound to.

            - `type: optional "gcp"`

              default: gcp

            - `project_number: string`

          - `Oidc object`

            Asserting party: a customer-registered OIDC federation issuer.

            - `type: optional "oidc"`

              default: oidc

            - `issuer: optional string or null`

              The federation issuer's URL. Null when the presented credential failed verification.

        - `ip_address: optional string or null`

        - `subject: optional string or null`

          The provider's verified identifier for the caller; its form depends on the provider.

        - `user_agent: optional string or null`

      - `AttestedDeviceActor object`

        An attested mobile device authenticated via Apple App Attest.

        - `type: optional "attested_device_actor"`

          default: attested_device_actor

        - `external_client_id: string`

        - `kid_hash: string`

        - `ip_address: optional string or null`

        - `user_agent: optional string or null`

    - `id: optional string`

      Unique identifier for the activity e.g. 'activity_abcd1234'

    - `created_at: optional string`

      When this activity occurred.

      format: date-time

    - `organization_id: optional string or null`

      Organization ID this activity is associated with

    - `organization_uuid: optional string or null`

      Organization UUID where the activity occurred. Null when the activity is not tied to an organization (for example, login and logout events or calls to the Compliance API).

  - `OrgCoworkDisabled object`

    Organization cowork was disabled.

    - `type: optional "org_cowork_disabled"`

      default: org_cowork_disabled

    - `actor: APIActor or UserActor or UnauthenticatedUserActor or 9 more`

      - `APIActor object`

        - `type: optional "api_actor"`

          default: api_actor

        - `api_key_id: string`

        - `ip_address: string`

        - `user_agent: string`

      - `UserActor object`

        - `type: optional "user_actor"`

          default: user_actor

        - `email_address: string`

          format: email

        - `ip_address: string`

        - `user_agent: string`

        - `user_id: string`

      - `UnauthenticatedUserActor object`

        - `type: optional "unauthenticated_user_actor"`

          default: unauthenticated_user_actor

        - `ip_address: string`

        - `user_agent: string`

        - `unauthenticated_email_address: optional string or null`

          format: email

      - `AnthropicActor object`

        - `type: optional "anthropic_actor"`

          default: anthropic_actor

        - `email_address: optional string or null`

          format: email

      - `SystemActor object`

        Automated background processing performed by Anthropic systems, acting
        without a user or customer credential.

        - `type: optional "system_actor"`

          default: system_actor

        - `service: optional string or null`

          Name of the automated process that performed the action, when known.

      - `AgentActor object`

        An agent acting under its own identity rather than a user's.

        - `type: optional "agent_actor"`

          default: agent_actor

        - `agent_id: string`

          The agent's ID, such as "cagt_01HX...".

      - `AdminAPIKeyActor object`

        - `type: optional "admin_api_key_actor"`

          default: admin_api_key_actor

        - `admin_api_key_id: string`

        - `ip_address: string`

        - `user_agent: string`

      - `ServiceAccountActor object`

        - `type: optional "service_account_actor"`

          default: service_account_actor

        - `ip_address: string`

        - `service_account_id: string`

        - `user_agent: string`

      - `ScimDirectorySyncActor object`

        - `type: optional "scim_directory_sync_actor"`

          default: scim_directory_sync_actor

        - `directory_id: string`

        - `workos_event_id: string`

        - `idp_connection_type: optional string or null`

      - `FederatedIdentityActor object`

        A federated external workload authenticated via a verified OIDC token.

        Carries the verified issuer, subject, and audience claims from the
        presented JWT.

        - `type: optional "federated_identity_actor"`

          default: federated_identity_actor

        - `issuer: string`

        - `subject: string`

        - `audience: optional array of string`

        - `ip_address: optional string or null`

        - `user_agent: optional string or null`

      - `FederatedActor object`

        An external identity asserted by a trusted provider — a cloud-provider
        gateway or a customer-registered federation issuer — acting without an
        Anthropic-provisioned account or service account.

        - `type: optional "federated_actor"`

          default: federated_actor

        - `provider: Aws or Azure or Gcp or Oidc`

          - `Aws object`

            Asserting party: the AWS account the organization is bound to.

            - `type: optional "aws"`

              default: aws

            - `account_id: string`

            - `signed_principal: string`

              The AWS-signed ARN of the IAM principal that requested the token.

          - `Azure object`

            Asserting party: the Azure subscription the organization is bound to.

            - `type: optional "azure"`

              default: azure

            - `subscription_id: string`

          - `Gcp object`

            Asserting party: the GCP project the organization is bound to.

            - `type: optional "gcp"`

              default: gcp

            - `project_number: string`

          - `Oidc object`

            Asserting party: a customer-registered OIDC federation issuer.

            - `type: optional "oidc"`

              default: oidc

            - `issuer: optional string or null`

              The federation issuer's URL. Null when the presented credential failed verification.

        - `ip_address: optional string or null`

        - `subject: optional string or null`

          The provider's verified identifier for the caller; its form depends on the provider.

        - `user_agent: optional string or null`

      - `AttestedDeviceActor object`

        An attested mobile device authenticated via Apple App Attest.

        - `type: optional "attested_device_actor"`

          default: attested_device_actor

        - `external_client_id: string`

        - `kid_hash: string`

        - `ip_address: optional string or null`

        - `user_agent: optional string or null`

    - `id: optional string`

      Unique identifier for the activity e.g. 'activity_abcd1234'

    - `created_at: optional string`

      When this activity occurred.

      format: date-time

    - `current_value: optional boolean or null`

      Setting value immediately after this change

    - `organization_id: optional string or null`

      Organization ID this activity is associated with

    - `organization_uuid: optional string or null`

      Organization UUID where the activity occurred. Null when the activity is not tied to an organization (for example, login and logout events or calls to the Compliance API).

    - `previous_value: optional boolean or null`

      Setting value immediately before this change

  - `OrgCoworkEnabled object`

    Organization cowork was enabled.

    - `type: optional "org_cowork_enabled"`

      default: org_cowork_enabled

    - `actor: APIActor or UserActor or UnauthenticatedUserActor or 9 more`

      - `APIActor object`

        - `type: optional "api_actor"`

          default: api_actor

        - `api_key_id: string`

        - `ip_address: string`

        - `user_agent: string`

      - `UserActor object`

        - `type: optional "user_actor"`

          default: user_actor

        - `email_address: string`

          format: email

        - `ip_address: string`

        - `user_agent: string`

        - `user_id: string`

      - `UnauthenticatedUserActor object`

        - `type: optional "unauthenticated_user_actor"`

          default: unauthenticated_user_actor

        - `ip_address: string`

        - `user_agent: string`

        - `unauthenticated_email_address: optional string or null`

          format: email

      - `AnthropicActor object`

        - `type: optional "anthropic_actor"`

          default: anthropic_actor

        - `email_address: optional string or null`

          format: email

      - `SystemActor object`

        Automated background processing performed by Anthropic systems, acting
        without a user or customer credential.

        - `type: optional "system_actor"`

          default: system_actor

        - `service: optional string or null`

          Name of the automated process that performed the action, when known.

      - `AgentActor object`

        An agent acting under its own identity rather than a user's.

        - `type: optional "agent_actor"`

          default: agent_actor

        - `agent_id: string`

          The agent's ID, such as "cagt_01HX...".

      - `AdminAPIKeyActor object`

        - `type: optional "admin_api_key_actor"`

          default: admin_api_key_actor

        - `admin_api_key_id: string`

        - `ip_address: string`

        - `user_agent: string`

      - `ServiceAccountActor object`

        - `type: optional "service_account_actor"`

          default: service_account_actor

        - `ip_address: string`

        - `service_account_id: string`

        - `user_agent: string`

      - `ScimDirectorySyncActor object`

        - `type: optional "scim_directory_sync_actor"`

          default: scim_directory_sync_actor

        - `directory_id: string`

        - `workos_event_id: string`

        - `idp_connection_type: optional string or null`

      - `FederatedIdentityActor object`

        A federated external workload authenticated via a verified OIDC token.

        Carries the verified issuer, subject, and audience claims from the
        presented JWT.

        - `type: optional "federated_identity_actor"`

          default: federated_identity_actor

        - `issuer: string`

        - `subject: string`

        - `audience: optional array of string`

        - `ip_address: optional string or null`

        - `user_agent: optional string or null`

      - `FederatedActor object`

        An external identity asserted by a trusted provider — a cloud-provider
        gateway or a customer-registered federation issuer — acting without an
        Anthropic-provisioned account or service account.

        - `type: optional "federated_actor"`

          default: federated_actor

        - `provider: Aws or Azure or Gcp or Oidc`

          - `Aws object`

            Asserting party: the AWS account the organization is bound to.

            - `type: optional "aws"`

              default: aws

            - `account_id: string`

            - `signed_principal: string`

              The AWS-signed ARN of the IAM principal that requested the token.

          - `Azure object`

            Asserting party: the Azure subscription the organization is bound to.

            - `type: optional "azure"`

              default: azure

            - `subscription_id: string`

          - `Gcp object`

            Asserting party: the GCP project the organization is bound to.

            - `type: optional "gcp"`

              default: gcp

            - `project_number: string`

          - `Oidc object`

            Asserting party: a customer-registered OIDC federation issuer.

            - `type: optional "oidc"`

              default: oidc

            - `issuer: optional string or null`

              The federation issuer's URL. Null when the presented credential failed verification.

        - `ip_address: optional string or null`

        - `subject: optional string or null`

          The provider's verified identifier for the caller; its form depends on the provider.

        - `user_agent: optional string or null`

      - `AttestedDeviceActor object`

        An attested mobile device authenticated via Apple App Attest.

        - `type: optional "attested_device_actor"`

          default: attested_device_actor

        - `external_client_id: string`

        - `kid_hash: string`

        - `ip_address: optional string or null`

        - `user_agent: optional string or null`

    - `id: optional string`

      Unique identifier for the activity e.g. 'activity_abcd1234'

    - `created_at: optional string`

      When this activity occurred.

      format: date-time

    - `current_value: optional boolean or null`

      Setting value immediately after this change

    - `organization_id: optional string or null`

      Organization ID this activity is associated with

    - `organization_uuid: optional string or null`

      Organization UUID where the activity occurred. Null when the activity is not tied to an organization (for example, login and logout events or calls to the Compliance API).

    - `previous_value: optional boolean or null`

      Setting value immediately before this change

  - `OrgCoworkMcpAlwaysAllowDisabled object`

    The "Always allow" option for connector tools in Cowork was disabled for the organization, so each use of a connector tool that can make changes requires approval. Read-only connector tools are not affected by this setting.

    - `type: optional "org_cowork_mcp_always_allow_disabled"`

      default: org_cowork_mcp_always_allow_disabled

    - `actor: APIActor or UserActor or UnauthenticatedUserActor or 9 more`

      - `APIActor object`

        - `type: optional "api_actor"`

          default: api_actor

        - `api_key_id: string`

        - `ip_address: string`

        - `user_agent: string`

      - `UserActor object`

        - `type: optional "user_actor"`

          default: user_actor

        - `email_address: string`

          format: email

        - `ip_address: string`

        - `user_agent: string`

        - `user_id: string`

      - `UnauthenticatedUserActor object`

        - `type: optional "unauthenticated_user_actor"`

          default: unauthenticated_user_actor

        - `ip_address: string`

        - `user_agent: string`

        - `unauthenticated_email_address: optional string or null`

          format: email

      - `AnthropicActor object`

        - `type: optional "anthropic_actor"`

          default: anthropic_actor

        - `email_address: optional string or null`

          format: email

      - `SystemActor object`

        Automated background processing performed by Anthropic systems, acting
        without a user or customer credential.

        - `type: optional "system_actor"`

          default: system_actor

        - `service: optional string or null`

          Name of the automated process that performed the action, when known.

      - `AgentActor object`

        An agent acting under its own identity rather than a user's.

        - `type: optional "agent_actor"`

          default: agent_actor

        - `agent_id: string`

          The agent's ID, such as "cagt_01HX...".

      - `AdminAPIKeyActor object`

        - `type: optional "admin_api_key_actor"`

          default: admin_api_key_actor

        - `admin_api_key_id: string`

        - `ip_address: string`

        - `user_agent: string`

      - `ServiceAccountActor object`

        - `type: optional "service_account_actor"`

          default: service_account_actor

        - `ip_address: string`

        - `service_account_id: string`

        - `user_agent: string`

      - `ScimDirectorySyncActor object`

        - `type: optional "scim_directory_sync_actor"`

          default: scim_directory_sync_actor

        - `directory_id: string`

        - `workos_event_id: string`

        - `idp_connection_type: optional string or null`

      - `FederatedIdentityActor object`

        A federated external workload authenticated via a verified OIDC token.

        Carries the verified issuer, subject, and audience claims from the
        presented JWT.

        - `type: optional "federated_identity_actor"`

          default: federated_identity_actor

        - `issuer: string`

        - `subject: string`

        - `audience: optional array of string`

        - `ip_address: optional string or null`

        - `user_agent: optional string or null`

      - `FederatedActor object`

        An external identity asserted by a trusted provider — a cloud-provider
        gateway or a customer-registered federation issuer — acting without an
        Anthropic-provisioned account or service account.

        - `type: optional "federated_actor"`

          default: federated_actor

        - `provider: Aws or Azure or Gcp or Oidc`

          - `Aws object`

            Asserting party: the AWS account the organization is bound to.

            - `type: optional "aws"`

              default: aws

            - `account_id: string`

            - `signed_principal: string`

              The AWS-signed ARN of the IAM principal that requested the token.

          - `Azure object`

            Asserting party: the Azure subscription the organization is bound to.

            - `type: optional "azure"`

              default: azure

            - `subscription_id: string`

          - `Gcp object`

            Asserting party: the GCP project the organization is bound to.

            - `type: optional "gcp"`

              default: gcp

            - `project_number: string`

          - `Oidc object`

            Asserting party: a customer-registered OIDC federation issuer.

            - `type: optional "oidc"`

              default: oidc

            - `issuer: optional string or null`

              The federation issuer's URL. Null when the presented credential failed verification.

        - `ip_address: optional string or null`

        - `subject: optional string or null`

          The provider's verified identifier for the caller; its form depends on the provider.

        - `user_agent: optional string or null`

      - `AttestedDeviceActor object`

        An attested mobile device authenticated via Apple App Attest.

        - `type: optional "attested_device_actor"`

          default: attested_device_actor

        - `external_client_id: string`

        - `kid_hash: string`

        - `ip_address: optional string or null`

        - `user_agent: optional string or null`

    - `id: optional string`

      Unique identifier for the activity e.g. 'activity_abcd1234'

    - `created_at: optional string`

      When this activity occurred.

      format: date-time

    - `organization_id: optional string or null`

      Organization ID this activity is associated with

    - `organization_uuid: optional string or null`

      Organization UUID where the activity occurred. Null when the activity is not tied to an organization (for example, login and logout events or calls to the Compliance API).

  - `OrgCoworkMcpAlwaysAllowEnabled object`

    The "Always allow" option for connector tools in Cowork was enabled for the organization, letting members approve a connector tool that can make changes once and allow its later uses automatically. Read-only connector tools are not affected by this setting.

    - `type: optional "org_cowork_mcp_always_allow_enabled"`

      default: org_cowork_mcp_always_allow_enabled

    - `actor: APIActor or UserActor or UnauthenticatedUserActor or 9 more`

      - `APIActor object`

        - `type: optional "api_actor"`

          default: api_actor

        - `api_key_id: string`

        - `ip_address: string`

        - `user_agent: string`

      - `UserActor object`

        - `type: optional "user_actor"`

          default: user_actor

        - `email_address: string`

          format: email

        - `ip_address: string`

        - `user_agent: string`

        - `user_id: string`

      - `UnauthenticatedUserActor object`

        - `type: optional "unauthenticated_user_actor"`

          default: unauthenticated_user_actor

        - `ip_address: string`

        - `user_agent: string`

        - `unauthenticated_email_address: optional string or null`

          format: email

      - `AnthropicActor object`

        - `type: optional "anthropic_actor"`

          default: anthropic_actor

        - `email_address: optional string or null`

          format: email

      - `SystemActor object`

        Automated background processing performed by Anthropic systems, acting
        without a user or customer credential.

        - `type: optional "system_actor"`

          default: system_actor

        - `service: optional string or null`

          Name of the automated process that performed the action, when known.

      - `AgentActor object`

        An agent acting under its own identity rather than a user's.

        - `type: optional "agent_actor"`

          default: agent_actor

        - `agent_id: string`

          The agent's ID, such as "cagt_01HX...".

      - `AdminAPIKeyActor object`

        - `type: optional "admin_api_key_actor"`

          default: admin_api_key_actor

        - `admin_api_key_id: string`

        - `ip_address: string`

        - `user_agent: string`

      - `ServiceAccountActor object`

        - `type: optional "service_account_actor"`

          default: service_account_actor

        - `ip_address: string`

        - `service_account_id: string`

        - `user_agent: string`

      - `ScimDirectorySyncActor object`

        - `type: optional "scim_directory_sync_actor"`

          default: scim_directory_sync_actor

        - `directory_id: string`

        - `workos_event_id: string`

        - `idp_connection_type: optional string or null`

      - `FederatedIdentityActor object`

        A federated external workload authenticated via a verified OIDC token.

        Carries the verified issuer, subject, and audience claims from the
        presented JWT.

        - `type: optional "federated_identity_actor"`

          default: federated_identity_actor

        - `issuer: string`

        - `subject: string`

        - `audience: optional array of string`

        - `ip_address: optional string or null`

        - `user_agent: optional string or null`

      - `FederatedActor object`

        An external identity asserted by a trusted provider — a cloud-provider
        gateway or a customer-registered federation issuer — acting without an
        Anthropic-provisioned account or service account.

        - `type: optional "federated_actor"`

          default: federated_actor

        - `provider: Aws or Azure or Gcp or Oidc`

          - `Aws object`

            Asserting party: the AWS account the organization is bound to.

            - `type: optional "aws"`

              default: aws

            - `account_id: string`

            - `signed_principal: string`

              The AWS-signed ARN of the IAM principal that requested the token.

          - `Azure object`

            Asserting party: the Azure subscription the organization is bound to.

            - `type: optional "azure"`

              default: azure

            - `subscription_id: string`

          - `Gcp object`

            Asserting party: the GCP project the organization is bound to.

            - `type: optional "gcp"`

              default: gcp

            - `project_number: string`

          - `Oidc object`

            Asserting party: a customer-registered OIDC federation issuer.

            - `type: optional "oidc"`

              default: oidc

            - `issuer: optional string or null`

              The federation issuer's URL. Null when the presented credential failed verification.

        - `ip_address: optional string or null`

        - `subject: optional string or null`

          The provider's verified identifier for the caller; its form depends on the provider.

        - `user_agent: optional string or null`

      - `AttestedDeviceActor object`

        An attested mobile device authenticated via Apple App Attest.

        - `type: optional "attested_device_actor"`

          default: attested_device_actor

        - `external_client_id: string`

        - `kid_hash: string`

        - `ip_address: optional string or null`

        - `user_agent: optional string or null`

    - `id: optional string`

      Unique identifier for the activity e.g. 'activity_abcd1234'

    - `created_at: optional string`

      When this activity occurred.

      format: date-time

    - `organization_id: optional string or null`

      Organization ID this activity is associated with

    - `organization_uuid: optional string or null`

      Organization UUID where the activity occurred. Null when the activity is not tied to an organization (for example, login and logout events or calls to the Compliance API).

  - `OrgCoworkOtlpSettingsUpdated object`

    The organization's Cowork OpenTelemetry monitoring export settings were updated.

    - `type: optional "org_cowork_otlp_settings_updated"`

      default: org_cowork_otlp_settings_updated

    - `actor: APIActor or UserActor or UnauthenticatedUserActor or 9 more`

      - `APIActor object`

        - `type: optional "api_actor"`

          default: api_actor

        - `api_key_id: string`

        - `ip_address: string`

        - `user_agent: string`

      - `UserActor object`

        - `type: optional "user_actor"`

          default: user_actor

        - `email_address: string`

          format: email

        - `ip_address: string`

        - `user_agent: string`

        - `user_id: string`

      - `UnauthenticatedUserActor object`

        - `type: optional "unauthenticated_user_actor"`

          default: unauthenticated_user_actor

        - `ip_address: string`

        - `user_agent: string`

        - `unauthenticated_email_address: optional string or null`

          format: email

      - `AnthropicActor object`

        - `type: optional "anthropic_actor"`

          default: anthropic_actor

        - `email_address: optional string or null`

          format: email

      - `SystemActor object`

        Automated background processing performed by Anthropic systems, acting
        without a user or customer credential.

        - `type: optional "system_actor"`

          default: system_actor

        - `service: optional string or null`

          Name of the automated process that performed the action, when known.

      - `AgentActor object`

        An agent acting under its own identity rather than a user's.

        - `type: optional "agent_actor"`

          default: agent_actor

        - `agent_id: string`

          The agent's ID, such as "cagt_01HX...".

      - `AdminAPIKeyActor object`

        - `type: optional "admin_api_key_actor"`

          default: admin_api_key_actor

        - `admin_api_key_id: string`

        - `ip_address: string`

        - `user_agent: string`

      - `ServiceAccountActor object`

        - `type: optional "service_account_actor"`

          default: service_account_actor

        - `ip_address: string`

        - `service_account_id: string`

        - `user_agent: string`

      - `ScimDirectorySyncActor object`

        - `type: optional "scim_directory_sync_actor"`

          default: scim_directory_sync_actor

        - `directory_id: string`

        - `workos_event_id: string`

        - `idp_connection_type: optional string or null`

      - `FederatedIdentityActor object`

        A federated external workload authenticated via a verified OIDC token.

        Carries the verified issuer, subject, and audience claims from the
        presented JWT.

        - `type: optional "federated_identity_actor"`

          default: federated_identity_actor

        - `issuer: string`

        - `subject: string`

        - `audience: optional array of string`

        - `ip_address: optional string or null`

        - `user_agent: optional string or null`

      - `FederatedActor object`

        An external identity asserted by a trusted provider — a cloud-provider
        gateway or a customer-registered federation issuer — acting without an
        Anthropic-provisioned account or service account.

        - `type: optional "federated_actor"`

          default: federated_actor

        - `provider: Aws or Azure or Gcp or Oidc`

          - `Aws object`

            Asserting party: the AWS account the organization is bound to.

            - `type: optional "aws"`

              default: aws

            - `account_id: string`

            - `signed_principal: string`

              The AWS-signed ARN of the IAM principal that requested the token.

          - `Azure object`

            Asserting party: the Azure subscription the organization is bound to.

            - `type: optional "azure"`

              default: azure

            - `subscription_id: string`

          - `Gcp object`

            Asserting party: the GCP project the organization is bound to.

            - `type: optional "gcp"`

              default: gcp

            - `project_number: string`

          - `Oidc object`

            Asserting party: a customer-registered OIDC federation issuer.

            - `type: optional "oidc"`

              default: oidc

            - `issuer: optional string or null`

              The federation issuer's URL. Null when the presented credential failed verification.

        - `ip_address: optional string or null`

        - `subject: optional string or null`

          The provider's verified identifier for the caller; its form depends on the provider.

        - `user_agent: optional string or null`

      - `AttestedDeviceActor object`

        An attested mobile device authenticated via Apple App Attest.

        - `type: optional "attested_device_actor"`

          default: attested_device_actor

        - `external_client_id: string`

        - `kid_hash: string`

        - `ip_address: optional string or null`

        - `user_agent: optional string or null`

    - `id: optional string`

      Unique identifier for the activity e.g. 'activity_abcd1234'

    - `created_at: optional string`

      When this activity occurred.

      format: date-time

    - `new_otlp_content_capture: optional array of string or null`

      The organization's content-capture settings after the change, as a sorted list of category names. An empty list means content capture is explicitly turned off. Null if the settings are not set or were not modified by this update.

    - `new_otlp_endpoint: optional string or null`

      The OpenTelemetry export endpoint after the change, recorded as its scheme, host and port only (for example, `https://collector.example.com:4318`); the path, query string, user name and password are not recorded. An endpoint entered as only a host and port, without a scheme, is recorded as entered. An empty string means the endpoint was cleared. `<unparseable-url>` means the endpoint was entered in some other form, such as text that is not a URL or a URL whose port is not a number. The previous and new values can be the same even though the endpoint changed, for example when only its path changed. Null if the endpoint is unset or was not itself modified by this update.

    - `new_otlp_protocol: optional string or null`

      The OpenTelemetry export protocol after the change. Null if the protocol is unset or was not itself modified by this update.

    - `new_otlp_resource_attributes: optional string or null`

      The OpenTelemetry resource attributes after the change. `<redacted>` means the attributes were set and their value is not recorded. An empty string means the attributes were cleared. The previous and new values can both be `<redacted>` even though the attributes changed. Null if the attributes are unset or were not themselves modified by this update.

    - `organization_id: optional string or null`

      Organization ID this activity is associated with

    - `organization_uuid: optional string or null`

      Organization UUID where the activity occurred. Null when the activity is not tied to an organization (for example, login and logout events or calls to the Compliance API).

    - `otlp_headers_change: optional "cleared" or "set" or "unspecified" or null`

      Whether the OpenTelemetry export headers were set or cleared. 'set' is recorded for any non-empty submission, including resubmission of an unchanged value. Header values are never included.

      - `"cleared"`

      - `"set"`

      - `"unspecified"`

    - `previous_otlp_content_capture: optional array of string or null`

      The organization's content-capture settings before the change, as a sorted list of category names. An empty list means content capture is explicitly turned off. Null if the settings were not previously set or were not modified by this update.

    - `previous_otlp_endpoint: optional string or null`

      The OpenTelemetry export endpoint before the change, recorded as its scheme, host and port only (for example, `https://collector.example.com:4318`); the path, query string, user name and password are not recorded. An endpoint entered as only a host and port, without a scheme, is recorded as entered. An empty string means the endpoint had been cleared. `<unparseable-url>` means the endpoint was entered in some other form, such as text that is not a URL or a URL whose port is not a number. `<redacted>` means the endpoint was set and its value is not recorded. `<unavailable>` means that whether the endpoint was set is not recorded. The previous and new values can be the same even though the endpoint changed, for example when only its path changed. Null if the endpoint was previously unset or was not itself modified by this update.

    - `previous_otlp_protocol: optional string or null`

      The OpenTelemetry export protocol before the change. Null if the protocol was previously unset or was not itself modified by this update.

    - `previous_otlp_resource_attributes: optional string or null`

      The OpenTelemetry resource attributes before the change. `<redacted>` means the attributes were set and their value is not recorded. An empty string means the attributes had been cleared. `<unavailable>` means that whether the attributes were set is not recorded. The previous and new values can both be `<redacted>` even though the attributes changed. Null if the attributes were previously unset or were not themselves modified by this update.

  - `OrgCoworkRemoteDisabled object`

    Running Cowork in the cloud was disabled for the organization, so members can no longer run Cowork sessions in Anthropic-hosted remote environments.

    - `type: optional "org_cowork_remote_disabled"`

      default: org_cowork_remote_disabled

    - `actor: APIActor or UserActor or UnauthenticatedUserActor or 9 more`

      - `APIActor object`

        - `type: optional "api_actor"`

          default: api_actor

        - `api_key_id: string`

        - `ip_address: string`

        - `user_agent: string`

      - `UserActor object`

        - `type: optional "user_actor"`

          default: user_actor

        - `email_address: string`

          format: email

        - `ip_address: string`

        - `user_agent: string`

        - `user_id: string`

      - `UnauthenticatedUserActor object`

        - `type: optional "unauthenticated_user_actor"`

          default: unauthenticated_user_actor

        - `ip_address: string`

        - `user_agent: string`

        - `unauthenticated_email_address: optional string or null`

          format: email

      - `AnthropicActor object`

        - `type: optional "anthropic_actor"`

          default: anthropic_actor

        - `email_address: optional string or null`

          format: email

      - `SystemActor object`

        Automated background processing performed by Anthropic systems, acting
        without a user or customer credential.

        - `type: optional "system_actor"`

          default: system_actor

        - `service: optional string or null`

          Name of the automated process that performed the action, when known.

      - `AgentActor object`

        An agent acting under its own identity rather than a user's.

        - `type: optional "agent_actor"`

          default: agent_actor

        - `agent_id: string`

          The agent's ID, such as "cagt_01HX...".

      - `AdminAPIKeyActor object`

        - `type: optional "admin_api_key_actor"`

          default: admin_api_key_actor

        - `admin_api_key_id: string`

        - `ip_address: string`

        - `user_agent: string`

      - `ServiceAccountActor object`

        - `type: optional "service_account_actor"`

          default: service_account_actor

        - `ip_address: string`

        - `service_account_id: string`

        - `user_agent: string`

      - `ScimDirectorySyncActor object`

        - `type: optional "scim_directory_sync_actor"`

          default: scim_directory_sync_actor

        - `directory_id: string`

        - `workos_event_id: string`

        - `idp_connection_type: optional string or null`

      - `FederatedIdentityActor object`

        A federated external workload authenticated via a verified OIDC token.

        Carries the verified issuer, subject, and audience claims from the
        presented JWT.

        - `type: optional "federated_identity_actor"`

          default: federated_identity_actor

        - `issuer: string`

        - `subject: string`

        - `audience: optional array of string`

        - `ip_address: optional string or null`

        - `user_agent: optional string or null`

      - `FederatedActor object`

        An external identity asserted by a trusted provider — a cloud-provider
        gateway or a customer-registered federation issuer — acting without an
        Anthropic-provisioned account or service account.

        - `type: optional "federated_actor"`

          default: federated_actor

        - `provider: Aws or Azure or Gcp or Oidc`

          - `Aws object`

            Asserting party: the AWS account the organization is bound to.

            - `type: optional "aws"`

              default: aws

            - `account_id: string`

            - `signed_principal: string`

              The AWS-signed ARN of the IAM principal that requested the token.

          - `Azure object`

            Asserting party: the Azure subscription the organization is bound to.

            - `type: optional "azure"`

              default: azure

            - `subscription_id: string`

          - `Gcp object`

            Asserting party: the GCP project the organization is bound to.

            - `type: optional "gcp"`

              default: gcp

            - `project_number: string`

          - `Oidc object`

            Asserting party: a customer-registered OIDC federation issuer.

            - `type: optional "oidc"`

              default: oidc

            - `issuer: optional string or null`

              The federation issuer's URL. Null when the presented credential failed verification.

        - `ip_address: optional string or null`

        - `subject: optional string or null`

          The provider's verified identifier for the caller; its form depends on the provider.

        - `user_agent: optional string or null`

      - `AttestedDeviceActor object`

        An attested mobile device authenticated via Apple App Attest.

        - `type: optional "attested_device_actor"`

          default: attested_device_actor

        - `external_client_id: string`

        - `kid_hash: string`

        - `ip_address: optional string or null`

        - `user_agent: optional string or null`

    - `id: optional string`

      Unique identifier for the activity e.g. 'activity_abcd1234'

    - `created_at: optional string`

      When this activity occurred.

      format: date-time

    - `organization_id: optional string or null`

      Organization ID this activity is associated with

    - `organization_uuid: optional string or null`

      Organization UUID where the activity occurred. Null when the activity is not tied to an organization (for example, login and logout events or calls to the Compliance API).

  - `OrgCoworkRemoteEnabled object`

    Running Cowork in the cloud was enabled for the organization, allowing members to run Cowork sessions in Anthropic-hosted remote environments.

    - `type: optional "org_cowork_remote_enabled"`

      default: org_cowork_remote_enabled

    - `actor: APIActor or UserActor or UnauthenticatedUserActor or 9 more`

      - `APIActor object`

        - `type: optional "api_actor"`

          default: api_actor

        - `api_key_id: string`

        - `ip_address: string`

        - `user_agent: string`

      - `UserActor object`

        - `type: optional "user_actor"`

          default: user_actor

        - `email_address: string`

          format: email

        - `ip_address: string`

        - `user_agent: string`

        - `user_id: string`

      - `UnauthenticatedUserActor object`

        - `type: optional "unauthenticated_user_actor"`

          default: unauthenticated_user_actor

        - `ip_address: string`

        - `user_agent: string`

        - `unauthenticated_email_address: optional string or null`

          format: email

      - `AnthropicActor object`

        - `type: optional "anthropic_actor"`

          default: anthropic_actor

        - `email_address: optional string or null`

          format: email

      - `SystemActor object`

        Automated background processing performed by Anthropic systems, acting
        without a user or customer credential.

        - `type: optional "system_actor"`

          default: system_actor

        - `service: optional string or null`

          Name of the automated process that performed the action, when known.

      - `AgentActor object`

        An agent acting under its own identity rather than a user's.

        - `type: optional "agent_actor"`

          default: agent_actor

        - `agent_id: string`

          The agent's ID, such as "cagt_01HX...".

      - `AdminAPIKeyActor object`

        - `type: optional "admin_api_key_actor"`

          default: admin_api_key_actor

        - `admin_api_key_id: string`

        - `ip_address: string`

        - `user_agent: string`

      - `ServiceAccountActor object`

        - `type: optional "service_account_actor"`

          default: service_account_actor

        - `ip_address: string`

        - `service_account_id: string`

        - `user_agent: string`

      - `ScimDirectorySyncActor object`

        - `type: optional "scim_directory_sync_actor"`

          default: scim_directory_sync_actor

        - `directory_id: string`

        - `workos_event_id: string`

        - `idp_connection_type: optional string or null`

      - `FederatedIdentityActor object`

        A federated external workload authenticated via a verified OIDC token.

        Carries the verified issuer, subject, and audience claims from the
        presented JWT.

        - `type: optional "federated_identity_actor"`

          default: federated_identity_actor

        - `issuer: string`

        - `subject: string`

        - `audience: optional array of string`

        - `ip_address: optional string or null`

        - `user_agent: optional string or null`

      - `FederatedActor object`

        An external identity asserted by a trusted provider — a cloud-provider
        gateway or a customer-registered federation issuer — acting without an
        Anthropic-provisioned account or service account.

        - `type: optional "federated_actor"`

          default: federated_actor

        - `provider: Aws or Azure or Gcp or Oidc`

          - `Aws object`

            Asserting party: the AWS account the organization is bound to.

            - `type: optional "aws"`

              default: aws

            - `account_id: string`

            - `signed_principal: string`

              The AWS-signed ARN of the IAM principal that requested the token.

          - `Azure object`

            Asserting party: the Azure subscription the organization is bound to.

            - `type: optional "azure"`

              default: azure

            - `subscription_id: string`

          - `Gcp object`

            Asserting party: the GCP project the organization is bound to.

            - `type: optional "gcp"`

              default: gcp

            - `project_number: string`

          - `Oidc object`

            Asserting party: a customer-registered OIDC federation issuer.

            - `type: optional "oidc"`

              default: oidc

            - `issuer: optional string or null`

              The federation issuer's URL. Null when the presented credential failed verification.

        - `ip_address: optional string or null`

        - `subject: optional string or null`

          The provider's verified identifier for the caller; its form depends on the provider.

        - `user_agent: optional string or null`

      - `AttestedDeviceActor object`

        An attested mobile device authenticated via Apple App Attest.

        - `type: optional "attested_device_actor"`

          default: attested_device_actor

        - `external_client_id: string`

        - `kid_hash: string`

        - `ip_address: optional string or null`

        - `user_agent: optional string or null`

    - `id: optional string`

      Unique identifier for the activity e.g. 'activity_abcd1234'

    - `created_at: optional string`

      When this activity occurred.

      format: date-time

    - `organization_id: optional string or null`

      Organization ID this activity is associated with

    - `organization_uuid: optional string or null`

      Organization UUID where the activity occurred. Null when the activity is not tied to an organization (for example, login and logout events or calls to the Compliance API).

  - `OrgCreationBlocked object`

    Organization creation was blocked.

    - `type: optional "org_creation_blocked"`

      default: org_creation_blocked

    - `actor: APIActor or UserActor or UnauthenticatedUserActor or 9 more`

      - `APIActor object`

        - `type: optional "api_actor"`

          default: api_actor

        - `api_key_id: string`

        - `ip_address: string`

        - `user_agent: string`

      - `UserActor object`

        - `type: optional "user_actor"`

          default: user_actor

        - `email_address: string`

          format: email

        - `ip_address: string`

        - `user_agent: string`

        - `user_id: string`

      - `UnauthenticatedUserActor object`

        - `type: optional "unauthenticated_user_actor"`

          default: unauthenticated_user_actor

        - `ip_address: string`

        - `user_agent: string`

        - `unauthenticated_email_address: optional string or null`

          format: email

      - `AnthropicActor object`

        - `type: optional "anthropic_actor"`

          default: anthropic_actor

        - `email_address: optional string or null`

          format: email

      - `SystemActor object`

        Automated background processing performed by Anthropic systems, acting
        without a user or customer credential.

        - `type: optional "system_actor"`

          default: system_actor

        - `service: optional string or null`

          Name of the automated process that performed the action, when known.

      - `AgentActor object`

        An agent acting under its own identity rather than a user's.

        - `type: optional "agent_actor"`

          default: agent_actor

        - `agent_id: string`

          The agent's ID, such as "cagt_01HX...".

      - `AdminAPIKeyActor object`

        - `type: optional "admin_api_key_actor"`

          default: admin_api_key_actor

        - `admin_api_key_id: string`

        - `ip_address: string`

        - `user_agent: string`

      - `ServiceAccountActor object`

        - `type: optional "service_account_actor"`

          default: service_account_actor

        - `ip_address: string`

        - `service_account_id: string`

        - `user_agent: string`

      - `ScimDirectorySyncActor object`

        - `type: optional "scim_directory_sync_actor"`

          default: scim_directory_sync_actor

        - `directory_id: string`

        - `workos_event_id: string`

        - `idp_connection_type: optional string or null`

      - `FederatedIdentityActor object`

        A federated external workload authenticated via a verified OIDC token.

        Carries the verified issuer, subject, and audience claims from the
        presented JWT.

        - `type: optional "federated_identity_actor"`

          default: federated_identity_actor

        - `issuer: string`

        - `subject: string`

        - `audience: optional array of string`

        - `ip_address: optional string or null`

        - `user_agent: optional string or null`

      - `FederatedActor object`

        An external identity asserted by a trusted provider — a cloud-provider
        gateway or a customer-registered federation issuer — acting without an
        Anthropic-provisioned account or service account.

        - `type: optional "federated_actor"`

          default: federated_actor

        - `provider: Aws or Azure or Gcp or Oidc`

          - `Aws object`

            Asserting party: the AWS account the organization is bound to.

            - `type: optional "aws"`

              default: aws

            - `account_id: string`

            - `signed_principal: string`

              The AWS-signed ARN of the IAM principal that requested the token.

          - `Azure object`

            Asserting party: the Azure subscription the organization is bound to.

            - `type: optional "azure"`

              default: azure

            - `subscription_id: string`

          - `Gcp object`

            Asserting party: the GCP project the organization is bound to.

            - `type: optional "gcp"`

              default: gcp

            - `project_number: string`

          - `Oidc object`

            Asserting party: a customer-registered OIDC federation issuer.

            - `type: optional "oidc"`

              default: oidc

            - `issuer: optional string or null`

              The federation issuer's URL. Null when the presented credential failed verification.

        - `ip_address: optional string or null`

        - `subject: optional string or null`

          The provider's verified identifier for the caller; its form depends on the provider.

        - `user_agent: optional string or null`

      - `AttestedDeviceActor object`

        An attested mobile device authenticated via Apple App Attest.

        - `type: optional "attested_device_actor"`

          default: attested_device_actor

        - `external_client_id: string`

        - `kid_hash: string`

        - `ip_address: optional string or null`

        - `user_agent: optional string or null`

    - `id: optional string`

      Unique identifier for the activity e.g. 'activity_abcd1234'

    - `created_at: optional string`

      When this activity occurred.

      format: date-time

    - `organization_id: optional string or null`

      Organization ID this activity is associated with

    - `organization_uuid: optional string or null`

      Organization UUID where the activity occurred. Null when the activity is not tied to an organization (for example, login and logout events or calls to the Compliance API).

    - `reason: optional string or null`

      "blocked" when the organization started preventing users with an email address at one of its verified domains from creating new organizations, "unblocked" when it stopped.

  - `OrgDataExportAccessed object`

    Organization data export file was accessed/downloaded via signed URL.

    - `type: optional "org_data_export_accessed"`

      default: org_data_export_accessed

    - `actor: APIActor or UserActor or UnauthenticatedUserActor or 9 more`

      - `APIActor object`

        - `type: optional "api_actor"`

          default: api_actor

        - `api_key_id: string`

        - `ip_address: string`

        - `user_agent: string`

      - `UserActor object`

        - `type: optional "user_actor"`

          default: user_actor

        - `email_address: string`

          format: email

        - `ip_address: string`

        - `user_agent: string`

        - `user_id: string`

      - `UnauthenticatedUserActor object`

        - `type: optional "unauthenticated_user_actor"`

          default: unauthenticated_user_actor

        - `ip_address: string`

        - `user_agent: string`

        - `unauthenticated_email_address: optional string or null`

          format: email

      - `AnthropicActor object`

        - `type: optional "anthropic_actor"`

          default: anthropic_actor

        - `email_address: optional string or null`

          format: email

      - `SystemActor object`

        Automated background processing performed by Anthropic systems, acting
        without a user or customer credential.

        - `type: optional "system_actor"`

          default: system_actor

        - `service: optional string or null`

          Name of the automated process that performed the action, when known.

      - `AgentActor object`

        An agent acting under its own identity rather than a user's.

        - `type: optional "agent_actor"`

          default: agent_actor

        - `agent_id: string`

          The agent's ID, such as "cagt_01HX...".

      - `AdminAPIKeyActor object`

        - `type: optional "admin_api_key_actor"`

          default: admin_api_key_actor

        - `admin_api_key_id: string`

        - `ip_address: string`

        - `user_agent: string`

      - `ServiceAccountActor object`

        - `type: optional "service_account_actor"`

          default: service_account_actor

        - `ip_address: string`

        - `service_account_id: string`

        - `user_agent: string`

      - `ScimDirectorySyncActor object`

        - `type: optional "scim_directory_sync_actor"`

          default: scim_directory_sync_actor

        - `directory_id: string`

        - `workos_event_id: string`

        - `idp_connection_type: optional string or null`

      - `FederatedIdentityActor object`

        A federated external workload authenticated via a verified OIDC token.

        Carries the verified issuer, subject, and audience claims from the
        presented JWT.

        - `type: optional "federated_identity_actor"`

          default: federated_identity_actor

        - `issuer: string`

        - `subject: string`

        - `audience: optional array of string`

        - `ip_address: optional string or null`

        - `user_agent: optional string or null`

      - `FederatedActor object`

        An external identity asserted by a trusted provider — a cloud-provider
        gateway or a customer-registered federation issuer — acting without an
        Anthropic-provisioned account or service account.

        - `type: optional "federated_actor"`

          default: federated_actor

        - `provider: Aws or Azure or Gcp or Oidc`

          - `Aws object`

            Asserting party: the AWS account the organization is bound to.

            - `type: optional "aws"`

              default: aws

            - `account_id: string`

            - `signed_principal: string`

              The AWS-signed ARN of the IAM principal that requested the token.

          - `Azure object`

            Asserting party: the Azure subscription the organization is bound to.

            - `type: optional "azure"`

              default: azure

            - `subscription_id: string`

          - `Gcp object`

            Asserting party: the GCP project the organization is bound to.

            - `type: optional "gcp"`

              default: gcp

            - `project_number: string`

          - `Oidc object`

            Asserting party: a customer-registered OIDC federation issuer.

            - `type: optional "oidc"`

              default: oidc

            - `issuer: optional string or null`

              The federation issuer's URL. Null when the presented credential failed verification.

        - `ip_address: optional string or null`

        - `subject: optional string or null`

          The provider's verified identifier for the caller; its form depends on the provider.

        - `user_agent: optional string or null`

      - `AttestedDeviceActor object`

        An attested mobile device authenticated via Apple App Attest.

        - `type: optional "attested_device_actor"`

          default: attested_device_actor

        - `external_client_id: string`

        - `kid_hash: string`

        - `ip_address: optional string or null`

        - `user_agent: optional string or null`

    - `id: optional string`

      Unique identifier for the activity e.g. 'activity_abcd1234'

    - `created_at: optional string`

      When this activity occurred.

      format: date-time

    - `export_type: optional "conversations" or "unspecified" or "workbench" or null`

      Which data set was downloaded. Absent on records written before this field was introduced.

      - `"conversations"`

      - `"unspecified"`

      - `"workbench"`

    - `organization_id: optional string or null`

      Organization ID this activity is associated with

    - `organization_uuid: optional string or null`

      Organization UUID where the activity occurred. Null when the activity is not tied to an organization (for example, login and logout events or calls to the Compliance API).

    - `scope: optional "member_own_data" or "unspecified" or null`

      Breadth of the export: 'member_own_data' when it holds only the requesting member's own data. Absent on every other export, and on records written before this field was introduced.

      - `"member_own_data"`

      - `"unspecified"`

  - `OrgDataExportCompleted object`

    Organization data export was completed.

    - `type: optional "org_data_export_completed"`

      default: org_data_export_completed

    - `actor: APIActor or UserActor or UnauthenticatedUserActor or 9 more`

      - `APIActor object`

        - `type: optional "api_actor"`

          default: api_actor

        - `api_key_id: string`

        - `ip_address: string`

        - `user_agent: string`

      - `UserActor object`

        - `type: optional "user_actor"`

          default: user_actor

        - `email_address: string`

          format: email

        - `ip_address: string`

        - `user_agent: string`

        - `user_id: string`

      - `UnauthenticatedUserActor object`

        - `type: optional "unauthenticated_user_actor"`

          default: unauthenticated_user_actor

        - `ip_address: string`

        - `user_agent: string`

        - `unauthenticated_email_address: optional string or null`

          format: email

      - `AnthropicActor object`

        - `type: optional "anthropic_actor"`

          default: anthropic_actor

        - `email_address: optional string or null`

          format: email

      - `SystemActor object`

        Automated background processing performed by Anthropic systems, acting
        without a user or customer credential.

        - `type: optional "system_actor"`

          default: system_actor

        - `service: optional string or null`

          Name of the automated process that performed the action, when known.

      - `AgentActor object`

        An agent acting under its own identity rather than a user's.

        - `type: optional "agent_actor"`

          default: agent_actor

        - `agent_id: string`

          The agent's ID, such as "cagt_01HX...".

      - `AdminAPIKeyActor object`

        - `type: optional "admin_api_key_actor"`

          default: admin_api_key_actor

        - `admin_api_key_id: string`

        - `ip_address: string`

        - `user_agent: string`

      - `ServiceAccountActor object`

        - `type: optional "service_account_actor"`

          default: service_account_actor

        - `ip_address: string`

        - `service_account_id: string`

        - `user_agent: string`

      - `ScimDirectorySyncActor object`

        - `type: optional "scim_directory_sync_actor"`

          default: scim_directory_sync_actor

        - `directory_id: string`

        - `workos_event_id: string`

        - `idp_connection_type: optional string or null`

      - `FederatedIdentityActor object`

        A federated external workload authenticated via a verified OIDC token.

        Carries the verified issuer, subject, and audience claims from the
        presented JWT.

        - `type: optional "federated_identity_actor"`

          default: federated_identity_actor

        - `issuer: string`

        - `subject: string`

        - `audience: optional array of string`

        - `ip_address: optional string or null`

        - `user_agent: optional string or null`

      - `FederatedActor object`

        An external identity asserted by a trusted provider — a cloud-provider
        gateway or a customer-registered federation issuer — acting without an
        Anthropic-provisioned account or service account.

        - `type: optional "federated_actor"`

          default: federated_actor

        - `provider: Aws or Azure or Gcp or Oidc`

          - `Aws object`

            Asserting party: the AWS account the organization is bound to.

            - `type: optional "aws"`

              default: aws

            - `account_id: string`

            - `signed_principal: string`

              The AWS-signed ARN of the IAM principal that requested the token.

          - `Azure object`

            Asserting party: the Azure subscription the organization is bound to.

            - `type: optional "azure"`

              default: azure

            - `subscription_id: string`

          - `Gcp object`

            Asserting party: the GCP project the organization is bound to.

            - `type: optional "gcp"`

              default: gcp

            - `project_number: string`

          - `Oidc object`

            Asserting party: a customer-registered OIDC federation issuer.

            - `type: optional "oidc"`

              default: oidc

            - `issuer: optional string or null`

              The federation issuer's URL. Null when the presented credential failed verification.

        - `ip_address: optional string or null`

        - `subject: optional string or null`

          The provider's verified identifier for the caller; its form depends on the provider.

        - `user_agent: optional string or null`

      - `AttestedDeviceActor object`

        An attested mobile device authenticated via Apple App Attest.

        - `type: optional "attested_device_actor"`

          default: attested_device_actor

        - `external_client_id: string`

        - `kid_hash: string`

        - `ip_address: optional string or null`

        - `user_agent: optional string or null`

    - `id: optional string`

      Unique identifier for the activity e.g. 'activity_abcd1234'

    - `created_at: optional string`

      When this activity occurred.

      format: date-time

    - `export_type: optional "conversations" or "unspecified" or "workbench" or null`

      Which data set was exported. Absent on records written before this field was introduced.

      - `"conversations"`

      - `"unspecified"`

      - `"workbench"`

    - `organization_id: optional string or null`

      Organization ID this activity is associated with

    - `organization_uuid: optional string or null`

      Organization UUID where the activity occurred. Null when the activity is not tied to an organization (for example, login and logout events or calls to the Compliance API).

    - `scope: optional "member_own_data" or "unspecified" or null`

      Breadth of the export: 'member_own_data' when it holds only the requesting member's own data. Absent on every other export, and on records written before this field was introduced.

      - `"member_own_data"`

      - `"unspecified"`

  - `OrgDataExportStarted object`

    Organization data export was started.

    - `type: optional "org_data_export_started"`

      default: org_data_export_started

    - `actor: APIActor or UserActor or UnauthenticatedUserActor or 9 more`

      - `APIActor object`

        - `type: optional "api_actor"`

          default: api_actor

        - `api_key_id: string`

        - `ip_address: string`

        - `user_agent: string`

      - `UserActor object`

        - `type: optional "user_actor"`

          default: user_actor

        - `email_address: string`

          format: email

        - `ip_address: string`

        - `user_agent: string`

        - `user_id: string`

      - `UnauthenticatedUserActor object`

        - `type: optional "unauthenticated_user_actor"`

          default: unauthenticated_user_actor

        - `ip_address: string`

        - `user_agent: string`

        - `unauthenticated_email_address: optional string or null`

          format: email

      - `AnthropicActor object`

        - `type: optional "anthropic_actor"`

          default: anthropic_actor

        - `email_address: optional string or null`

          format: email

      - `SystemActor object`

        Automated background processing performed by Anthropic systems, acting
        without a user or customer credential.

        - `type: optional "system_actor"`

          default: system_actor

        - `service: optional string or null`

          Name of the automated process that performed the action, when known.

      - `AgentActor object`

        An agent acting under its own identity rather than a user's.

        - `type: optional "agent_actor"`

          default: agent_actor

        - `agent_id: string`

          The agent's ID, such as "cagt_01HX...".

      - `AdminAPIKeyActor object`

        - `type: optional "admin_api_key_actor"`

          default: admin_api_key_actor

        - `admin_api_key_id: string`

        - `ip_address: string`

        - `user_agent: string`

      - `ServiceAccountActor object`

        - `type: optional "service_account_actor"`

          default: service_account_actor

        - `ip_address: string`

        - `service_account_id: string`

        - `user_agent: string`

      - `ScimDirectorySyncActor object`

        - `type: optional "scim_directory_sync_actor"`

          default: scim_directory_sync_actor

        - `directory_id: string`

        - `workos_event_id: string`

        - `idp_connection_type: optional string or null`

      - `FederatedIdentityActor object`

        A federated external workload authenticated via a verified OIDC token.

        Carries the verified issuer, subject, and audience claims from the
        presented JWT.

        - `type: optional "federated_identity_actor"`

          default: federated_identity_actor

        - `issuer: string`

        - `subject: string`

        - `audience: optional array of string`

        - `ip_address: optional string or null`

        - `user_agent: optional string or null`

      - `FederatedActor object`

        An external identity asserted by a trusted provider — a cloud-provider
        gateway or a customer-registered federation issuer — acting without an
        Anthropic-provisioned account or service account.

        - `type: optional "federated_actor"`

          default: federated_actor

        - `provider: Aws or Azure or Gcp or Oidc`

          - `Aws object`

            Asserting party: the AWS account the organization is bound to.

            - `type: optional "aws"`

              default: aws

            - `account_id: string`

            - `signed_principal: string`

              The AWS-signed ARN of the IAM principal that requested the token.

          - `Azure object`

            Asserting party: the Azure subscription the organization is bound to.

            - `type: optional "azure"`

              default: azure

            - `subscription_id: string`

          - `Gcp object`

            Asserting party: the GCP project the organization is bound to.

            - `type: optional "gcp"`

              default: gcp

            - `project_number: string`

          - `Oidc object`

            Asserting party: a customer-registered OIDC federation issuer.

            - `type: optional "oidc"`

              default: oidc

            - `issuer: optional string or null`

              The federation issuer's URL. Null when the presented credential failed verification.

        - `ip_address: optional string or null`

        - `subject: optional string or null`

          The provider's verified identifier for the caller; its form depends on the provider.

        - `user_agent: optional string or null`

      - `AttestedDeviceActor object`

        An attested mobile device authenticated via Apple App Attest.

        - `type: optional "attested_device_actor"`

          default: attested_device_actor

        - `external_client_id: string`

        - `kid_hash: string`

        - `ip_address: optional string or null`

        - `user_agent: optional string or null`

    - `id: optional string`

      Unique identifier for the activity e.g. 'activity_abcd1234'

    - `created_at: optional string`

      When this activity occurred.

      format: date-time

    - `export_type: optional "conversations" or "unspecified" or "workbench" or null`

      Which data set was exported. Absent on records written before this field was introduced.

      - `"conversations"`

      - `"unspecified"`

      - `"workbench"`

    - `organization_id: optional string or null`

      Organization ID this activity is associated with

    - `organization_uuid: optional string or null`

      Organization UUID where the activity occurred. Null when the activity is not tied to an organization (for example, login and logout events or calls to the Compliance API).

    - `scope: optional "member_own_data" or "organization" or "unspecified" or null`

      Breadth of the export: 'member_own_data' when it holds only the requesting member's own data. Absent on every other export, and on records written before this field was introduced.

      - `"member_own_data"`

      - `"organization"`

      - `"unspecified"`

  - `OrgDataResidencyUpdated object`

    The organization's inference data residency settings were updated.

    - `type: optional "org_data_residency_updated"`

      default: org_data_residency_updated

    - `actor: APIActor or UserActor or UnauthenticatedUserActor or 9 more`

      - `APIActor object`

        - `type: optional "api_actor"`

          default: api_actor

        - `api_key_id: string`

        - `ip_address: string`

        - `user_agent: string`

      - `UserActor object`

        - `type: optional "user_actor"`

          default: user_actor

        - `email_address: string`

          format: email

        - `ip_address: string`

        - `user_agent: string`

        - `user_id: string`

      - `UnauthenticatedUserActor object`

        - `type: optional "unauthenticated_user_actor"`

          default: unauthenticated_user_actor

        - `ip_address: string`

        - `user_agent: string`

        - `unauthenticated_email_address: optional string or null`

          format: email

      - `AnthropicActor object`

        - `type: optional "anthropic_actor"`

          default: anthropic_actor

        - `email_address: optional string or null`

          format: email

      - `SystemActor object`

        Automated background processing performed by Anthropic systems, acting
        without a user or customer credential.

        - `type: optional "system_actor"`

          default: system_actor

        - `service: optional string or null`

          Name of the automated process that performed the action, when known.

      - `AgentActor object`

        An agent acting under its own identity rather than a user's.

        - `type: optional "agent_actor"`

          default: agent_actor

        - `agent_id: string`

          The agent's ID, such as "cagt_01HX...".

      - `AdminAPIKeyActor object`

        - `type: optional "admin_api_key_actor"`

          default: admin_api_key_actor

        - `admin_api_key_id: string`

        - `ip_address: string`

        - `user_agent: string`

      - `ServiceAccountActor object`

        - `type: optional "service_account_actor"`

          default: service_account_actor

        - `ip_address: string`

        - `service_account_id: string`

        - `user_agent: string`

      - `ScimDirectorySyncActor object`

        - `type: optional "scim_directory_sync_actor"`

          default: scim_directory_sync_actor

        - `directory_id: string`

        - `workos_event_id: string`

        - `idp_connection_type: optional string or null`

      - `FederatedIdentityActor object`

        A federated external workload authenticated via a verified OIDC token.

        Carries the verified issuer, subject, and audience claims from the
        presented JWT.

        - `type: optional "federated_identity_actor"`

          default: federated_identity_actor

        - `issuer: string`

        - `subject: string`

        - `audience: optional array of string`

        - `ip_address: optional string or null`

        - `user_agent: optional string or null`

      - `FederatedActor object`

        An external identity asserted by a trusted provider — a cloud-provider
        gateway or a customer-registered federation issuer — acting without an
        Anthropic-provisioned account or service account.

        - `type: optional "federated_actor"`

          default: federated_actor

        - `provider: Aws or Azure or Gcp or Oidc`

          - `Aws object`

            Asserting party: the AWS account the organization is bound to.

            - `type: optional "aws"`

              default: aws

            - `account_id: string`

            - `signed_principal: string`

              The AWS-signed ARN of the IAM principal that requested the token.

          - `Azure object`

            Asserting party: the Azure subscription the organization is bound to.

            - `type: optional "azure"`

              default: azure

            - `subscription_id: string`

          - `Gcp object`

            Asserting party: the GCP project the organization is bound to.

            - `type: optional "gcp"`

              default: gcp

            - `project_number: string`

          - `Oidc object`

            Asserting party: a customer-registered OIDC federation issuer.

            - `type: optional "oidc"`

              default: oidc

            - `issuer: optional string or null`

              The federation issuer's URL. Null when the presented credential failed verification.

        - `ip_address: optional string or null`

        - `subject: optional string or null`

          The provider's verified identifier for the caller; its form depends on the provider.

        - `user_agent: optional string or null`

      - `AttestedDeviceActor object`

        An attested mobile device authenticated via Apple App Attest.

        - `type: optional "attested_device_actor"`

          default: attested_device_actor

        - `external_client_id: string`

        - `kid_hash: string`

        - `ip_address: optional string or null`

        - `user_agent: optional string or null`

    - `id: optional string`

      Unique identifier for the activity e.g. 'activity_abcd1234'

    - `created_at: optional string`

      When this activity occurred.

      format: date-time

    - `organization_id: optional string or null`

      Organization ID this activity is associated with

    - `organization_uuid: optional string or null`

      Organization UUID where the activity occurred. Null when the activity is not tied to an organization (for example, login and logout events or calls to the Compliance API).

    - `updates: optional array of object`

      The field-level changes applied in this update

      - `type: "allowed_inference_geos" or "default_inference_geo" or "unspecified"`

        The data residency setting that changed

        - `"allowed_inference_geos"`

        - `"default_inference_geo"`

        - `"unspecified"`

      - `current_value: optional string or null`

        Setting value immediately after this change. For allowed_inference_geos: a comma-separated list of geo codes (e.g. 'global,us'), or the literal 'unrestricted'. For default_inference_geo: a single geo code.

      - `previous_value: optional string or null`

        Setting value immediately before this change. For allowed_inference_geos: a comma-separated list of geo codes (e.g. 'global,us'), or the literal 'unrestricted'. For default_inference_geo: a single geo code.

  - `OrgDeletedViaBulk object`

    Organization was deleted via bulk operation.

    - `type: optional "org_deleted_via_bulk"`

      default: org_deleted_via_bulk

    - `actor: APIActor or UserActor or UnauthenticatedUserActor or 9 more`

      - `APIActor object`

        - `type: optional "api_actor"`

          default: api_actor

        - `api_key_id: string`

        - `ip_address: string`

        - `user_agent: string`

      - `UserActor object`

        - `type: optional "user_actor"`

          default: user_actor

        - `email_address: string`

          format: email

        - `ip_address: string`

        - `user_agent: string`

        - `user_id: string`

      - `UnauthenticatedUserActor object`

        - `type: optional "unauthenticated_user_actor"`

          default: unauthenticated_user_actor

        - `ip_address: string`

        - `user_agent: string`

        - `unauthenticated_email_address: optional string or null`

          format: email

      - `AnthropicActor object`

        - `type: optional "anthropic_actor"`

          default: anthropic_actor

        - `email_address: optional string or null`

          format: email

      - `SystemActor object`

        Automated background processing performed by Anthropic systems, acting
        without a user or customer credential.

        - `type: optional "system_actor"`

          default: system_actor

        - `service: optional string or null`

          Name of the automated process that performed the action, when known.

      - `AgentActor object`

        An agent acting under its own identity rather than a user's.

        - `type: optional "agent_actor"`

          default: agent_actor

        - `agent_id: string`

          The agent's ID, such as "cagt_01HX...".

      - `AdminAPIKeyActor object`

        - `type: optional "admin_api_key_actor"`

          default: admin_api_key_actor

        - `admin_api_key_id: string`

        - `ip_address: string`

        - `user_agent: string`

      - `ServiceAccountActor object`

        - `type: optional "service_account_actor"`

          default: service_account_actor

        - `ip_address: string`

        - `service_account_id: string`

        - `user_agent: string`

      - `ScimDirectorySyncActor object`

        - `type: optional "scim_directory_sync_actor"`

          default: scim_directory_sync_actor

        - `directory_id: string`

        - `workos_event_id: string`

        - `idp_connection_type: optional string or null`

      - `FederatedIdentityActor object`

        A federated external workload authenticated via a verified OIDC token.

        Carries the verified issuer, subject, and audience claims from the
        presented JWT.

        - `type: optional "federated_identity_actor"`

          default: federated_identity_actor

        - `issuer: string`

        - `subject: string`

        - `audience: optional array of string`

        - `ip_address: optional string or null`

        - `user_agent: optional string or null`

      - `FederatedActor object`

        An external identity asserted by a trusted provider — a cloud-provider
        gateway or a customer-registered federation issuer — acting without an
        Anthropic-provisioned account or service account.

        - `type: optional "federated_actor"`

          default: federated_actor

        - `provider: Aws or Azure or Gcp or Oidc`

          - `Aws object`

            Asserting party: the AWS account the organization is bound to.

            - `type: optional "aws"`

              default: aws

            - `account_id: string`

            - `signed_principal: string`

              The AWS-signed ARN of the IAM principal that requested the token.

          - `Azure object`

            Asserting party: the Azure subscription the organization is bound to.

            - `type: optional "azure"`

              default: azure

            - `subscription_id: string`

          - `Gcp object`

            Asserting party: the GCP project the organization is bound to.

            - `type: optional "gcp"`

              default: gcp

            - `project_number: string`

          - `Oidc object`

            Asserting party: a customer-registered OIDC federation issuer.

            - `type: optional "oidc"`

              default: oidc

            - `issuer: optional string or null`

              The federation issuer's URL. Null when the presented credential failed verification.

        - `ip_address: optional string or null`

        - `subject: optional string or null`

          The provider's verified identifier for the caller; its form depends on the provider.

        - `user_agent: optional string or null`

      - `AttestedDeviceActor object`

        An attested mobile device authenticated via Apple App Attest.

        - `type: optional "attested_device_actor"`

          default: attested_device_actor

        - `external_client_id: string`

        - `kid_hash: string`

        - `ip_address: optional string or null`

        - `user_agent: optional string or null`

    - `id: optional string`

      Unique identifier for the activity e.g. 'activity_abcd1234'

    - `created_at: optional string`

      When this activity occurred.

      format: date-time

    - `organization_id: optional string or null`

      Organization ID this activity is associated with

    - `organization_uuid: optional string or null`

      Organization UUID where the activity occurred. Null when the activity is not tied to an organization (for example, login and logout events or calls to the Compliance API).

  - `OrgDeletionRequested object`

    Organization deletion was requested.

    - `type: optional "org_deletion_requested"`

      default: org_deletion_requested

    - `actor: APIActor or UserActor or UnauthenticatedUserActor or 9 more`

      - `APIActor object`

        - `type: optional "api_actor"`

          default: api_actor

        - `api_key_id: string`

        - `ip_address: string`

        - `user_agent: string`

      - `UserActor object`

        - `type: optional "user_actor"`

          default: user_actor

        - `email_address: string`

          format: email

        - `ip_address: string`

        - `user_agent: string`

        - `user_id: string`

      - `UnauthenticatedUserActor object`

        - `type: optional "unauthenticated_user_actor"`

          default: unauthenticated_user_actor

        - `ip_address: string`

        - `user_agent: string`

        - `unauthenticated_email_address: optional string or null`

          format: email

      - `AnthropicActor object`

        - `type: optional "anthropic_actor"`

          default: anthropic_actor

        - `email_address: optional string or null`

          format: email

      - `SystemActor object`

        Automated background processing performed by Anthropic systems, acting
        without a user or customer credential.

        - `type: optional "system_actor"`

          default: system_actor

        - `service: optional string or null`

          Name of the automated process that performed the action, when known.

      - `AgentActor object`

        An agent acting under its own identity rather than a user's.

        - `type: optional "agent_actor"`

          default: agent_actor

        - `agent_id: string`

          The agent's ID, such as "cagt_01HX...".

      - `AdminAPIKeyActor object`

        - `type: optional "admin_api_key_actor"`

          default: admin_api_key_actor

        - `admin_api_key_id: string`

        - `ip_address: string`

        - `user_agent: string`

      - `ServiceAccountActor object`

        - `type: optional "service_account_actor"`

          default: service_account_actor

        - `ip_address: string`

        - `service_account_id: string`

        - `user_agent: string`

      - `ScimDirectorySyncActor object`

        - `type: optional "scim_directory_sync_actor"`

          default: scim_directory_sync_actor

        - `directory_id: string`

        - `workos_event_id: string`

        - `idp_connection_type: optional string or null`

      - `FederatedIdentityActor object`

        A federated external workload authenticated via a verified OIDC token.

        Carries the verified issuer, subject, and audience claims from the
        presented JWT.

        - `type: optional "federated_identity_actor"`

          default: federated_identity_actor

        - `issuer: string`

        - `subject: string`

        - `audience: optional array of string`

        - `ip_address: optional string or null`

        - `user_agent: optional string or null`

      - `FederatedActor object`

        An external identity asserted by a trusted provider — a cloud-provider
        gateway or a customer-registered federation issuer — acting without an
        Anthropic-provisioned account or service account.

        - `type: optional "federated_actor"`

          default: federated_actor

        - `provider: Aws or Azure or Gcp or Oidc`

          - `Aws object`

            Asserting party: the AWS account the organization is bound to.

            - `type: optional "aws"`

              default: aws

            - `account_id: string`

            - `signed_principal: string`

              The AWS-signed ARN of the IAM principal that requested the token.

          - `Azure object`

            Asserting party: the Azure subscription the organization is bound to.

            - `type: optional "azure"`

              default: azure

            - `subscription_id: string`

          - `Gcp object`

            Asserting party: the GCP project the organization is bound to.

            - `type: optional "gcp"`

              default: gcp

            - `project_number: string`

          - `Oidc object`

            Asserting party: a customer-registered OIDC federation issuer.

            - `type: optional "oidc"`

              default: oidc

            - `issuer: optional string or null`

              The federation issuer's URL. Null when the presented credential failed verification.

        - `ip_address: optional string or null`

        - `subject: optional string or null`

          The provider's verified identifier for the caller; its form depends on the provider.

        - `user_agent: optional string or null`

      - `AttestedDeviceActor object`

        An attested mobile device authenticated via Apple App Attest.

        - `type: optional "attested_device_actor"`

          default: attested_device_actor

        - `external_client_id: string`

        - `kid_hash: string`

        - `ip_address: optional string or null`

        - `user_agent: optional string or null`

    - `id: optional string`

      Unique identifier for the activity e.g. 'activity_abcd1234'

    - `created_at: optional string`

      When this activity occurred.

      format: date-time

    - `organization_id: optional string or null`

      Organization ID this activity is associated with

    - `organization_uuid: optional string or null`

      Organization UUID where the activity occurred. Null when the activity is not tied to an organization (for example, login and logout events or calls to the Compliance API).

  - `OrgDirectoryResyncCompleted object`

    Organization directory resync completed successfully.

    - `type: optional "org_directory_resync_completed"`

      default: org_directory_resync_completed

    - `actor: APIActor or UserActor or UnauthenticatedUserActor or 9 more`

      - `APIActor object`

        - `type: optional "api_actor"`

          default: api_actor

        - `api_key_id: string`

        - `ip_address: string`

        - `user_agent: string`

      - `UserActor object`

        - `type: optional "user_actor"`

          default: user_actor

        - `email_address: string`

          format: email

        - `ip_address: string`

        - `user_agent: string`

        - `user_id: string`

      - `UnauthenticatedUserActor object`

        - `type: optional "unauthenticated_user_actor"`

          default: unauthenticated_user_actor

        - `ip_address: string`

        - `user_agent: string`

        - `unauthenticated_email_address: optional string or null`

          format: email

      - `AnthropicActor object`

        - `type: optional "anthropic_actor"`

          default: anthropic_actor

        - `email_address: optional string or null`

          format: email

      - `SystemActor object`

        Automated background processing performed by Anthropic systems, acting
        without a user or customer credential.

        - `type: optional "system_actor"`

          default: system_actor

        - `service: optional string or null`

          Name of the automated process that performed the action, when known.

      - `AgentActor object`

        An agent acting under its own identity rather than a user's.

        - `type: optional "agent_actor"`

          default: agent_actor

        - `agent_id: string`

          The agent's ID, such as "cagt_01HX...".

      - `AdminAPIKeyActor object`

        - `type: optional "admin_api_key_actor"`

          default: admin_api_key_actor

        - `admin_api_key_id: string`

        - `ip_address: string`

        - `user_agent: string`

      - `ServiceAccountActor object`

        - `type: optional "service_account_actor"`

          default: service_account_actor

        - `ip_address: string`

        - `service_account_id: string`

        - `user_agent: string`

      - `ScimDirectorySyncActor object`

        - `type: optional "scim_directory_sync_actor"`

          default: scim_directory_sync_actor

        - `directory_id: string`

        - `workos_event_id: string`

        - `idp_connection_type: optional string or null`

      - `FederatedIdentityActor object`

        A federated external workload authenticated via a verified OIDC token.

        Carries the verified issuer, subject, and audience claims from the
        presented JWT.

        - `type: optional "federated_identity_actor"`

          default: federated_identity_actor

        - `issuer: string`

        - `subject: string`

        - `audience: optional array of string`

        - `ip_address: optional string or null`

        - `user_agent: optional string or null`

      - `FederatedActor object`

        An external identity asserted by a trusted provider — a cloud-provider
        gateway or a customer-registered federation issuer — acting without an
        Anthropic-provisioned account or service account.

        - `type: optional "federated_actor"`

          default: federated_actor

        - `provider: Aws or Azure or Gcp or Oidc`

          - `Aws object`

            Asserting party: the AWS account the organization is bound to.

            - `type: optional "aws"`

              default: aws

            - `account_id: string`

            - `signed_principal: string`

              The AWS-signed ARN of the IAM principal that requested the token.

          - `Azure object`

            Asserting party: the Azure subscription the organization is bound to.

            - `type: optional "azure"`

              default: azure

            - `subscription_id: string`

          - `Gcp object`

            Asserting party: the GCP project the organization is bound to.

            - `type: optional "gcp"`

              default: gcp

            - `project_number: string`

          - `Oidc object`

            Asserting party: a customer-registered OIDC federation issuer.

            - `type: optional "oidc"`

              default: oidc

            - `issuer: optional string or null`

              The federation issuer's URL. Null when the presented credential failed verification.

        - `ip_address: optional string or null`

        - `subject: optional string or null`

          The provider's verified identifier for the caller; its form depends on the provider.

        - `user_agent: optional string or null`

      - `AttestedDeviceActor object`

        An attested mobile device authenticated via Apple App Attest.

        - `type: optional "attested_device_actor"`

          default: attested_device_actor

        - `external_client_id: string`

        - `kid_hash: string`

        - `ip_address: optional string or null`

        - `user_agent: optional string or null`

    - `resync_uuid: string`

      UUID identifying the directory resync run that completed.

    - `id: optional string`

      Unique identifier for the activity e.g. 'activity_abcd1234'

    - `created_at: optional string`

      When this activity occurred.

      format: date-time

    - `organization_id: optional string or null`

      Organization ID this activity is associated with

    - `organization_uuid: optional string or null`

      Organization UUID where the activity occurred. Null when the activity is not tied to an organization (for example, login and logout events or calls to the Compliance API).

  - `OrgDirectoryResyncFailed object`

    Organization directory resync failed.

    - `type: optional "org_directory_resync_failed"`

      default: org_directory_resync_failed

    - `actor: APIActor or UserActor or UnauthenticatedUserActor or 9 more`

      - `APIActor object`

        - `type: optional "api_actor"`

          default: api_actor

        - `api_key_id: string`

        - `ip_address: string`

        - `user_agent: string`

      - `UserActor object`

        - `type: optional "user_actor"`

          default: user_actor

        - `email_address: string`

          format: email

        - `ip_address: string`

        - `user_agent: string`

        - `user_id: string`

      - `UnauthenticatedUserActor object`

        - `type: optional "unauthenticated_user_actor"`

          default: unauthenticated_user_actor

        - `ip_address: string`

        - `user_agent: string`

        - `unauthenticated_email_address: optional string or null`

          format: email

      - `AnthropicActor object`

        - `type: optional "anthropic_actor"`

          default: anthropic_actor

        - `email_address: optional string or null`

          format: email

      - `SystemActor object`

        Automated background processing performed by Anthropic systems, acting
        without a user or customer credential.

        - `type: optional "system_actor"`

          default: system_actor

        - `service: optional string or null`

          Name of the automated process that performed the action, when known.

      - `AgentActor object`

        An agent acting under its own identity rather than a user's.

        - `type: optional "agent_actor"`

          default: agent_actor

        - `agent_id: string`

          The agent's ID, such as "cagt_01HX...".

      - `AdminAPIKeyActor object`

        - `type: optional "admin_api_key_actor"`

          default: admin_api_key_actor

        - `admin_api_key_id: string`

        - `ip_address: string`

        - `user_agent: string`

      - `ServiceAccountActor object`

        - `type: optional "service_account_actor"`

          default: service_account_actor

        - `ip_address: string`

        - `service_account_id: string`

        - `user_agent: string`

      - `ScimDirectorySyncActor object`

        - `type: optional "scim_directory_sync_actor"`

          default: scim_directory_sync_actor

        - `directory_id: string`

        - `workos_event_id: string`

        - `idp_connection_type: optional string or null`

      - `FederatedIdentityActor object`

        A federated external workload authenticated via a verified OIDC token.

        Carries the verified issuer, subject, and audience claims from the
        presented JWT.

        - `type: optional "federated_identity_actor"`

          default: federated_identity_actor

        - `issuer: string`

        - `subject: string`

        - `audience: optional array of string`

        - `ip_address: optional string or null`

        - `user_agent: optional string or null`

      - `FederatedActor object`

        An external identity asserted by a trusted provider — a cloud-provider
        gateway or a customer-registered federation issuer — acting without an
        Anthropic-provisioned account or service account.

        - `type: optional "federated_actor"`

          default: federated_actor

        - `provider: Aws or Azure or Gcp or Oidc`

          - `Aws object`

            Asserting party: the AWS account the organization is bound to.

            - `type: optional "aws"`

              default: aws

            - `account_id: string`

            - `signed_principal: string`

              The AWS-signed ARN of the IAM principal that requested the token.

          - `Azure object`

            Asserting party: the Azure subscription the organization is bound to.

            - `type: optional "azure"`

              default: azure

            - `subscription_id: string`

          - `Gcp object`

            Asserting party: the GCP project the organization is bound to.

            - `type: optional "gcp"`

              default: gcp

            - `project_number: string`

          - `Oidc object`

            Asserting party: a customer-registered OIDC federation issuer.

            - `type: optional "oidc"`

              default: oidc

            - `issuer: optional string or null`

              The federation issuer's URL. Null when the presented credential failed verification.

        - `ip_address: optional string or null`

        - `subject: optional string or null`

          The provider's verified identifier for the caller; its form depends on the provider.

        - `user_agent: optional string or null`

      - `AttestedDeviceActor object`

        An attested mobile device authenticated via Apple App Attest.

        - `type: optional "attested_device_actor"`

          default: attested_device_actor

        - `external_client_id: string`

        - `kid_hash: string`

        - `ip_address: optional string or null`

        - `user_agent: optional string or null`

    - `resync_uuid: string`

      UUID identifying the directory resync run that failed.

    - `id: optional string`

      Unique identifier for the activity e.g. 'activity_abcd1234'

    - `created_at: optional string`

      When this activity occurred.

      format: date-time

    - `organization_id: optional string or null`

      Organization ID this activity is associated with

    - `organization_uuid: optional string or null`

      Organization UUID where the activity occurred. Null when the activity is not tied to an organization (for example, login and logout events or calls to the Compliance API).

  - `OrgDirectoryResyncStarted object`

    Organization directory resync was started asynchronously.

    - `type: optional "org_directory_resync_started"`

      default: org_directory_resync_started

    - `actor: APIActor or UserActor or UnauthenticatedUserActor or 9 more`

      - `APIActor object`

        - `type: optional "api_actor"`

          default: api_actor

        - `api_key_id: string`

        - `ip_address: string`

        - `user_agent: string`

      - `UserActor object`

        - `type: optional "user_actor"`

          default: user_actor

        - `email_address: string`

          format: email

        - `ip_address: string`

        - `user_agent: string`

        - `user_id: string`

      - `UnauthenticatedUserActor object`

        - `type: optional "unauthenticated_user_actor"`

          default: unauthenticated_user_actor

        - `ip_address: string`

        - `user_agent: string`

        - `unauthenticated_email_address: optional string or null`

          format: email

      - `AnthropicActor object`

        - `type: optional "anthropic_actor"`

          default: anthropic_actor

        - `email_address: optional string or null`

          format: email

      - `SystemActor object`

        Automated background processing performed by Anthropic systems, acting
        without a user or customer credential.

        - `type: optional "system_actor"`

          default: system_actor

        - `service: optional string or null`

          Name of the automated process that performed the action, when known.

      - `AgentActor object`

        An agent acting under its own identity rather than a user's.

        - `type: optional "agent_actor"`

          default: agent_actor

        - `agent_id: string`

          The agent's ID, such as "cagt_01HX...".

      - `AdminAPIKeyActor object`

        - `type: optional "admin_api_key_actor"`

          default: admin_api_key_actor

        - `admin_api_key_id: string`

        - `ip_address: string`

        - `user_agent: string`

      - `ServiceAccountActor object`

        - `type: optional "service_account_actor"`

          default: service_account_actor

        - `ip_address: string`

        - `service_account_id: string`

        - `user_agent: string`

      - `ScimDirectorySyncActor object`

        - `type: optional "scim_directory_sync_actor"`

          default: scim_directory_sync_actor

        - `directory_id: string`

        - `workos_event_id: string`

        - `idp_connection_type: optional string or null`

      - `FederatedIdentityActor object`

        A federated external workload authenticated via a verified OIDC token.

        Carries the verified issuer, subject, and audience claims from the
        presented JWT.

        - `type: optional "federated_identity_actor"`

          default: federated_identity_actor

        - `issuer: string`

        - `subject: string`

        - `audience: optional array of string`

        - `ip_address: optional string or null`

        - `user_agent: optional string or null`

      - `FederatedActor object`

        An external identity asserted by a trusted provider — a cloud-provider
        gateway or a customer-registered federation issuer — acting without an
        Anthropic-provisioned account or service account.

        - `type: optional "federated_actor"`

          default: federated_actor

        - `provider: Aws or Azure or Gcp or Oidc`

          - `Aws object`

            Asserting party: the AWS account the organization is bound to.

            - `type: optional "aws"`

              default: aws

            - `account_id: string`

            - `signed_principal: string`

              The AWS-signed ARN of the IAM principal that requested the token.

          - `Azure object`

            Asserting party: the Azure subscription the organization is bound to.

            - `type: optional "azure"`

              default: azure

            - `subscription_id: string`

          - `Gcp object`

            Asserting party: the GCP project the organization is bound to.

            - `type: optional "gcp"`

              default: gcp

            - `project_number: string`

          - `Oidc object`

            Asserting party: a customer-registered OIDC federation issuer.

            - `type: optional "oidc"`

              default: oidc

            - `issuer: optional string or null`

              The federation issuer's URL. Null when the presented credential failed verification.

        - `ip_address: optional string or null`

        - `subject: optional string or null`

          The provider's verified identifier for the caller; its form depends on the provider.

        - `user_agent: optional string or null`

      - `AttestedDeviceActor object`

        An attested mobile device authenticated via Apple App Attest.

        - `type: optional "attested_device_actor"`

          default: attested_device_actor

        - `external_client_id: string`

        - `kid_hash: string`

        - `ip_address: optional string or null`

        - `user_agent: optional string or null`

    - `resync_uuid: string`

      UUID identifying this directory resync run

    - `id: optional string`

      Unique identifier for the activity e.g. 'activity_abcd1234'

    - `created_at: optional string`

      When this activity occurred.

      format: date-time

    - `organization_id: optional string or null`

      Organization ID this activity is associated with

    - `organization_uuid: optional string or null`

      Organization UUID where the activity occurred. Null when the activity is not tied to an organization (for example, login and logout events or calls to the Compliance API).

    - `sync_destinations: optional array of string`

      Sync destinations the resync targets (for example, accounts and rbac)

  - `OrgDirectorySyncActivated object`

    Organization directory sync was activated.

    - `type: optional "org_directory_sync_activated"`

      default: org_directory_sync_activated

    - `actor: APIActor or UserActor or UnauthenticatedUserActor or 9 more`

      - `APIActor object`

        - `type: optional "api_actor"`

          default: api_actor

        - `api_key_id: string`

        - `ip_address: string`

        - `user_agent: string`

      - `UserActor object`

        - `type: optional "user_actor"`

          default: user_actor

        - `email_address: string`

          format: email

        - `ip_address: string`

        - `user_agent: string`

        - `user_id: string`

      - `UnauthenticatedUserActor object`

        - `type: optional "unauthenticated_user_actor"`

          default: unauthenticated_user_actor

        - `ip_address: string`

        - `user_agent: string`

        - `unauthenticated_email_address: optional string or null`

          format: email

      - `AnthropicActor object`

        - `type: optional "anthropic_actor"`

          default: anthropic_actor

        - `email_address: optional string or null`

          format: email

      - `SystemActor object`

        Automated background processing performed by Anthropic systems, acting
        without a user or customer credential.

        - `type: optional "system_actor"`

          default: system_actor

        - `service: optional string or null`

          Name of the automated process that performed the action, when known.

      - `AgentActor object`

        An agent acting under its own identity rather than a user's.

        - `type: optional "agent_actor"`

          default: agent_actor

        - `agent_id: string`

          The agent's ID, such as "cagt_01HX...".

      - `AdminAPIKeyActor object`

        - `type: optional "admin_api_key_actor"`

          default: admin_api_key_actor

        - `admin_api_key_id: string`

        - `ip_address: string`

        - `user_agent: string`

      - `ServiceAccountActor object`

        - `type: optional "service_account_actor"`

          default: service_account_actor

        - `ip_address: string`

        - `service_account_id: string`

        - `user_agent: string`

      - `ScimDirectorySyncActor object`

        - `type: optional "scim_directory_sync_actor"`

          default: scim_directory_sync_actor

        - `directory_id: string`

        - `workos_event_id: string`

        - `idp_connection_type: optional string or null`

      - `FederatedIdentityActor object`

        A federated external workload authenticated via a verified OIDC token.

        Carries the verified issuer, subject, and audience claims from the
        presented JWT.

        - `type: optional "federated_identity_actor"`

          default: federated_identity_actor

        - `issuer: string`

        - `subject: string`

        - `audience: optional array of string`

        - `ip_address: optional string or null`

        - `user_agent: optional string or null`

      - `FederatedActor object`

        An external identity asserted by a trusted provider — a cloud-provider
        gateway or a customer-registered federation issuer — acting without an
        Anthropic-provisioned account or service account.

        - `type: optional "federated_actor"`

          default: federated_actor

        - `provider: Aws or Azure or Gcp or Oidc`

          - `Aws object`

            Asserting party: the AWS account the organization is bound to.

            - `type: optional "aws"`

              default: aws

            - `account_id: string`

            - `signed_principal: string`

              The AWS-signed ARN of the IAM principal that requested the token.

          - `Azure object`

            Asserting party: the Azure subscription the organization is bound to.

            - `type: optional "azure"`

              default: azure

            - `subscription_id: string`

          - `Gcp object`

            Asserting party: the GCP project the organization is bound to.

            - `type: optional "gcp"`

              default: gcp

            - `project_number: string`

          - `Oidc object`

            Asserting party: a customer-registered OIDC federation issuer.

            - `type: optional "oidc"`

              default: oidc

            - `issuer: optional string or null`

              The federation issuer's URL. Null when the presented credential failed verification.

        - `ip_address: optional string or null`

        - `subject: optional string or null`

          The provider's verified identifier for the caller; its form depends on the provider.

        - `user_agent: optional string or null`

      - `AttestedDeviceActor object`

        An attested mobile device authenticated via Apple App Attest.

        - `type: optional "attested_device_actor"`

          default: attested_device_actor

        - `external_client_id: string`

        - `kid_hash: string`

        - `ip_address: optional string or null`

        - `user_agent: optional string or null`

    - `id: optional string`

      Unique identifier for the activity e.g. 'activity_abcd1234'

    - `created_at: optional string`

      When this activity occurred.

      format: date-time

    - `organization_id: optional string or null`

      Organization ID this activity is associated with

    - `organization_uuid: optional string or null`

      Organization UUID where the activity occurred. Null when the activity is not tied to an organization (for example, login and logout events or calls to the Compliance API).

  - `OrgDirectorySyncAddInitiated object`

    Organization directory sync setup was initiated.

    - `type: optional "org_directory_sync_add_initiated"`

      default: org_directory_sync_add_initiated

    - `actor: APIActor or UserActor or UnauthenticatedUserActor or 9 more`

      - `APIActor object`

        - `type: optional "api_actor"`

          default: api_actor

        - `api_key_id: string`

        - `ip_address: string`

        - `user_agent: string`

      - `UserActor object`

        - `type: optional "user_actor"`

          default: user_actor

        - `email_address: string`

          format: email

        - `ip_address: string`

        - `user_agent: string`

        - `user_id: string`

      - `UnauthenticatedUserActor object`

        - `type: optional "unauthenticated_user_actor"`

          default: unauthenticated_user_actor

        - `ip_address: string`

        - `user_agent: string`

        - `unauthenticated_email_address: optional string or null`

          format: email

      - `AnthropicActor object`

        - `type: optional "anthropic_actor"`

          default: anthropic_actor

        - `email_address: optional string or null`

          format: email

      - `SystemActor object`

        Automated background processing performed by Anthropic systems, acting
        without a user or customer credential.

        - `type: optional "system_actor"`

          default: system_actor

        - `service: optional string or null`

          Name of the automated process that performed the action, when known.

      - `AgentActor object`

        An agent acting under its own identity rather than a user's.

        - `type: optional "agent_actor"`

          default: agent_actor

        - `agent_id: string`

          The agent's ID, such as "cagt_01HX...".

      - `AdminAPIKeyActor object`

        - `type: optional "admin_api_key_actor"`

          default: admin_api_key_actor

        - `admin_api_key_id: string`

        - `ip_address: string`

        - `user_agent: string`

      - `ServiceAccountActor object`

        - `type: optional "service_account_actor"`

          default: service_account_actor

        - `ip_address: string`

        - `service_account_id: string`

        - `user_agent: string`

      - `ScimDirectorySyncActor object`

        - `type: optional "scim_directory_sync_actor"`

          default: scim_directory_sync_actor

        - `directory_id: string`

        - `workos_event_id: string`

        - `idp_connection_type: optional string or null`

      - `FederatedIdentityActor object`

        A federated external workload authenticated via a verified OIDC token.

        Carries the verified issuer, subject, and audience claims from the
        presented JWT.

        - `type: optional "federated_identity_actor"`

          default: federated_identity_actor

        - `issuer: string`

        - `subject: string`

        - `audience: optional array of string`

        - `ip_address: optional string or null`

        - `user_agent: optional string or null`

      - `FederatedActor object`

        An external identity asserted by a trusted provider — a cloud-provider
        gateway or a customer-registered federation issuer — acting without an
        Anthropic-provisioned account or service account.

        - `type: optional "federated_actor"`

          default: federated_actor

        - `provider: Aws or Azure or Gcp or Oidc`

          - `Aws object`

            Asserting party: the AWS account the organization is bound to.

            - `type: optional "aws"`

              default: aws

            - `account_id: string`

            - `signed_principal: string`

              The AWS-signed ARN of the IAM principal that requested the token.

          - `Azure object`

            Asserting party: the Azure subscription the organization is bound to.

            - `type: optional "azure"`

              default: azure

            - `subscription_id: string`

          - `Gcp object`

            Asserting party: the GCP project the organization is bound to.

            - `type: optional "gcp"`

              default: gcp

            - `project_number: string`

          - `Oidc object`

            Asserting party: a customer-registered OIDC federation issuer.

            - `type: optional "oidc"`

              default: oidc

            - `issuer: optional string or null`

              The federation issuer's URL. Null when the presented credential failed verification.

        - `ip_address: optional string or null`

        - `subject: optional string or null`

          The provider's verified identifier for the caller; its form depends on the provider.

        - `user_agent: optional string or null`

      - `AttestedDeviceActor object`

        An attested mobile device authenticated via Apple App Attest.

        - `type: optional "attested_device_actor"`

          default: attested_device_actor

        - `external_client_id: string`

        - `kid_hash: string`

        - `ip_address: optional string or null`

        - `user_agent: optional string or null`

    - `id: optional string`

      Unique identifier for the activity e.g. 'activity_abcd1234'

    - `created_at: optional string`

      When this activity occurred.

      format: date-time

    - `organization_id: optional string or null`

      Organization ID this activity is associated with

    - `organization_uuid: optional string or null`

      Organization UUID where the activity occurred. Null when the activity is not tied to an organization (for example, login and logout events or calls to the Compliance API).

  - `OrgDirectorySyncDeleted object`

    Organization directory sync was deleted.

    - `type: optional "org_directory_sync_deleted"`

      default: org_directory_sync_deleted

    - `actor: APIActor or UserActor or UnauthenticatedUserActor or 9 more`

      - `APIActor object`

        - `type: optional "api_actor"`

          default: api_actor

        - `api_key_id: string`

        - `ip_address: string`

        - `user_agent: string`

      - `UserActor object`

        - `type: optional "user_actor"`

          default: user_actor

        - `email_address: string`

          format: email

        - `ip_address: string`

        - `user_agent: string`

        - `user_id: string`

      - `UnauthenticatedUserActor object`

        - `type: optional "unauthenticated_user_actor"`

          default: unauthenticated_user_actor

        - `ip_address: string`

        - `user_agent: string`

        - `unauthenticated_email_address: optional string or null`

          format: email

      - `AnthropicActor object`

        - `type: optional "anthropic_actor"`

          default: anthropic_actor

        - `email_address: optional string or null`

          format: email

      - `SystemActor object`

        Automated background processing performed by Anthropic systems, acting
        without a user or customer credential.

        - `type: optional "system_actor"`

          default: system_actor

        - `service: optional string or null`

          Name of the automated process that performed the action, when known.

      - `AgentActor object`

        An agent acting under its own identity rather than a user's.

        - `type: optional "agent_actor"`

          default: agent_actor

        - `agent_id: string`

          The agent's ID, such as "cagt_01HX...".

      - `AdminAPIKeyActor object`

        - `type: optional "admin_api_key_actor"`

          default: admin_api_key_actor

        - `admin_api_key_id: string`

        - `ip_address: string`

        - `user_agent: string`

      - `ServiceAccountActor object`

        - `type: optional "service_account_actor"`

          default: service_account_actor

        - `ip_address: string`

        - `service_account_id: string`

        - `user_agent: string`

      - `ScimDirectorySyncActor object`

        - `type: optional "scim_directory_sync_actor"`

          default: scim_directory_sync_actor

        - `directory_id: string`

        - `workos_event_id: string`

        - `idp_connection_type: optional string or null`

      - `FederatedIdentityActor object`

        A federated external workload authenticated via a verified OIDC token.

        Carries the verified issuer, subject, and audience claims from the
        presented JWT.

        - `type: optional "federated_identity_actor"`

          default: federated_identity_actor

        - `issuer: string`

        - `subject: string`

        - `audience: optional array of string`

        - `ip_address: optional string or null`

        - `user_agent: optional string or null`

      - `FederatedActor object`

        An external identity asserted by a trusted provider — a cloud-provider
        gateway or a customer-registered federation issuer — acting without an
        Anthropic-provisioned account or service account.

        - `type: optional "federated_actor"`

          default: federated_actor

        - `provider: Aws or Azure or Gcp or Oidc`

          - `Aws object`

            Asserting party: the AWS account the organization is bound to.

            - `type: optional "aws"`

              default: aws

            - `account_id: string`

            - `signed_principal: string`

              The AWS-signed ARN of the IAM principal that requested the token.

          - `Azure object`

            Asserting party: the Azure subscription the organization is bound to.

            - `type: optional "azure"`

              default: azure

            - `subscription_id: string`

          - `Gcp object`

            Asserting party: the GCP project the organization is bound to.

            - `type: optional "gcp"`

              default: gcp

            - `project_number: string`

          - `Oidc object`

            Asserting party: a customer-registered OIDC federation issuer.

            - `type: optional "oidc"`

              default: oidc

            - `issuer: optional string or null`

              The federation issuer's URL. Null when the presented credential failed verification.

        - `ip_address: optional string or null`

        - `subject: optional string or null`

          The provider's verified identifier for the caller; its form depends on the provider.

        - `user_agent: optional string or null`

      - `AttestedDeviceActor object`

        An attested mobile device authenticated via Apple App Attest.

        - `type: optional "attested_device_actor"`

          default: attested_device_actor

        - `external_client_id: string`

        - `kid_hash: string`

        - `ip_address: optional string or null`

        - `user_agent: optional string or null`

    - `id: optional string`

      Unique identifier for the activity e.g. 'activity_abcd1234'

    - `created_at: optional string`

      When this activity occurred.

      format: date-time

    - `organization_id: optional string or null`

      Organization ID this activity is associated with

    - `organization_uuid: optional string or null`

      Organization UUID where the activity occurred. Null when the activity is not tied to an organization (for example, login and logout events or calls to the Compliance API).

  - `OrgDiscoverabilityDisabled object`

    Admin disabled organization discoverability.

    - `type: optional "org_discoverability_disabled"`

      default: org_discoverability_disabled

    - `actor: APIActor or UserActor or UnauthenticatedUserActor or 9 more`

      - `APIActor object`

        - `type: optional "api_actor"`

          default: api_actor

        - `api_key_id: string`

        - `ip_address: string`

        - `user_agent: string`

      - `UserActor object`

        - `type: optional "user_actor"`

          default: user_actor

        - `email_address: string`

          format: email

        - `ip_address: string`

        - `user_agent: string`

        - `user_id: string`

      - `UnauthenticatedUserActor object`

        - `type: optional "unauthenticated_user_actor"`

          default: unauthenticated_user_actor

        - `ip_address: string`

        - `user_agent: string`

        - `unauthenticated_email_address: optional string or null`

          format: email

      - `AnthropicActor object`

        - `type: optional "anthropic_actor"`

          default: anthropic_actor

        - `email_address: optional string or null`

          format: email

      - `SystemActor object`

        Automated background processing performed by Anthropic systems, acting
        without a user or customer credential.

        - `type: optional "system_actor"`

          default: system_actor

        - `service: optional string or null`

          Name of the automated process that performed the action, when known.

      - `AgentActor object`

        An agent acting under its own identity rather than a user's.

        - `type: optional "agent_actor"`

          default: agent_actor

        - `agent_id: string`

          The agent's ID, such as "cagt_01HX...".

      - `AdminAPIKeyActor object`

        - `type: optional "admin_api_key_actor"`

          default: admin_api_key_actor

        - `admin_api_key_id: string`

        - `ip_address: string`

        - `user_agent: string`

      - `ServiceAccountActor object`

        - `type: optional "service_account_actor"`

          default: service_account_actor

        - `ip_address: string`

        - `service_account_id: string`

        - `user_agent: string`

      - `ScimDirectorySyncActor object`

        - `type: optional "scim_directory_sync_actor"`

          default: scim_directory_sync_actor

        - `directory_id: string`

        - `workos_event_id: string`

        - `idp_connection_type: optional string or null`

      - `FederatedIdentityActor object`

        A federated external workload authenticated via a verified OIDC token.

        Carries the verified issuer, subject, and audience claims from the
        presented JWT.

        - `type: optional "federated_identity_actor"`

          default: federated_identity_actor

        - `issuer: string`

        - `subject: string`

        - `audience: optional array of string`

        - `ip_address: optional string or null`

        - `user_agent: optional string or null`

      - `FederatedActor object`

        An external identity asserted by a trusted provider — a cloud-provider
        gateway or a customer-registered federation issuer — acting without an
        Anthropic-provisioned account or service account.

        - `type: optional "federated_actor"`

          default: federated_actor

        - `provider: Aws or Azure or Gcp or Oidc`

          - `Aws object`

            Asserting party: the AWS account the organization is bound to.

            - `type: optional "aws"`

              default: aws

            - `account_id: string`

            - `signed_principal: string`

              The AWS-signed ARN of the IAM principal that requested the token.

          - `Azure object`

            Asserting party: the Azure subscription the organization is bound to.

            - `type: optional "azure"`

              default: azure

            - `subscription_id: string`

          - `Gcp object`

            Asserting party: the GCP project the organization is bound to.

            - `type: optional "gcp"`

              default: gcp

            - `project_number: string`

          - `Oidc object`

            Asserting party: a customer-registered OIDC federation issuer.

            - `type: optional "oidc"`

              default: oidc

            - `issuer: optional string or null`

              The federation issuer's URL. Null when the presented credential failed verification.

        - `ip_address: optional string or null`

        - `subject: optional string or null`

          The provider's verified identifier for the caller; its form depends on the provider.

        - `user_agent: optional string or null`

      - `AttestedDeviceActor object`

        An attested mobile device authenticated via Apple App Attest.

        - `type: optional "attested_device_actor"`

          default: attested_device_actor

        - `external_client_id: string`

        - `kid_hash: string`

        - `ip_address: optional string or null`

        - `user_agent: optional string or null`

    - `id: optional string`

      Unique identifier for the activity e.g. 'activity_abcd1234'

    - `created_at: optional string`

      When this activity occurred.

      format: date-time

    - `organization_id: optional string or null`

      Organization ID this activity is associated with

    - `organization_uuid: optional string or null`

      Organization UUID where the activity occurred. Null when the activity is not tied to an organization (for example, login and logout events or calls to the Compliance API).

  - `OrgDiscoverabilityEnabled object`

    Admin enabled organization discoverability.

    - `type: optional "org_discoverability_enabled"`

      default: org_discoverability_enabled

    - `actor: APIActor or UserActor or UnauthenticatedUserActor or 9 more`

      - `APIActor object`

        - `type: optional "api_actor"`

          default: api_actor

        - `api_key_id: string`

        - `ip_address: string`

        - `user_agent: string`

      - `UserActor object`

        - `type: optional "user_actor"`

          default: user_actor

        - `email_address: string`

          format: email

        - `ip_address: string`

        - `user_agent: string`

        - `user_id: string`

      - `UnauthenticatedUserActor object`

        - `type: optional "unauthenticated_user_actor"`

          default: unauthenticated_user_actor

        - `ip_address: string`

        - `user_agent: string`

        - `unauthenticated_email_address: optional string or null`

          format: email

      - `AnthropicActor object`

        - `type: optional "anthropic_actor"`

          default: anthropic_actor

        - `email_address: optional string or null`

          format: email

      - `SystemActor object`

        Automated background processing performed by Anthropic systems, acting
        without a user or customer credential.

        - `type: optional "system_actor"`

          default: system_actor

        - `service: optional string or null`

          Name of the automated process that performed the action, when known.

      - `AgentActor object`

        An agent acting under its own identity rather than a user's.

        - `type: optional "agent_actor"`

          default: agent_actor

        - `agent_id: string`

          The agent's ID, such as "cagt_01HX...".

      - `AdminAPIKeyActor object`

        - `type: optional "admin_api_key_actor"`

          default: admin_api_key_actor

        - `admin_api_key_id: string`

        - `ip_address: string`

        - `user_agent: string`

      - `ServiceAccountActor object`

        - `type: optional "service_account_actor"`

          default: service_account_actor

        - `ip_address: string`

        - `service_account_id: string`

        - `user_agent: string`

      - `ScimDirectorySyncActor object`

        - `type: optional "scim_directory_sync_actor"`

          default: scim_directory_sync_actor

        - `directory_id: string`

        - `workos_event_id: string`

        - `idp_connection_type: optional string or null`

      - `FederatedIdentityActor object`

        A federated external workload authenticated via a verified OIDC token.

        Carries the verified issuer, subject, and audience claims from the
        presented JWT.

        - `type: optional "federated_identity_actor"`

          default: federated_identity_actor

        - `issuer: string`

        - `subject: string`

        - `audience: optional array of string`

        - `ip_address: optional string or null`

        - `user_agent: optional string or null`

      - `FederatedActor object`

        An external identity asserted by a trusted provider — a cloud-provider
        gateway or a customer-registered federation issuer — acting without an
        Anthropic-provisioned account or service account.

        - `type: optional "federated_actor"`

          default: federated_actor

        - `provider: Aws or Azure or Gcp or Oidc`

          - `Aws object`

            Asserting party: the AWS account the organization is bound to.

            - `type: optional "aws"`

              default: aws

            - `account_id: string`

            - `signed_principal: string`

              The AWS-signed ARN of the IAM principal that requested the token.

          - `Azure object`

            Asserting party: the Azure subscription the organization is bound to.

            - `type: optional "azure"`

              default: azure

            - `subscription_id: string`

          - `Gcp object`

            Asserting party: the GCP project the organization is bound to.

            - `type: optional "gcp"`

              default: gcp

            - `project_number: string`

          - `Oidc object`

            Asserting party: a customer-registered OIDC federation issuer.

            - `type: optional "oidc"`

              default: oidc

            - `issuer: optional string or null`

              The federation issuer's URL. Null when the presented credential failed verification.

        - `ip_address: optional string or null`

        - `subject: optional string or null`

          The provider's verified identifier for the caller; its form depends on the provider.

        - `user_agent: optional string or null`

      - `AttestedDeviceActor object`

        An attested mobile device authenticated via Apple App Attest.

        - `type: optional "attested_device_actor"`

          default: attested_device_actor

        - `external_client_id: string`

        - `kid_hash: string`

        - `ip_address: optional string or null`

        - `user_agent: optional string or null`

    - `id: optional string`

      Unique identifier for the activity e.g. 'activity_abcd1234'

    - `created_at: optional string`

      When this activity occurred.

      format: date-time

    - `organization_id: optional string or null`

      Organization ID this activity is associated with

    - `organization_uuid: optional string or null`

      Organization UUID where the activity occurred. Null when the activity is not tied to an organization (for example, login and logout events or calls to the Compliance API).

  - `OrgDiscoverabilitySettingsUpdated object`

    Admin updated organization discoverability settings.

    - `type: optional "org_discoverability_settings_updated"`

      default: org_discoverability_settings_updated

    - `actor: APIActor or UserActor or UnauthenticatedUserActor or 9 more`

      - `APIActor object`

        - `type: optional "api_actor"`

          default: api_actor

        - `api_key_id: string`

        - `ip_address: string`

        - `user_agent: string`

      - `UserActor object`

        - `type: optional "user_actor"`

          default: user_actor

        - `email_address: string`

          format: email

        - `ip_address: string`

        - `user_agent: string`

        - `user_id: string`

      - `UnauthenticatedUserActor object`

        - `type: optional "unauthenticated_user_actor"`

          default: unauthenticated_user_actor

        - `ip_address: string`

        - `user_agent: string`

        - `unauthenticated_email_address: optional string or null`

          format: email

      - `AnthropicActor object`

        - `type: optional "anthropic_actor"`

          default: anthropic_actor

        - `email_address: optional string or null`

          format: email

      - `SystemActor object`

        Automated background processing performed by Anthropic systems, acting
        without a user or customer credential.

        - `type: optional "system_actor"`

          default: system_actor

        - `service: optional string or null`

          Name of the automated process that performed the action, when known.

      - `AgentActor object`

        An agent acting under its own identity rather than a user's.

        - `type: optional "agent_actor"`

          default: agent_actor

        - `agent_id: string`

          The agent's ID, such as "cagt_01HX...".

      - `AdminAPIKeyActor object`

        - `type: optional "admin_api_key_actor"`

          default: admin_api_key_actor

        - `admin_api_key_id: string`

        - `ip_address: string`

        - `user_agent: string`

      - `ServiceAccountActor object`

        - `type: optional "service_account_actor"`

          default: service_account_actor

        - `ip_address: string`

        - `service_account_id: string`

        - `user_agent: string`

      - `ScimDirectorySyncActor object`

        - `type: optional "scim_directory_sync_actor"`

          default: scim_directory_sync_actor

        - `directory_id: string`

        - `workos_event_id: string`

        - `idp_connection_type: optional string or null`

      - `FederatedIdentityActor object`

        A federated external workload authenticated via a verified OIDC token.

        Carries the verified issuer, subject, and audience claims from the
        presented JWT.

        - `type: optional "federated_identity_actor"`

          default: federated_identity_actor

        - `issuer: string`

        - `subject: string`

        - `audience: optional array of string`

        - `ip_address: optional string or null`

        - `user_agent: optional string or null`

      - `FederatedActor object`

        An external identity asserted by a trusted provider — a cloud-provider
        gateway or a customer-registered federation issuer — acting without an
        Anthropic-provisioned account or service account.

        - `type: optional "federated_actor"`

          default: federated_actor

        - `provider: Aws or Azure or Gcp or Oidc`

          - `Aws object`

            Asserting party: the AWS account the organization is bound to.

            - `type: optional "aws"`

              default: aws

            - `account_id: string`

            - `signed_principal: string`

              The AWS-signed ARN of the IAM principal that requested the token.

          - `Azure object`

            Asserting party: the Azure subscription the organization is bound to.

            - `type: optional "azure"`

              default: azure

            - `subscription_id: string`

          - `Gcp object`

            Asserting party: the GCP project the organization is bound to.

            - `type: optional "gcp"`

              default: gcp

            - `project_number: string`

          - `Oidc object`

            Asserting party: a customer-registered OIDC federation issuer.

            - `type: optional "oidc"`

              default: oidc

            - `issuer: optional string or null`

              The federation issuer's URL. Null when the presented credential failed verification.

        - `ip_address: optional string or null`

        - `subject: optional string or null`

          The provider's verified identifier for the caller; its form depends on the provider.

        - `user_agent: optional string or null`

      - `AttestedDeviceActor object`

        An attested mobile device authenticated via Apple App Attest.

        - `type: optional "attested_device_actor"`

          default: attested_device_actor

        - `external_client_id: string`

        - `kid_hash: string`

        - `ip_address: optional string or null`

        - `user_agent: optional string or null`

    - `id: optional string`

      Unique identifier for the activity e.g. 'activity_abcd1234'

    - `created_at: optional string`

      When this activity occurred.

      format: date-time

    - `organization_id: optional string or null`

      Organization ID this activity is associated with

    - `organization_uuid: optional string or null`

      Organization UUID where the activity occurred. Null when the activity is not tied to an organization (for example, login and logout events or calls to the Compliance API).

  - `OrgDomainAddInitiated object`

    Organization domain verification was initiated.

    - `type: optional "org_domain_add_initiated"`

      default: org_domain_add_initiated

    - `actor: APIActor or UserActor or UnauthenticatedUserActor or 9 more`

      - `APIActor object`

        - `type: optional "api_actor"`

          default: api_actor

        - `api_key_id: string`

        - `ip_address: string`

        - `user_agent: string`

      - `UserActor object`

        - `type: optional "user_actor"`

          default: user_actor

        - `email_address: string`

          format: email

        - `ip_address: string`

        - `user_agent: string`

        - `user_id: string`

      - `UnauthenticatedUserActor object`

        - `type: optional "unauthenticated_user_actor"`

          default: unauthenticated_user_actor

        - `ip_address: string`

        - `user_agent: string`

        - `unauthenticated_email_address: optional string or null`

          format: email

      - `AnthropicActor object`

        - `type: optional "anthropic_actor"`

          default: anthropic_actor

        - `email_address: optional string or null`

          format: email

      - `SystemActor object`

        Automated background processing performed by Anthropic systems, acting
        without a user or customer credential.

        - `type: optional "system_actor"`

          default: system_actor

        - `service: optional string or null`

          Name of the automated process that performed the action, when known.

      - `AgentActor object`

        An agent acting under its own identity rather than a user's.

        - `type: optional "agent_actor"`

          default: agent_actor

        - `agent_id: string`

          The agent's ID, such as "cagt_01HX...".

      - `AdminAPIKeyActor object`

        - `type: optional "admin_api_key_actor"`

          default: admin_api_key_actor

        - `admin_api_key_id: string`

        - `ip_address: string`

        - `user_agent: string`

      - `ServiceAccountActor object`

        - `type: optional "service_account_actor"`

          default: service_account_actor

        - `ip_address: string`

        - `service_account_id: string`

        - `user_agent: string`

      - `ScimDirectorySyncActor object`

        - `type: optional "scim_directory_sync_actor"`

          default: scim_directory_sync_actor

        - `directory_id: string`

        - `workos_event_id: string`

        - `idp_connection_type: optional string or null`

      - `FederatedIdentityActor object`

        A federated external workload authenticated via a verified OIDC token.

        Carries the verified issuer, subject, and audience claims from the
        presented JWT.

        - `type: optional "federated_identity_actor"`

          default: federated_identity_actor

        - `issuer: string`

        - `subject: string`

        - `audience: optional array of string`

        - `ip_address: optional string or null`

        - `user_agent: optional string or null`

      - `FederatedActor object`

        An external identity asserted by a trusted provider — a cloud-provider
        gateway or a customer-registered federation issuer — acting without an
        Anthropic-provisioned account or service account.

        - `type: optional "federated_actor"`

          default: federated_actor

        - `provider: Aws or Azure or Gcp or Oidc`

          - `Aws object`

            Asserting party: the AWS account the organization is bound to.

            - `type: optional "aws"`

              default: aws

            - `account_id: string`

            - `signed_principal: string`

              The AWS-signed ARN of the IAM principal that requested the token.

          - `Azure object`

            Asserting party: the Azure subscription the organization is bound to.

            - `type: optional "azure"`

              default: azure

            - `subscription_id: string`

          - `Gcp object`

            Asserting party: the GCP project the organization is bound to.

            - `type: optional "gcp"`

              default: gcp

            - `project_number: string`

          - `Oidc object`

            Asserting party: a customer-registered OIDC federation issuer.

            - `type: optional "oidc"`

              default: oidc

            - `issuer: optional string or null`

              The federation issuer's URL. Null when the presented credential failed verification.

        - `ip_address: optional string or null`

        - `subject: optional string or null`

          The provider's verified identifier for the caller; its form depends on the provider.

        - `user_agent: optional string or null`

      - `AttestedDeviceActor object`

        An attested mobile device authenticated via Apple App Attest.

        - `type: optional "attested_device_actor"`

          default: attested_device_actor

        - `external_client_id: string`

        - `kid_hash: string`

        - `ip_address: optional string or null`

        - `user_agent: optional string or null`

    - `id: optional string`

      Unique identifier for the activity e.g. 'activity_abcd1234'

    - `created_at: optional string`

      When this activity occurred.

      format: date-time

    - `organization_id: optional string or null`

      Organization ID this activity is associated with

    - `organization_uuid: optional string or null`

      Organization UUID where the activity occurred. Null when the activity is not tied to an organization (for example, login and logout events or calls to the Compliance API).

  - `OrgDomainRemoved object`

    Organization domain was removed.

    - `type: optional "org_domain_removed"`

      default: org_domain_removed

    - `actor: APIActor or UserActor or UnauthenticatedUserActor or 9 more`

      - `APIActor object`

        - `type: optional "api_actor"`

          default: api_actor

        - `api_key_id: string`

        - `ip_address: string`

        - `user_agent: string`

      - `UserActor object`

        - `type: optional "user_actor"`

          default: user_actor

        - `email_address: string`

          format: email

        - `ip_address: string`

        - `user_agent: string`

        - `user_id: string`

      - `UnauthenticatedUserActor object`

        - `type: optional "unauthenticated_user_actor"`

          default: unauthenticated_user_actor

        - `ip_address: string`

        - `user_agent: string`

        - `unauthenticated_email_address: optional string or null`

          format: email

      - `AnthropicActor object`

        - `type: optional "anthropic_actor"`

          default: anthropic_actor

        - `email_address: optional string or null`

          format: email

      - `SystemActor object`

        Automated background processing performed by Anthropic systems, acting
        without a user or customer credential.

        - `type: optional "system_actor"`

          default: system_actor

        - `service: optional string or null`

          Name of the automated process that performed the action, when known.

      - `AgentActor object`

        An agent acting under its own identity rather than a user's.

        - `type: optional "agent_actor"`

          default: agent_actor

        - `agent_id: string`

          The agent's ID, such as "cagt_01HX...".

      - `AdminAPIKeyActor object`

        - `type: optional "admin_api_key_actor"`

          default: admin_api_key_actor

        - `admin_api_key_id: string`

        - `ip_address: string`

        - `user_agent: string`

      - `ServiceAccountActor object`

        - `type: optional "service_account_actor"`

          default: service_account_actor

        - `ip_address: string`

        - `service_account_id: string`

        - `user_agent: string`

      - `ScimDirectorySyncActor object`

        - `type: optional "scim_directory_sync_actor"`

          default: scim_directory_sync_actor

        - `directory_id: string`

        - `workos_event_id: string`

        - `idp_connection_type: optional string or null`

      - `FederatedIdentityActor object`

        A federated external workload authenticated via a verified OIDC token.

        Carries the verified issuer, subject, and audience claims from the
        presented JWT.

        - `type: optional "federated_identity_actor"`

          default: federated_identity_actor

        - `issuer: string`

        - `subject: string`

        - `audience: optional array of string`

        - `ip_address: optional string or null`

        - `user_agent: optional string or null`

      - `FederatedActor object`

        An external identity asserted by a trusted provider — a cloud-provider
        gateway or a customer-registered federation issuer — acting without an
        Anthropic-provisioned account or service account.

        - `type: optional "federated_actor"`

          default: federated_actor

        - `provider: Aws or Azure or Gcp or Oidc`

          - `Aws object`

            Asserting party: the AWS account the organization is bound to.

            - `type: optional "aws"`

              default: aws

            - `account_id: string`

            - `signed_principal: string`

              The AWS-signed ARN of the IAM principal that requested the token.

          - `Azure object`

            Asserting party: the Azure subscription the organization is bound to.

            - `type: optional "azure"`

              default: azure

            - `subscription_id: string`

          - `Gcp object`

            Asserting party: the GCP project the organization is bound to.

            - `type: optional "gcp"`

              default: gcp

            - `project_number: string`

          - `Oidc object`

            Asserting party: a customer-registered OIDC federation issuer.

            - `type: optional "oidc"`

              default: oidc

            - `issuer: optional string or null`

              The federation issuer's URL. Null when the presented credential failed verification.

        - `ip_address: optional string or null`

        - `subject: optional string or null`

          The provider's verified identifier for the caller; its form depends on the provider.

        - `user_agent: optional string or null`

      - `AttestedDeviceActor object`

        An attested mobile device authenticated via Apple App Attest.

        - `type: optional "attested_device_actor"`

          default: attested_device_actor

        - `external_client_id: string`

        - `kid_hash: string`

        - `ip_address: optional string or null`

        - `user_agent: optional string or null`

    - `id: optional string`

      Unique identifier for the activity e.g. 'activity_abcd1234'

    - `created_at: optional string`

      When this activity occurred.

      format: date-time

    - `domain: optional string or null`

      The email domain that was removed from the organization, e.g. "example.com".

    - `organization_id: optional string or null`

      Organization ID this activity is associated with

    - `organization_uuid: optional string or null`

      Organization UUID where the activity occurred. Null when the activity is not tied to an organization (for example, login and logout events or calls to the Compliance API).

  - `OrgDomainSSOEnforcementUpdated object`

    A verified domain's single sign-on requirement changed, per surface.

    - `type: optional "org_domain_sso_enforcement_updated"`

      default: org_domain_sso_enforcement_updated

    - `actor: APIActor or UserActor or UnauthenticatedUserActor or 9 more`

      - `APIActor object`

        - `type: optional "api_actor"`

          default: api_actor

        - `api_key_id: string`

        - `ip_address: string`

        - `user_agent: string`

      - `UserActor object`

        - `type: optional "user_actor"`

          default: user_actor

        - `email_address: string`

          format: email

        - `ip_address: string`

        - `user_agent: string`

        - `user_id: string`

      - `UnauthenticatedUserActor object`

        - `type: optional "unauthenticated_user_actor"`

          default: unauthenticated_user_actor

        - `ip_address: string`

        - `user_agent: string`

        - `unauthenticated_email_address: optional string or null`

          format: email

      - `AnthropicActor object`

        - `type: optional "anthropic_actor"`

          default: anthropic_actor

        - `email_address: optional string or null`

          format: email

      - `SystemActor object`

        Automated background processing performed by Anthropic systems, acting
        without a user or customer credential.

        - `type: optional "system_actor"`

          default: system_actor

        - `service: optional string or null`

          Name of the automated process that performed the action, when known.

      - `AgentActor object`

        An agent acting under its own identity rather than a user's.

        - `type: optional "agent_actor"`

          default: agent_actor

        - `agent_id: string`

          The agent's ID, such as "cagt_01HX...".

      - `AdminAPIKeyActor object`

        - `type: optional "admin_api_key_actor"`

          default: admin_api_key_actor

        - `admin_api_key_id: string`

        - `ip_address: string`

        - `user_agent: string`

      - `ServiceAccountActor object`

        - `type: optional "service_account_actor"`

          default: service_account_actor

        - `ip_address: string`

        - `service_account_id: string`

        - `user_agent: string`

      - `ScimDirectorySyncActor object`

        - `type: optional "scim_directory_sync_actor"`

          default: scim_directory_sync_actor

        - `directory_id: string`

        - `workos_event_id: string`

        - `idp_connection_type: optional string or null`

      - `FederatedIdentityActor object`

        A federated external workload authenticated via a verified OIDC token.

        Carries the verified issuer, subject, and audience claims from the
        presented JWT.

        - `type: optional "federated_identity_actor"`

          default: federated_identity_actor

        - `issuer: string`

        - `subject: string`

        - `audience: optional array of string`

        - `ip_address: optional string or null`

        - `user_agent: optional string or null`

      - `FederatedActor object`

        An external identity asserted by a trusted provider — a cloud-provider
        gateway or a customer-registered federation issuer — acting without an
        Anthropic-provisioned account or service account.

        - `type: optional "federated_actor"`

          default: federated_actor

        - `provider: Aws or Azure or Gcp or Oidc`

          - `Aws object`

            Asserting party: the AWS account the organization is bound to.

            - `type: optional "aws"`

              default: aws

            - `account_id: string`

            - `signed_principal: string`

              The AWS-signed ARN of the IAM principal that requested the token.

          - `Azure object`

            Asserting party: the Azure subscription the organization is bound to.

            - `type: optional "azure"`

              default: azure

            - `subscription_id: string`

          - `Gcp object`

            Asserting party: the GCP project the organization is bound to.

            - `type: optional "gcp"`

              default: gcp

            - `project_number: string`

          - `Oidc object`

            Asserting party: a customer-registered OIDC federation issuer.

            - `type: optional "oidc"`

              default: oidc

            - `issuer: optional string or null`

              The federation issuer's URL. Null when the presented credential failed verification.

        - `ip_address: optional string or null`

        - `subject: optional string or null`

          The provider's verified identifier for the caller; its form depends on the provider.

        - `user_agent: optional string or null`

      - `AttestedDeviceActor object`

        An attested mobile device authenticated via Apple App Attest.

        - `type: optional "attested_device_actor"`

          default: attested_device_actor

        - `external_client_id: string`

        - `kid_hash: string`

        - `ip_address: optional string or null`

        - `user_agent: optional string or null`

    - `claudeai_sso_enforced: boolean`

      Whether single sign-on is required on claude.ai after the change.

    - `console_sso_enforced: boolean`

      Whether single sign-on is required on the Console after the change.

    - `domain: string`

      The verified domain whose requirement changed.

    - `previous_claudeai_sso_enforced: boolean`

      Whether single sign-on was required on claude.ai before the change.

    - `previous_console_sso_enforced: boolean`

      Whether single sign-on was required on the Console before the change.

    - `id: optional string`

      Unique identifier for the activity e.g. 'activity_abcd1234'

    - `created_at: optional string`

      When this activity occurred.

      format: date-time

    - `idp_connection_ids: optional array of string`

      The identity provider connections (e.g. "idpc_01Ab...") the domain routes to at the time of the change, in the order they were added to the domain. Empty if it routes to none.

    - `organization_id: optional string or null`

      Organization ID this activity is associated with

    - `organization_uuid: optional string or null`

      Organization UUID where the activity occurred. Null when the activity is not tied to an organization (for example, login and logout events or calls to the Compliance API).

  - `OrgDomainSSORoutingUpdated object`

    A verified domain's single sign-on routing was saved or changed. Lists the identity provider connections the domain's users sign in through before and after; the two lists are the same when a save changed nothing.

    - `type: optional "org_domain_sso_routing_updated"`

      default: org_domain_sso_routing_updated

    - `actor: APIActor or UserActor or UnauthenticatedUserActor or 9 more`

      - `APIActor object`

        - `type: optional "api_actor"`

          default: api_actor

        - `api_key_id: string`

        - `ip_address: string`

        - `user_agent: string`

      - `UserActor object`

        - `type: optional "user_actor"`

          default: user_actor

        - `email_address: string`

          format: email

        - `ip_address: string`

        - `user_agent: string`

        - `user_id: string`

      - `UnauthenticatedUserActor object`

        - `type: optional "unauthenticated_user_actor"`

          default: unauthenticated_user_actor

        - `ip_address: string`

        - `user_agent: string`

        - `unauthenticated_email_address: optional string or null`

          format: email

      - `AnthropicActor object`

        - `type: optional "anthropic_actor"`

          default: anthropic_actor

        - `email_address: optional string or null`

          format: email

      - `SystemActor object`

        Automated background processing performed by Anthropic systems, acting
        without a user or customer credential.

        - `type: optional "system_actor"`

          default: system_actor

        - `service: optional string or null`

          Name of the automated process that performed the action, when known.

      - `AgentActor object`

        An agent acting under its own identity rather than a user's.

        - `type: optional "agent_actor"`

          default: agent_actor

        - `agent_id: string`

          The agent's ID, such as "cagt_01HX...".

      - `AdminAPIKeyActor object`

        - `type: optional "admin_api_key_actor"`

          default: admin_api_key_actor

        - `admin_api_key_id: string`

        - `ip_address: string`

        - `user_agent: string`

      - `ServiceAccountActor object`

        - `type: optional "service_account_actor"`

          default: service_account_actor

        - `ip_address: string`

        - `service_account_id: string`

        - `user_agent: string`

      - `ScimDirectorySyncActor object`

        - `type: optional "scim_directory_sync_actor"`

          default: scim_directory_sync_actor

        - `directory_id: string`

        - `workos_event_id: string`

        - `idp_connection_type: optional string or null`

      - `FederatedIdentityActor object`

        A federated external workload authenticated via a verified OIDC token.

        Carries the verified issuer, subject, and audience claims from the
        presented JWT.

        - `type: optional "federated_identity_actor"`

          default: federated_identity_actor

        - `issuer: string`

        - `subject: string`

        - `audience: optional array of string`

        - `ip_address: optional string or null`

        - `user_agent: optional string or null`

      - `FederatedActor object`

        An external identity asserted by a trusted provider — a cloud-provider
        gateway or a customer-registered federation issuer — acting without an
        Anthropic-provisioned account or service account.

        - `type: optional "federated_actor"`

          default: federated_actor

        - `provider: Aws or Azure or Gcp or Oidc`

          - `Aws object`

            Asserting party: the AWS account the organization is bound to.

            - `type: optional "aws"`

              default: aws

            - `account_id: string`

            - `signed_principal: string`

              The AWS-signed ARN of the IAM principal that requested the token.

          - `Azure object`

            Asserting party: the Azure subscription the organization is bound to.

            - `type: optional "azure"`

              default: azure

            - `subscription_id: string`

          - `Gcp object`

            Asserting party: the GCP project the organization is bound to.

            - `type: optional "gcp"`

              default: gcp

            - `project_number: string`

          - `Oidc object`

            Asserting party: a customer-registered OIDC federation issuer.

            - `type: optional "oidc"`

              default: oidc

            - `issuer: optional string or null`

              The federation issuer's URL. Null when the presented credential failed verification.

        - `ip_address: optional string or null`

        - `subject: optional string or null`

          The provider's verified identifier for the caller; its form depends on the provider.

        - `user_agent: optional string or null`

      - `AttestedDeviceActor object`

        An attested mobile device authenticated via Apple App Attest.

        - `type: optional "attested_device_actor"`

          default: attested_device_actor

        - `external_client_id: string`

        - `kid_hash: string`

        - `ip_address: optional string or null`

        - `user_agent: optional string or null`

    - `domain: string`

      The verified domain whose routing changed.

    - `id: optional string`

      Unique identifier for the activity e.g. 'activity_abcd1234'

    - `created_at: optional string`

      When this activity occurred.

      format: date-time

    - `idp_connection_ids: optional array of string`

      The identity provider connections (e.g. "idpc_01Ab...") the domain routes to after, in the order they were added to the domain. Empty if it routes to none.

    - `organization_id: optional string or null`

      Organization ID this activity is associated with

    - `organization_uuid: optional string or null`

      Organization UUID where the activity occurred. Null when the activity is not tied to an organization (for example, login and logout events or calls to the Compliance API).

    - `previous_idp_connection_ids: optional array of string`

      The identity provider connections (e.g. "idpc_01Ab...") the domain routed to before, in the order they were added to the domain. Empty if it routed to none.

  - `OrgDomainVerified object`

    Organization domain was verified.

    - `type: optional "org_domain_verified"`

      default: org_domain_verified

    - `actor: APIActor or UserActor or UnauthenticatedUserActor or 9 more`

      - `APIActor object`

        - `type: optional "api_actor"`

          default: api_actor

        - `api_key_id: string`

        - `ip_address: string`

        - `user_agent: string`

      - `UserActor object`

        - `type: optional "user_actor"`

          default: user_actor

        - `email_address: string`

          format: email

        - `ip_address: string`

        - `user_agent: string`

        - `user_id: string`

      - `UnauthenticatedUserActor object`

        - `type: optional "unauthenticated_user_actor"`

          default: unauthenticated_user_actor

        - `ip_address: string`

        - `user_agent: string`

        - `unauthenticated_email_address: optional string or null`

          format: email

      - `AnthropicActor object`

        - `type: optional "anthropic_actor"`

          default: anthropic_actor

        - `email_address: optional string or null`

          format: email

      - `SystemActor object`

        Automated background processing performed by Anthropic systems, acting
        without a user or customer credential.

        - `type: optional "system_actor"`

          default: system_actor

        - `service: optional string or null`

          Name of the automated process that performed the action, when known.

      - `AgentActor object`

        An agent acting under its own identity rather than a user's.

        - `type: optional "agent_actor"`

          default: agent_actor

        - `agent_id: string`

          The agent's ID, such as "cagt_01HX...".

      - `AdminAPIKeyActor object`

        - `type: optional "admin_api_key_actor"`

          default: admin_api_key_actor

        - `admin_api_key_id: string`

        - `ip_address: string`

        - `user_agent: string`

      - `ServiceAccountActor object`

        - `type: optional "service_account_actor"`

          default: service_account_actor

        - `ip_address: string`

        - `service_account_id: string`

        - `user_agent: string`

      - `ScimDirectorySyncActor object`

        - `type: optional "scim_directory_sync_actor"`

          default: scim_directory_sync_actor

        - `directory_id: string`

        - `workos_event_id: string`

        - `idp_connection_type: optional string or null`

      - `FederatedIdentityActor object`

        A federated external workload authenticated via a verified OIDC token.

        Carries the verified issuer, subject, and audience claims from the
        presented JWT.

        - `type: optional "federated_identity_actor"`

          default: federated_identity_actor

        - `issuer: string`

        - `subject: string`

        - `audience: optional array of string`

        - `ip_address: optional string or null`

        - `user_agent: optional string or null`

      - `FederatedActor object`

        An external identity asserted by a trusted provider — a cloud-provider
        gateway or a customer-registered federation issuer — acting without an
        Anthropic-provisioned account or service account.

        - `type: optional "federated_actor"`

          default: federated_actor

        - `provider: Aws or Azure or Gcp or Oidc`

          - `Aws object`

            Asserting party: the AWS account the organization is bound to.

            - `type: optional "aws"`

              default: aws

            - `account_id: string`

            - `signed_principal: string`

              The AWS-signed ARN of the IAM principal that requested the token.

          - `Azure object`

            Asserting party: the Azure subscription the organization is bound to.

            - `type: optional "azure"`

              default: azure

            - `subscription_id: string`

          - `Gcp object`

            Asserting party: the GCP project the organization is bound to.

            - `type: optional "gcp"`

              default: gcp

            - `project_number: string`

          - `Oidc object`

            Asserting party: a customer-registered OIDC federation issuer.

            - `type: optional "oidc"`

              default: oidc

            - `issuer: optional string or null`

              The federation issuer's URL. Null when the presented credential failed verification.

        - `ip_address: optional string or null`

        - `subject: optional string or null`

          The provider's verified identifier for the caller; its form depends on the provider.

        - `user_agent: optional string or null`

      - `AttestedDeviceActor object`

        An attested mobile device authenticated via Apple App Attest.

        - `type: optional "attested_device_actor"`

          default: attested_device_actor

        - `external_client_id: string`

        - `kid_hash: string`

        - `ip_address: optional string or null`

        - `user_agent: optional string or null`

    - `id: optional string`

      Unique identifier for the activity e.g. 'activity_abcd1234'

    - `created_at: optional string`

      When this activity occurred.

      format: date-time

    - `domain: optional string or null`

      The email domain that was verified for the organization, e.g. "example.com".

    - `organization_id: optional string or null`

      Organization ID this activity is associated with

    - `organization_uuid: optional string or null`

      Organization UUID where the activity occurred. Null when the activity is not tied to an organization (for example, login and logout events or calls to the Compliance API).

  - `OrgEntraTenantLinked object`

    A Microsoft Entra tenant was linked to the organization.

    - `type: optional "org_entra_tenant_linked"`

      default: org_entra_tenant_linked

    - `actor: APIActor or UserActor or UnauthenticatedUserActor or 9 more`

      - `APIActor object`

        - `type: optional "api_actor"`

          default: api_actor

        - `api_key_id: string`

        - `ip_address: string`

        - `user_agent: string`

      - `UserActor object`

        - `type: optional "user_actor"`

          default: user_actor

        - `email_address: string`

          format: email

        - `ip_address: string`

        - `user_agent: string`

        - `user_id: string`

      - `UnauthenticatedUserActor object`

        - `type: optional "unauthenticated_user_actor"`

          default: unauthenticated_user_actor

        - `ip_address: string`

        - `user_agent: string`

        - `unauthenticated_email_address: optional string or null`

          format: email

      - `AnthropicActor object`

        - `type: optional "anthropic_actor"`

          default: anthropic_actor

        - `email_address: optional string or null`

          format: email

      - `SystemActor object`

        Automated background processing performed by Anthropic systems, acting
        without a user or customer credential.

        - `type: optional "system_actor"`

          default: system_actor

        - `service: optional string or null`

          Name of the automated process that performed the action, when known.

      - `AgentActor object`

        An agent acting under its own identity rather than a user's.

        - `type: optional "agent_actor"`

          default: agent_actor

        - `agent_id: string`

          The agent's ID, such as "cagt_01HX...".

      - `AdminAPIKeyActor object`

        - `type: optional "admin_api_key_actor"`

          default: admin_api_key_actor

        - `admin_api_key_id: string`

        - `ip_address: string`

        - `user_agent: string`

      - `ServiceAccountActor object`

        - `type: optional "service_account_actor"`

          default: service_account_actor

        - `ip_address: string`

        - `service_account_id: string`

        - `user_agent: string`

      - `ScimDirectorySyncActor object`

        - `type: optional "scim_directory_sync_actor"`

          default: scim_directory_sync_actor

        - `directory_id: string`

        - `workos_event_id: string`

        - `idp_connection_type: optional string or null`

      - `FederatedIdentityActor object`

        A federated external workload authenticated via a verified OIDC token.

        Carries the verified issuer, subject, and audience claims from the
        presented JWT.

        - `type: optional "federated_identity_actor"`

          default: federated_identity_actor

        - `issuer: string`

        - `subject: string`

        - `audience: optional array of string`

        - `ip_address: optional string or null`

        - `user_agent: optional string or null`

      - `FederatedActor object`

        An external identity asserted by a trusted provider — a cloud-provider
        gateway or a customer-registered federation issuer — acting without an
        Anthropic-provisioned account or service account.

        - `type: optional "federated_actor"`

          default: federated_actor

        - `provider: Aws or Azure or Gcp or Oidc`

          - `Aws object`

            Asserting party: the AWS account the organization is bound to.

            - `type: optional "aws"`

              default: aws

            - `account_id: string`

            - `signed_principal: string`

              The AWS-signed ARN of the IAM principal that requested the token.

          - `Azure object`

            Asserting party: the Azure subscription the organization is bound to.

            - `type: optional "azure"`

              default: azure

            - `subscription_id: string`

          - `Gcp object`

            Asserting party: the GCP project the organization is bound to.

            - `type: optional "gcp"`

              default: gcp

            - `project_number: string`

          - `Oidc object`

            Asserting party: a customer-registered OIDC federation issuer.

            - `type: optional "oidc"`

              default: oidc

            - `issuer: optional string or null`

              The federation issuer's URL. Null when the presented credential failed verification.

        - `ip_address: optional string or null`

        - `subject: optional string or null`

          The provider's verified identifier for the caller; its form depends on the provider.

        - `user_agent: optional string or null`

      - `AttestedDeviceActor object`

        An attested mobile device authenticated via Apple App Attest.

        - `type: optional "attested_device_actor"`

          default: attested_device_actor

        - `external_client_id: string`

        - `kid_hash: string`

        - `ip_address: optional string or null`

        - `user_agent: optional string or null`

    - `entra_tenant_id: string`

      Directory (tenant) ID of the Microsoft Entra tenant that was linked.

    - `id: optional string`

      Unique identifier for the activity e.g. 'activity_abcd1234'

    - `created_at: optional string`

      When this activity occurred.

      format: date-time

    - `organization_id: optional string or null`

      Organization ID this activity is associated with

    - `organization_uuid: optional string or null`

      Organization UUID where the activity occurred. Null when the activity is not tied to an organization (for example, login and logout events or calls to the Compliance API).

  - `OrgEntraTenantUnlinked object`

    A Microsoft Entra tenant was unlinked from the organization.

    - `type: optional "org_entra_tenant_unlinked"`

      default: org_entra_tenant_unlinked

    - `actor: APIActor or UserActor or UnauthenticatedUserActor or 9 more`

      - `APIActor object`

        - `type: optional "api_actor"`

          default: api_actor

        - `api_key_id: string`

        - `ip_address: string`

        - `user_agent: string`

      - `UserActor object`

        - `type: optional "user_actor"`

          default: user_actor

        - `email_address: string`

          format: email

        - `ip_address: string`

        - `user_agent: string`

        - `user_id: string`

      - `UnauthenticatedUserActor object`

        - `type: optional "unauthenticated_user_actor"`

          default: unauthenticated_user_actor

        - `ip_address: string`

        - `user_agent: string`

        - `unauthenticated_email_address: optional string or null`

          format: email

      - `AnthropicActor object`

        - `type: optional "anthropic_actor"`

          default: anthropic_actor

        - `email_address: optional string or null`

          format: email

      - `SystemActor object`

        Automated background processing performed by Anthropic systems, acting
        without a user or customer credential.

        - `type: optional "system_actor"`

          default: system_actor

        - `service: optional string or null`

          Name of the automated process that performed the action, when known.

      - `AgentActor object`

        An agent acting under its own identity rather than a user's.

        - `type: optional "agent_actor"`

          default: agent_actor

        - `agent_id: string`

          The agent's ID, such as "cagt_01HX...".

      - `AdminAPIKeyActor object`

        - `type: optional "admin_api_key_actor"`

          default: admin_api_key_actor

        - `admin_api_key_id: string`

        - `ip_address: string`

        - `user_agent: string`

      - `ServiceAccountActor object`

        - `type: optional "service_account_actor"`

          default: service_account_actor

        - `ip_address: string`

        - `service_account_id: string`

        - `user_agent: string`

      - `ScimDirectorySyncActor object`

        - `type: optional "scim_directory_sync_actor"`

          default: scim_directory_sync_actor

        - `directory_id: string`

        - `workos_event_id: string`

        - `idp_connection_type: optional string or null`

      - `FederatedIdentityActor object`

        A federated external workload authenticated via a verified OIDC token.

        Carries the verified issuer, subject, and audience claims from the
        presented JWT.

        - `type: optional "federated_identity_actor"`

          default: federated_identity_actor

        - `issuer: string`

        - `subject: string`

        - `audience: optional array of string`

        - `ip_address: optional string or null`

        - `user_agent: optional string or null`

      - `FederatedActor object`

        An external identity asserted by a trusted provider — a cloud-provider
        gateway or a customer-registered federation issuer — acting without an
        Anthropic-provisioned account or service account.

        - `type: optional "federated_actor"`

          default: federated_actor

        - `provider: Aws or Azure or Gcp or Oidc`

          - `Aws object`

            Asserting party: the AWS account the organization is bound to.

            - `type: optional "aws"`

              default: aws

            - `account_id: string`

            - `signed_principal: string`

              The AWS-signed ARN of the IAM principal that requested the token.

          - `Azure object`

            Asserting party: the Azure subscription the organization is bound to.

            - `type: optional "azure"`

              default: azure

            - `subscription_id: string`

          - `Gcp object`

            Asserting party: the GCP project the organization is bound to.

            - `type: optional "gcp"`

              default: gcp

            - `project_number: string`

          - `Oidc object`

            Asserting party: a customer-registered OIDC federation issuer.

            - `type: optional "oidc"`

              default: oidc

            - `issuer: optional string or null`

              The federation issuer's URL. Null when the presented credential failed verification.

        - `ip_address: optional string or null`

        - `subject: optional string or null`

          The provider's verified identifier for the caller; its form depends on the provider.

        - `user_agent: optional string or null`

      - `AttestedDeviceActor object`

        An attested mobile device authenticated via Apple App Attest.

        - `type: optional "attested_device_actor"`

          default: attested_device_actor

        - `external_client_id: string`

        - `kid_hash: string`

        - `ip_address: optional string or null`

        - `user_agent: optional string or null`

    - `entra_tenant_id: string`

      Directory (tenant) ID of the Microsoft Entra tenant that was unlinked.

    - `id: optional string`

      Unique identifier for the activity e.g. 'activity_abcd1234'

    - `created_at: optional string`

      When this activity occurred.

      format: date-time

    - `organization_id: optional string or null`

      Organization ID this activity is associated with

    - `organization_uuid: optional string or null`

      Organization UUID where the activity occurred. Null when the activity is not tied to an organization (for example, login and logout events or calls to the Compliance API).

  - `OrgExternalKeyCreated object`

    A CMEK external key config was created.

    - `type: optional "org_external_key_created"`

      default: org_external_key_created

    - `actor: APIActor or UserActor or UnauthenticatedUserActor or 9 more`

      - `APIActor object`

        - `type: optional "api_actor"`

          default: api_actor

        - `api_key_id: string`

        - `ip_address: string`

        - `user_agent: string`

      - `UserActor object`

        - `type: optional "user_actor"`

          default: user_actor

        - `email_address: string`

          format: email

        - `ip_address: string`

        - `user_agent: string`

        - `user_id: string`

      - `UnauthenticatedUserActor object`

        - `type: optional "unauthenticated_user_actor"`

          default: unauthenticated_user_actor

        - `ip_address: string`

        - `user_agent: string`

        - `unauthenticated_email_address: optional string or null`

          format: email

      - `AnthropicActor object`

        - `type: optional "anthropic_actor"`

          default: anthropic_actor

        - `email_address: optional string or null`

          format: email

      - `SystemActor object`

        Automated background processing performed by Anthropic systems, acting
        without a user or customer credential.

        - `type: optional "system_actor"`

          default: system_actor

        - `service: optional string or null`

          Name of the automated process that performed the action, when known.

      - `AgentActor object`

        An agent acting under its own identity rather than a user's.

        - `type: optional "agent_actor"`

          default: agent_actor

        - `agent_id: string`

          The agent's ID, such as "cagt_01HX...".

      - `AdminAPIKeyActor object`

        - `type: optional "admin_api_key_actor"`

          default: admin_api_key_actor

        - `admin_api_key_id: string`

        - `ip_address: string`

        - `user_agent: string`

      - `ServiceAccountActor object`

        - `type: optional "service_account_actor"`

          default: service_account_actor

        - `ip_address: string`

        - `service_account_id: string`

        - `user_agent: string`

      - `ScimDirectorySyncActor object`

        - `type: optional "scim_directory_sync_actor"`

          default: scim_directory_sync_actor

        - `directory_id: string`

        - `workos_event_id: string`

        - `idp_connection_type: optional string or null`

      - `FederatedIdentityActor object`

        A federated external workload authenticated via a verified OIDC token.

        Carries the verified issuer, subject, and audience claims from the
        presented JWT.

        - `type: optional "federated_identity_actor"`

          default: federated_identity_actor

        - `issuer: string`

        - `subject: string`

        - `audience: optional array of string`

        - `ip_address: optional string or null`

        - `user_agent: optional string or null`

      - `FederatedActor object`

        An external identity asserted by a trusted provider — a cloud-provider
        gateway or a customer-registered federation issuer — acting without an
        Anthropic-provisioned account or service account.

        - `type: optional "federated_actor"`

          default: federated_actor

        - `provider: Aws or Azure or Gcp or Oidc`

          - `Aws object`

            Asserting party: the AWS account the organization is bound to.

            - `type: optional "aws"`

              default: aws

            - `account_id: string`

            - `signed_principal: string`

              The AWS-signed ARN of the IAM principal that requested the token.

          - `Azure object`

            Asserting party: the Azure subscription the organization is bound to.

            - `type: optional "azure"`

              default: azure

            - `subscription_id: string`

          - `Gcp object`

            Asserting party: the GCP project the organization is bound to.

            - `type: optional "gcp"`

              default: gcp

            - `project_number: string`

          - `Oidc object`

            Asserting party: a customer-registered OIDC federation issuer.

            - `type: optional "oidc"`

              default: oidc

            - `issuer: optional string or null`

              The federation issuer's URL. Null when the presented credential failed verification.

        - `ip_address: optional string or null`

        - `subject: optional string or null`

          The provider's verified identifier for the caller; its form depends on the provider.

        - `user_agent: optional string or null`

      - `AttestedDeviceActor object`

        An attested mobile device authenticated via Apple App Attest.

        - `type: optional "attested_device_actor"`

          default: attested_device_actor

        - `external_client_id: string`

        - `kid_hash: string`

        - `ip_address: optional string or null`

        - `user_agent: optional string or null`

    - `external_key_id: string`

      Tagged ID of the created external key config

    - `provider: "aws" or "azure" or "gcp" or "unspecified"`

      KMS provider backing the key

      - `"aws"`

      - `"azure"`

      - `"gcp"`

      - `"unspecified"`

    - `id: optional string`

      Unique identifier for the activity e.g. 'activity_abcd1234'

    - `created_at: optional string`

      When this activity occurred.

      format: date-time

    - `organization_id: optional string or null`

      Organization ID this activity is associated with

    - `organization_uuid: optional string or null`

      Organization UUID where the activity occurred. Null when the activity is not tied to an organization (for example, login and logout events or calls to the Compliance API).

    - `user_profile_id: optional string or null`

      Tagged ID of the user profile the key is bound to; null when it is not bound to one

  - `OrgExternalKeyDeleted object`

    A CMEK external key config was deleted.

    - `type: optional "org_external_key_deleted"`

      default: org_external_key_deleted

    - `actor: APIActor or UserActor or UnauthenticatedUserActor or 9 more`

      - `APIActor object`

        - `type: optional "api_actor"`

          default: api_actor

        - `api_key_id: string`

        - `ip_address: string`

        - `user_agent: string`

      - `UserActor object`

        - `type: optional "user_actor"`

          default: user_actor

        - `email_address: string`

          format: email

        - `ip_address: string`

        - `user_agent: string`

        - `user_id: string`

      - `UnauthenticatedUserActor object`

        - `type: optional "unauthenticated_user_actor"`

          default: unauthenticated_user_actor

        - `ip_address: string`

        - `user_agent: string`

        - `unauthenticated_email_address: optional string or null`

          format: email

      - `AnthropicActor object`

        - `type: optional "anthropic_actor"`

          default: anthropic_actor

        - `email_address: optional string or null`

          format: email

      - `SystemActor object`

        Automated background processing performed by Anthropic systems, acting
        without a user or customer credential.

        - `type: optional "system_actor"`

          default: system_actor

        - `service: optional string or null`

          Name of the automated process that performed the action, when known.

      - `AgentActor object`

        An agent acting under its own identity rather than a user's.

        - `type: optional "agent_actor"`

          default: agent_actor

        - `agent_id: string`

          The agent's ID, such as "cagt_01HX...".

      - `AdminAPIKeyActor object`

        - `type: optional "admin_api_key_actor"`

          default: admin_api_key_actor

        - `admin_api_key_id: string`

        - `ip_address: string`

        - `user_agent: string`

      - `ServiceAccountActor object`

        - `type: optional "service_account_actor"`

          default: service_account_actor

        - `ip_address: string`

        - `service_account_id: string`

        - `user_agent: string`

      - `ScimDirectorySyncActor object`

        - `type: optional "scim_directory_sync_actor"`

          default: scim_directory_sync_actor

        - `directory_id: string`

        - `workos_event_id: string`

        - `idp_connection_type: optional string or null`

      - `FederatedIdentityActor object`

        A federated external workload authenticated via a verified OIDC token.

        Carries the verified issuer, subject, and audience claims from the
        presented JWT.

        - `type: optional "federated_identity_actor"`

          default: federated_identity_actor

        - `issuer: string`

        - `subject: string`

        - `audience: optional array of string`

        - `ip_address: optional string or null`

        - `user_agent: optional string or null`

      - `FederatedActor object`

        An external identity asserted by a trusted provider — a cloud-provider
        gateway or a customer-registered federation issuer — acting without an
        Anthropic-provisioned account or service account.

        - `type: optional "federated_actor"`

          default: federated_actor

        - `provider: Aws or Azure or Gcp or Oidc`

          - `Aws object`

            Asserting party: the AWS account the organization is bound to.

            - `type: optional "aws"`

              default: aws

            - `account_id: string`

            - `signed_principal: string`

              The AWS-signed ARN of the IAM principal that requested the token.

          - `Azure object`

            Asserting party: the Azure subscription the organization is bound to.

            - `type: optional "azure"`

              default: azure

            - `subscription_id: string`

          - `Gcp object`

            Asserting party: the GCP project the organization is bound to.

            - `type: optional "gcp"`

              default: gcp

            - `project_number: string`

          - `Oidc object`

            Asserting party: a customer-registered OIDC federation issuer.

            - `type: optional "oidc"`

              default: oidc

            - `issuer: optional string or null`

              The federation issuer's URL. Null when the presented credential failed verification.

        - `ip_address: optional string or null`

        - `subject: optional string or null`

          The provider's verified identifier for the caller; its form depends on the provider.

        - `user_agent: optional string or null`

      - `AttestedDeviceActor object`

        An attested mobile device authenticated via Apple App Attest.

        - `type: optional "attested_device_actor"`

          default: attested_device_actor

        - `external_client_id: string`

        - `kid_hash: string`

        - `ip_address: optional string or null`

        - `user_agent: optional string or null`

    - `external_key_id: string`

      Tagged ID of the deleted external key config

    - `id: optional string`

      Unique identifier for the activity e.g. 'activity_abcd1234'

    - `created_at: optional string`

      When this activity occurred.

      format: date-time

    - `organization_id: optional string or null`

      Organization ID this activity is associated with

    - `organization_uuid: optional string or null`

      Organization UUID where the activity occurred. Null when the activity is not tied to an organization (for example, login and logout events or calls to the Compliance API).

  - `OrgExternalKeyUpdated object`

    A CMEK external key config was updated.

    - `type: optional "org_external_key_updated"`

      default: org_external_key_updated

    - `actor: APIActor or UserActor or UnauthenticatedUserActor or 9 more`

      - `APIActor object`

        - `type: optional "api_actor"`

          default: api_actor

        - `api_key_id: string`

        - `ip_address: string`

        - `user_agent: string`

      - `UserActor object`

        - `type: optional "user_actor"`

          default: user_actor

        - `email_address: string`

          format: email

        - `ip_address: string`

        - `user_agent: string`

        - `user_id: string`

      - `UnauthenticatedUserActor object`

        - `type: optional "unauthenticated_user_actor"`

          default: unauthenticated_user_actor

        - `ip_address: string`

        - `user_agent: string`

        - `unauthenticated_email_address: optional string or null`

          format: email

      - `AnthropicActor object`

        - `type: optional "anthropic_actor"`

          default: anthropic_actor

        - `email_address: optional string or null`

          format: email

      - `SystemActor object`

        Automated background processing performed by Anthropic systems, acting
        without a user or customer credential.

        - `type: optional "system_actor"`

          default: system_actor

        - `service: optional string or null`

          Name of the automated process that performed the action, when known.

      - `AgentActor object`

        An agent acting under its own identity rather than a user's.

        - `type: optional "agent_actor"`

          default: agent_actor

        - `agent_id: string`

          The agent's ID, such as "cagt_01HX...".

      - `AdminAPIKeyActor object`

        - `type: optional "admin_api_key_actor"`

          default: admin_api_key_actor

        - `admin_api_key_id: string`

        - `ip_address: string`

        - `user_agent: string`

      - `ServiceAccountActor object`

        - `type: optional "service_account_actor"`

          default: service_account_actor

        - `ip_address: string`

        - `service_account_id: string`

        - `user_agent: string`

      - `ScimDirectorySyncActor object`

        - `type: optional "scim_directory_sync_actor"`

          default: scim_directory_sync_actor

        - `directory_id: string`

        - `workos_event_id: string`

        - `idp_connection_type: optional string or null`

      - `FederatedIdentityActor object`

        A federated external workload authenticated via a verified OIDC token.

        Carries the verified issuer, subject, and audience claims from the
        presented JWT.

        - `type: optional "federated_identity_actor"`

          default: federated_identity_actor

        - `issuer: string`

        - `subject: string`

        - `audience: optional array of string`

        - `ip_address: optional string or null`

        - `user_agent: optional string or null`

      - `FederatedActor object`

        An external identity asserted by a trusted provider — a cloud-provider
        gateway or a customer-registered federation issuer — acting without an
        Anthropic-provisioned account or service account.

        - `type: optional "federated_actor"`

          default: federated_actor

        - `provider: Aws or Azure or Gcp or Oidc`

          - `Aws object`

            Asserting party: the AWS account the organization is bound to.

            - `type: optional "aws"`

              default: aws

            - `account_id: string`

            - `signed_principal: string`

              The AWS-signed ARN of the IAM principal that requested the token.

          - `Azure object`

            Asserting party: the Azure subscription the organization is bound to.

            - `type: optional "azure"`

              default: azure

            - `subscription_id: string`

          - `Gcp object`

            Asserting party: the GCP project the organization is bound to.

            - `type: optional "gcp"`

              default: gcp

            - `project_number: string`

          - `Oidc object`

            Asserting party: a customer-registered OIDC federation issuer.

            - `type: optional "oidc"`

              default: oidc

            - `issuer: optional string or null`

              The federation issuer's URL. Null when the presented credential failed verification.

        - `ip_address: optional string or null`

        - `subject: optional string or null`

          The provider's verified identifier for the caller; its form depends on the provider.

        - `user_agent: optional string or null`

      - `AttestedDeviceActor object`

        An attested mobile device authenticated via Apple App Attest.

        - `type: optional "attested_device_actor"`

          default: attested_device_actor

        - `external_client_id: string`

        - `kid_hash: string`

        - `ip_address: optional string or null`

        - `user_agent: optional string or null`

    - `external_key_id: string`

      Tagged ID of the updated external key config

    - `id: optional string`

      Unique identifier for the activity e.g. 'activity_abcd1234'

    - `created_at: optional string`

      When this activity occurred.

      format: date-time

    - `organization_id: optional string or null`

      Organization ID this activity is associated with

    - `organization_uuid: optional string or null`

      Organization UUID where the activity occurred. Null when the activity is not tied to an organization (for example, login and logout events or calls to the Compliance API).

    - `updates: optional array of object`

      The field-level changes applied in this update

      - `type: "display_name" or "geo" or "provider_config" or "unspecified"`

        The external key config field that changed

        - `"display_name"`

        - `"geo"`

        - `"provider_config"`

        - `"unspecified"`

      - `current_value: string`

        Field value immediately after this change

      - `previous_value: string`

        Field value immediately before this change

  - `OrgExternalKeyValidated object`

    A CMEK external key config was validated against the customer's KMS.

    - `type: optional "org_external_key_validated"`

      default: org_external_key_validated

    - `actor: APIActor or UserActor or UnauthenticatedUserActor or 9 more`

      - `APIActor object`

        - `type: optional "api_actor"`

          default: api_actor

        - `api_key_id: string`

        - `ip_address: string`

        - `user_agent: string`

      - `UserActor object`

        - `type: optional "user_actor"`

          default: user_actor

        - `email_address: string`

          format: email

        - `ip_address: string`

        - `user_agent: string`

        - `user_id: string`

      - `UnauthenticatedUserActor object`

        - `type: optional "unauthenticated_user_actor"`

          default: unauthenticated_user_actor

        - `ip_address: string`

        - `user_agent: string`

        - `unauthenticated_email_address: optional string or null`

          format: email

      - `AnthropicActor object`

        - `type: optional "anthropic_actor"`

          default: anthropic_actor

        - `email_address: optional string or null`

          format: email

      - `SystemActor object`

        Automated background processing performed by Anthropic systems, acting
        without a user or customer credential.

        - `type: optional "system_actor"`

          default: system_actor

        - `service: optional string or null`

          Name of the automated process that performed the action, when known.

      - `AgentActor object`

        An agent acting under its own identity rather than a user's.

        - `type: optional "agent_actor"`

          default: agent_actor

        - `agent_id: string`

          The agent's ID, such as "cagt_01HX...".

      - `AdminAPIKeyActor object`

        - `type: optional "admin_api_key_actor"`

          default: admin_api_key_actor

        - `admin_api_key_id: string`

        - `ip_address: string`

        - `user_agent: string`

      - `ServiceAccountActor object`

        - `type: optional "service_account_actor"`

          default: service_account_actor

        - `ip_address: string`

        - `service_account_id: string`

        - `user_agent: string`

      - `ScimDirectorySyncActor object`

        - `type: optional "scim_directory_sync_actor"`

          default: scim_directory_sync_actor

        - `directory_id: string`

        - `workos_event_id: string`

        - `idp_connection_type: optional string or null`

      - `FederatedIdentityActor object`

        A federated external workload authenticated via a verified OIDC token.

        Carries the verified issuer, subject, and audience claims from the
        presented JWT.

        - `type: optional "federated_identity_actor"`

          default: federated_identity_actor

        - `issuer: string`

        - `subject: string`

        - `audience: optional array of string`

        - `ip_address: optional string or null`

        - `user_agent: optional string or null`

      - `FederatedActor object`

        An external identity asserted by a trusted provider — a cloud-provider
        gateway or a customer-registered federation issuer — acting without an
        Anthropic-provisioned account or service account.

        - `type: optional "federated_actor"`

          default: federated_actor

        - `provider: Aws or Azure or Gcp or Oidc`

          - `Aws object`

            Asserting party: the AWS account the organization is bound to.

            - `type: optional "aws"`

              default: aws

            - `account_id: string`

            - `signed_principal: string`

              The AWS-signed ARN of the IAM principal that requested the token.

          - `Azure object`

            Asserting party: the Azure subscription the organization is bound to.

            - `type: optional "azure"`

              default: azure

            - `subscription_id: string`

          - `Gcp object`

            Asserting party: the GCP project the organization is bound to.

            - `type: optional "gcp"`

              default: gcp

            - `project_number: string`

          - `Oidc object`

            Asserting party: a customer-registered OIDC federation issuer.

            - `type: optional "oidc"`

              default: oidc

            - `issuer: optional string or null`

              The federation issuer's URL. Null when the presented credential failed verification.

        - `ip_address: optional string or null`

        - `subject: optional string or null`

          The provider's verified identifier for the caller; its form depends on the provider.

        - `user_agent: optional string or null`

      - `AttestedDeviceActor object`

        An attested mobile device authenticated via Apple App Attest.

        - `type: optional "attested_device_actor"`

          default: attested_device_actor

        - `external_client_id: string`

        - `kid_hash: string`

        - `ip_address: optional string or null`

        - `user_agent: optional string or null`

    - `external_key_id: string`

      Tagged ID of the validated external key config

    - `validation_result: "failure" or "success" or "unspecified"`

      Outcome of the encrypt/decrypt roundtrip

      - `"failure"`

      - `"success"`

      - `"unspecified"`

    - `id: optional string`

      Unique identifier for the activity e.g. 'activity_abcd1234'

    - `created_at: optional string`

      When this activity occurred.

      format: date-time

    - `organization_id: optional string or null`

      Organization ID this activity is associated with

    - `organization_uuid: optional string or null`

      Organization UUID where the activity occurred. Null when the activity is not tied to an organization (for example, login and logout events or calls to the Compliance API).

  - `OrgExternalStorageActivated object`

    An organization activated its External Storage after the storage passed verification.

    - `type: optional "org_external_storage_activated"`

      default: org_external_storage_activated

    - `actor: APIActor or UserActor or UnauthenticatedUserActor or 9 more`

      - `APIActor object`

        - `type: optional "api_actor"`

          default: api_actor

        - `api_key_id: string`

        - `ip_address: string`

        - `user_agent: string`

      - `UserActor object`

        - `type: optional "user_actor"`

          default: user_actor

        - `email_address: string`

          format: email

        - `ip_address: string`

        - `user_agent: string`

        - `user_id: string`

      - `UnauthenticatedUserActor object`

        - `type: optional "unauthenticated_user_actor"`

          default: unauthenticated_user_actor

        - `ip_address: string`

        - `user_agent: string`

        - `unauthenticated_email_address: optional string or null`

          format: email

      - `AnthropicActor object`

        - `type: optional "anthropic_actor"`

          default: anthropic_actor

        - `email_address: optional string or null`

          format: email

      - `SystemActor object`

        Automated background processing performed by Anthropic systems, acting
        without a user or customer credential.

        - `type: optional "system_actor"`

          default: system_actor

        - `service: optional string or null`

          Name of the automated process that performed the action, when known.

      - `AgentActor object`

        An agent acting under its own identity rather than a user's.

        - `type: optional "agent_actor"`

          default: agent_actor

        - `agent_id: string`

          The agent's ID, such as "cagt_01HX...".

      - `AdminAPIKeyActor object`

        - `type: optional "admin_api_key_actor"`

          default: admin_api_key_actor

        - `admin_api_key_id: string`

        - `ip_address: string`

        - `user_agent: string`

      - `ServiceAccountActor object`

        - `type: optional "service_account_actor"`

          default: service_account_actor

        - `ip_address: string`

        - `service_account_id: string`

        - `user_agent: string`

      - `ScimDirectorySyncActor object`

        - `type: optional "scim_directory_sync_actor"`

          default: scim_directory_sync_actor

        - `directory_id: string`

        - `workos_event_id: string`

        - `idp_connection_type: optional string or null`

      - `FederatedIdentityActor object`

        A federated external workload authenticated via a verified OIDC token.

        Carries the verified issuer, subject, and audience claims from the
        presented JWT.

        - `type: optional "federated_identity_actor"`

          default: federated_identity_actor

        - `issuer: string`

        - `subject: string`

        - `audience: optional array of string`

        - `ip_address: optional string or null`

        - `user_agent: optional string or null`

      - `FederatedActor object`

        An external identity asserted by a trusted provider — a cloud-provider
        gateway or a customer-registered federation issuer — acting without an
        Anthropic-provisioned account or service account.

        - `type: optional "federated_actor"`

          default: federated_actor

        - `provider: Aws or Azure or Gcp or Oidc`

          - `Aws object`

            Asserting party: the AWS account the organization is bound to.

            - `type: optional "aws"`

              default: aws

            - `account_id: string`

            - `signed_principal: string`

              The AWS-signed ARN of the IAM principal that requested the token.

          - `Azure object`

            Asserting party: the Azure subscription the organization is bound to.

            - `type: optional "azure"`

              default: azure

            - `subscription_id: string`

          - `Gcp object`

            Asserting party: the GCP project the organization is bound to.

            - `type: optional "gcp"`

              default: gcp

            - `project_number: string`

          - `Oidc object`

            Asserting party: a customer-registered OIDC federation issuer.

            - `type: optional "oidc"`

              default: oidc

            - `issuer: optional string or null`

              The federation issuer's URL. Null when the presented credential failed verification.

        - `ip_address: optional string or null`

        - `subject: optional string or null`

          The provider's verified identifier for the caller; its form depends on the provider.

        - `user_agent: optional string or null`

      - `AttestedDeviceActor object`

        An attested mobile device authenticated via Apple App Attest.

        - `type: optional "attested_device_actor"`

          default: attested_device_actor

        - `external_client_id: string`

        - `kid_hash: string`

        - `ip_address: optional string or null`

        - `user_agent: optional string or null`

    - `external_storage_id: string`

      Tagged ID of the activated External Storage

    - `id: optional string`

      Unique identifier for the activity e.g. 'activity_abcd1234'

    - `created_at: optional string`

      When this activity occurred.

      format: date-time

    - `organization_id: optional string or null`

      Organization ID this activity is associated with

    - `organization_uuid: optional string or null`

      Organization UUID where the activity occurred. Null when the activity is not tied to an organization (for example, login and logout events or calls to the Compliance API).

  - `OrgExternalStorageCreated object`

    An organization registered a storage bucket it owns as External Storage.

    - `type: optional "org_external_storage_created"`

      default: org_external_storage_created

    - `actor: APIActor or UserActor or UnauthenticatedUserActor or 9 more`

      - `APIActor object`

        - `type: optional "api_actor"`

          default: api_actor

        - `api_key_id: string`

        - `ip_address: string`

        - `user_agent: string`

      - `UserActor object`

        - `type: optional "user_actor"`

          default: user_actor

        - `email_address: string`

          format: email

        - `ip_address: string`

        - `user_agent: string`

        - `user_id: string`

      - `UnauthenticatedUserActor object`

        - `type: optional "unauthenticated_user_actor"`

          default: unauthenticated_user_actor

        - `ip_address: string`

        - `user_agent: string`

        - `unauthenticated_email_address: optional string or null`

          format: email

      - `AnthropicActor object`

        - `type: optional "anthropic_actor"`

          default: anthropic_actor

        - `email_address: optional string or null`

          format: email

      - `SystemActor object`

        Automated background processing performed by Anthropic systems, acting
        without a user or customer credential.

        - `type: optional "system_actor"`

          default: system_actor

        - `service: optional string or null`

          Name of the automated process that performed the action, when known.

      - `AgentActor object`

        An agent acting under its own identity rather than a user's.

        - `type: optional "agent_actor"`

          default: agent_actor

        - `agent_id: string`

          The agent's ID, such as "cagt_01HX...".

      - `AdminAPIKeyActor object`

        - `type: optional "admin_api_key_actor"`

          default: admin_api_key_actor

        - `admin_api_key_id: string`

        - `ip_address: string`

        - `user_agent: string`

      - `ServiceAccountActor object`

        - `type: optional "service_account_actor"`

          default: service_account_actor

        - `ip_address: string`

        - `service_account_id: string`

        - `user_agent: string`

      - `ScimDirectorySyncActor object`

        - `type: optional "scim_directory_sync_actor"`

          default: scim_directory_sync_actor

        - `directory_id: string`

        - `workos_event_id: string`

        - `idp_connection_type: optional string or null`

      - `FederatedIdentityActor object`

        A federated external workload authenticated via a verified OIDC token.

        Carries the verified issuer, subject, and audience claims from the
        presented JWT.

        - `type: optional "federated_identity_actor"`

          default: federated_identity_actor

        - `issuer: string`

        - `subject: string`

        - `audience: optional array of string`

        - `ip_address: optional string or null`

        - `user_agent: optional string or null`

      - `FederatedActor object`

        An external identity asserted by a trusted provider — a cloud-provider
        gateway or a customer-registered federation issuer — acting without an
        Anthropic-provisioned account or service account.

        - `type: optional "federated_actor"`

          default: federated_actor

        - `provider: Aws or Azure or Gcp or Oidc`

          - `Aws object`

            Asserting party: the AWS account the organization is bound to.

            - `type: optional "aws"`

              default: aws

            - `account_id: string`

            - `signed_principal: string`

              The AWS-signed ARN of the IAM principal that requested the token.

          - `Azure object`

            Asserting party: the Azure subscription the organization is bound to.

            - `type: optional "azure"`

              default: azure

            - `subscription_id: string`

          - `Gcp object`

            Asserting party: the GCP project the organization is bound to.

            - `type: optional "gcp"`

              default: gcp

            - `project_number: string`

          - `Oidc object`

            Asserting party: a customer-registered OIDC federation issuer.

            - `type: optional "oidc"`

              default: oidc

            - `issuer: optional string or null`

              The federation issuer's URL. Null when the presented credential failed verification.

        - `ip_address: optional string or null`

        - `subject: optional string or null`

          The provider's verified identifier for the caller; its form depends on the provider.

        - `user_agent: optional string or null`

      - `AttestedDeviceActor object`

        An attested mobile device authenticated via Apple App Attest.

        - `type: optional "attested_device_actor"`

          default: attested_device_actor

        - `external_client_id: string`

        - `kid_hash: string`

        - `ip_address: optional string or null`

        - `user_agent: optional string or null`

    - `external_storage_id: string`

      Tagged ID of the created External Storage

    - `provider_config: Aws or Gcp`

      The bucket's cloud provider and its settings there

      - `Aws object`

        An Amazon S3 bucket registered as External Storage.

        - `type: optional "aws"`

          default: aws

        - `account_id: string`

          ID of the AWS account that owns the bucket

        - `bucket_name: string`

          Name of the storage bucket

        - `region: string`

          AWS region of the bucket

      - `Gcp object`

        A Google Cloud Storage bucket registered as External Storage.

        - `type: optional "gcp"`

          default: gcp

        - `bucket_name: string`

          Name of the storage bucket

        - `project_number: string`

          Project number of the Google Cloud project that holds the bucket

        - `region: string`

          Google Cloud region of the bucket

    - `id: optional string`

      Unique identifier for the activity e.g. 'activity_abcd1234'

    - `created_at: optional string`

      When this activity occurred.

      format: date-time

    - `display_name: optional string or null`

      Display name of the External Storage; absent when none was set

    - `organization_id: optional string or null`

      Organization ID this activity is associated with

    - `organization_uuid: optional string or null`

      Organization UUID where the activity occurred. Null when the activity is not tied to an organization (for example, login and logout events or calls to the Compliance API).

    - `user_profile_id: optional string or null`

      Tagged ID of the user profile the External Storage is bound to; absent when it is not bound to one

  - `OrgExternalStorageDeleted object`

    An organization deleted its External Storage.

    - `type: optional "org_external_storage_deleted"`

      default: org_external_storage_deleted

    - `actor: APIActor or UserActor or UnauthenticatedUserActor or 9 more`

      - `APIActor object`

        - `type: optional "api_actor"`

          default: api_actor

        - `api_key_id: string`

        - `ip_address: string`

        - `user_agent: string`

      - `UserActor object`

        - `type: optional "user_actor"`

          default: user_actor

        - `email_address: string`

          format: email

        - `ip_address: string`

        - `user_agent: string`

        - `user_id: string`

      - `UnauthenticatedUserActor object`

        - `type: optional "unauthenticated_user_actor"`

          default: unauthenticated_user_actor

        - `ip_address: string`

        - `user_agent: string`

        - `unauthenticated_email_address: optional string or null`

          format: email

      - `AnthropicActor object`

        - `type: optional "anthropic_actor"`

          default: anthropic_actor

        - `email_address: optional string or null`

          format: email

      - `SystemActor object`

        Automated background processing performed by Anthropic systems, acting
        without a user or customer credential.

        - `type: optional "system_actor"`

          default: system_actor

        - `service: optional string or null`

          Name of the automated process that performed the action, when known.

      - `AgentActor object`

        An agent acting under its own identity rather than a user's.

        - `type: optional "agent_actor"`

          default: agent_actor

        - `agent_id: string`

          The agent's ID, such as "cagt_01HX...".

      - `AdminAPIKeyActor object`

        - `type: optional "admin_api_key_actor"`

          default: admin_api_key_actor

        - `admin_api_key_id: string`

        - `ip_address: string`

        - `user_agent: string`

      - `ServiceAccountActor object`

        - `type: optional "service_account_actor"`

          default: service_account_actor

        - `ip_address: string`

        - `service_account_id: string`

        - `user_agent: string`

      - `ScimDirectorySyncActor object`

        - `type: optional "scim_directory_sync_actor"`

          default: scim_directory_sync_actor

        - `directory_id: string`

        - `workos_event_id: string`

        - `idp_connection_type: optional string or null`

      - `FederatedIdentityActor object`

        A federated external workload authenticated via a verified OIDC token.

        Carries the verified issuer, subject, and audience claims from the
        presented JWT.

        - `type: optional "federated_identity_actor"`

          default: federated_identity_actor

        - `issuer: string`

        - `subject: string`

        - `audience: optional array of string`

        - `ip_address: optional string or null`

        - `user_agent: optional string or null`

      - `FederatedActor object`

        An external identity asserted by a trusted provider — a cloud-provider
        gateway or a customer-registered federation issuer — acting without an
        Anthropic-provisioned account or service account.

        - `type: optional "federated_actor"`

          default: federated_actor

        - `provider: Aws or Azure or Gcp or Oidc`

          - `Aws object`

            Asserting party: the AWS account the organization is bound to.

            - `type: optional "aws"`

              default: aws

            - `account_id: string`

            - `signed_principal: string`

              The AWS-signed ARN of the IAM principal that requested the token.

          - `Azure object`

            Asserting party: the Azure subscription the organization is bound to.

            - `type: optional "azure"`

              default: azure

            - `subscription_id: string`

          - `Gcp object`

            Asserting party: the GCP project the organization is bound to.

            - `type: optional "gcp"`

              default: gcp

            - `project_number: string`

          - `Oidc object`

            Asserting party: a customer-registered OIDC federation issuer.

            - `type: optional "oidc"`

              default: oidc

            - `issuer: optional string or null`

              The federation issuer's URL. Null when the presented credential failed verification.

        - `ip_address: optional string or null`

        - `subject: optional string or null`

          The provider's verified identifier for the caller; its form depends on the provider.

        - `user_agent: optional string or null`

      - `AttestedDeviceActor object`

        An attested mobile device authenticated via Apple App Attest.

        - `type: optional "attested_device_actor"`

          default: attested_device_actor

        - `external_client_id: string`

        - `kid_hash: string`

        - `ip_address: optional string or null`

        - `user_agent: optional string or null`

    - `external_storage_id: string`

      Tagged ID of the deleted External Storage

    - `id: optional string`

      Unique identifier for the activity e.g. 'activity_abcd1234'

    - `created_at: optional string`

      When this activity occurred.

      format: date-time

    - `organization_id: optional string or null`

      Organization ID this activity is associated with

    - `organization_uuid: optional string or null`

      Organization UUID where the activity occurred. Null when the activity is not tied to an organization (for example, login and logout events or calls to the Compliance API).

  - `OrgExternalStorageDraining object`

    External Storage began draining: the workspace update or archive that detached it left no workspace using it. Once that detach takes effect, no new data goes to the storage's bucket; the data already in the bucket is kept until it expires.

    - `type: optional "org_external_storage_draining"`

      default: org_external_storage_draining

    - `actor: APIActor or UserActor or UnauthenticatedUserActor or 9 more`

      - `APIActor object`

        - `type: optional "api_actor"`

          default: api_actor

        - `api_key_id: string`

        - `ip_address: string`

        - `user_agent: string`

      - `UserActor object`

        - `type: optional "user_actor"`

          default: user_actor

        - `email_address: string`

          format: email

        - `ip_address: string`

        - `user_agent: string`

        - `user_id: string`

      - `UnauthenticatedUserActor object`

        - `type: optional "unauthenticated_user_actor"`

          default: unauthenticated_user_actor

        - `ip_address: string`

        - `user_agent: string`

        - `unauthenticated_email_address: optional string or null`

          format: email

      - `AnthropicActor object`

        - `type: optional "anthropic_actor"`

          default: anthropic_actor

        - `email_address: optional string or null`

          format: email

      - `SystemActor object`

        Automated background processing performed by Anthropic systems, acting
        without a user or customer credential.

        - `type: optional "system_actor"`

          default: system_actor

        - `service: optional string or null`

          Name of the automated process that performed the action, when known.

      - `AgentActor object`

        An agent acting under its own identity rather than a user's.

        - `type: optional "agent_actor"`

          default: agent_actor

        - `agent_id: string`

          The agent's ID, such as "cagt_01HX...".

      - `AdminAPIKeyActor object`

        - `type: optional "admin_api_key_actor"`

          default: admin_api_key_actor

        - `admin_api_key_id: string`

        - `ip_address: string`

        - `user_agent: string`

      - `ServiceAccountActor object`

        - `type: optional "service_account_actor"`

          default: service_account_actor

        - `ip_address: string`

        - `service_account_id: string`

        - `user_agent: string`

      - `ScimDirectorySyncActor object`

        - `type: optional "scim_directory_sync_actor"`

          default: scim_directory_sync_actor

        - `directory_id: string`

        - `workos_event_id: string`

        - `idp_connection_type: optional string or null`

      - `FederatedIdentityActor object`

        A federated external workload authenticated via a verified OIDC token.

        Carries the verified issuer, subject, and audience claims from the
        presented JWT.

        - `type: optional "federated_identity_actor"`

          default: federated_identity_actor

        - `issuer: string`

        - `subject: string`

        - `audience: optional array of string`

        - `ip_address: optional string or null`

        - `user_agent: optional string or null`

      - `FederatedActor object`

        An external identity asserted by a trusted provider — a cloud-provider
        gateway or a customer-registered federation issuer — acting without an
        Anthropic-provisioned account or service account.

        - `type: optional "federated_actor"`

          default: federated_actor

        - `provider: Aws or Azure or Gcp or Oidc`

          - `Aws object`

            Asserting party: the AWS account the organization is bound to.

            - `type: optional "aws"`

              default: aws

            - `account_id: string`

            - `signed_principal: string`

              The AWS-signed ARN of the IAM principal that requested the token.

          - `Azure object`

            Asserting party: the Azure subscription the organization is bound to.

            - `type: optional "azure"`

              default: azure

            - `subscription_id: string`

          - `Gcp object`

            Asserting party: the GCP project the organization is bound to.

            - `type: optional "gcp"`

              default: gcp

            - `project_number: string`

          - `Oidc object`

            Asserting party: a customer-registered OIDC federation issuer.

            - `type: optional "oidc"`

              default: oidc

            - `issuer: optional string or null`

              The federation issuer's URL. Null when the presented credential failed verification.

        - `ip_address: optional string or null`

        - `subject: optional string or null`

          The provider's verified identifier for the caller; its form depends on the provider.

        - `user_agent: optional string or null`

      - `AttestedDeviceActor object`

        An attested mobile device authenticated via Apple App Attest.

        - `type: optional "attested_device_actor"`

          default: attested_device_actor

        - `external_client_id: string`

        - `kid_hash: string`

        - `ip_address: optional string or null`

        - `user_agent: optional string or null`

    - `external_storage_id: string`

      Tagged ID of the draining External Storage

    - `id: optional string`

      Unique identifier for the activity e.g. 'activity_abcd1234'

    - `created_at: optional string`

      When this activity occurred.

      format: date-time

    - `organization_id: optional string or null`

      Organization ID this activity is associated with

    - `organization_uuid: optional string or null`

      Organization UUID where the activity occurred. Null when the activity is not tied to an organization (for example, login and logout events or calls to the Compliance API).

  - `OrgExternalStorageUpdated object`

    An organization updated its External Storage.

    - `type: optional "org_external_storage_updated"`

      default: org_external_storage_updated

    - `actor: APIActor or UserActor or UnauthenticatedUserActor or 9 more`

      - `APIActor object`

        - `type: optional "api_actor"`

          default: api_actor

        - `api_key_id: string`

        - `ip_address: string`

        - `user_agent: string`

      - `UserActor object`

        - `type: optional "user_actor"`

          default: user_actor

        - `email_address: string`

          format: email

        - `ip_address: string`

        - `user_agent: string`

        - `user_id: string`

      - `UnauthenticatedUserActor object`

        - `type: optional "unauthenticated_user_actor"`

          default: unauthenticated_user_actor

        - `ip_address: string`

        - `user_agent: string`

        - `unauthenticated_email_address: optional string or null`

          format: email

      - `AnthropicActor object`

        - `type: optional "anthropic_actor"`

          default: anthropic_actor

        - `email_address: optional string or null`

          format: email

      - `SystemActor object`

        Automated background processing performed by Anthropic systems, acting
        without a user or customer credential.

        - `type: optional "system_actor"`

          default: system_actor

        - `service: optional string or null`

          Name of the automated process that performed the action, when known.

      - `AgentActor object`

        An agent acting under its own identity rather than a user's.

        - `type: optional "agent_actor"`

          default: agent_actor

        - `agent_id: string`

          The agent's ID, such as "cagt_01HX...".

      - `AdminAPIKeyActor object`

        - `type: optional "admin_api_key_actor"`

          default: admin_api_key_actor

        - `admin_api_key_id: string`

        - `ip_address: string`

        - `user_agent: string`

      - `ServiceAccountActor object`

        - `type: optional "service_account_actor"`

          default: service_account_actor

        - `ip_address: string`

        - `service_account_id: string`

        - `user_agent: string`

      - `ScimDirectorySyncActor object`

        - `type: optional "scim_directory_sync_actor"`

          default: scim_directory_sync_actor

        - `directory_id: string`

        - `workos_event_id: string`

        - `idp_connection_type: optional string or null`

      - `FederatedIdentityActor object`

        A federated external workload authenticated via a verified OIDC token.

        Carries the verified issuer, subject, and audience claims from the
        presented JWT.

        - `type: optional "federated_identity_actor"`

          default: federated_identity_actor

        - `issuer: string`

        - `subject: string`

        - `audience: optional array of string`

        - `ip_address: optional string or null`

        - `user_agent: optional string or null`

      - `FederatedActor object`

        An external identity asserted by a trusted provider — a cloud-provider
        gateway or a customer-registered federation issuer — acting without an
        Anthropic-provisioned account or service account.

        - `type: optional "federated_actor"`

          default: federated_actor

        - `provider: Aws or Azure or Gcp or Oidc`

          - `Aws object`

            Asserting party: the AWS account the organization is bound to.

            - `type: optional "aws"`

              default: aws

            - `account_id: string`

            - `signed_principal: string`

              The AWS-signed ARN of the IAM principal that requested the token.

          - `Azure object`

            Asserting party: the Azure subscription the organization is bound to.

            - `type: optional "azure"`

              default: azure

            - `subscription_id: string`

          - `Gcp object`

            Asserting party: the GCP project the organization is bound to.

            - `type: optional "gcp"`

              default: gcp

            - `project_number: string`

          - `Oidc object`

            Asserting party: a customer-registered OIDC federation issuer.

            - `type: optional "oidc"`

              default: oidc

            - `issuer: optional string or null`

              The federation issuer's URL. Null when the presented credential failed verification.

        - `ip_address: optional string or null`

        - `subject: optional string or null`

          The provider's verified identifier for the caller; its form depends on the provider.

        - `user_agent: optional string or null`

      - `AttestedDeviceActor object`

        An attested mobile device authenticated via Apple App Attest.

        - `type: optional "attested_device_actor"`

          default: attested_device_actor

        - `external_client_id: string`

        - `kid_hash: string`

        - `ip_address: optional string or null`

        - `user_agent: optional string or null`

    - `external_storage_id: string`

      Tagged ID of the updated External Storage

    - `id: optional string`

      Unique identifier for the activity e.g. 'activity_abcd1234'

    - `created_at: optional string`

      When this activity occurred.

      format: date-time

    - `organization_id: optional string or null`

      Organization ID this activity is associated with

    - `organization_uuid: optional string or null`

      Organization UUID where the activity occurred. Null when the activity is not tied to an organization (for example, login and logout events or calls to the Compliance API).

    - `updates: optional array of object`

      The fields this update set, including any set to the value they already had

      - `type: "display_name" or "unspecified"`

        The External Storage field the update set

        - `"display_name"`

        - `"unspecified"`

      - `current_value: optional string or null`

        Field value after the update; absent when the field has no value

      - `previous_value: optional string or null`

        Field value before the update; absent when the field had no value

  - `OrgHipaaArtifactsTermsAccepted object`

    An owner of the organization accepted the terms for using artifacts with the HIPAA configuration enabled.

    - `type: optional "org_hipaa_artifacts_terms_accepted"`

      default: org_hipaa_artifacts_terms_accepted

    - `actor: APIActor or UserActor or UnauthenticatedUserActor or 9 more`

      - `APIActor object`

        - `type: optional "api_actor"`

          default: api_actor

        - `api_key_id: string`

        - `ip_address: string`

        - `user_agent: string`

      - `UserActor object`

        - `type: optional "user_actor"`

          default: user_actor

        - `email_address: string`

          format: email

        - `ip_address: string`

        - `user_agent: string`

        - `user_id: string`

      - `UnauthenticatedUserActor object`

        - `type: optional "unauthenticated_user_actor"`

          default: unauthenticated_user_actor

        - `ip_address: string`

        - `user_agent: string`

        - `unauthenticated_email_address: optional string or null`

          format: email

      - `AnthropicActor object`

        - `type: optional "anthropic_actor"`

          default: anthropic_actor

        - `email_address: optional string or null`

          format: email

      - `SystemActor object`

        Automated background processing performed by Anthropic systems, acting
        without a user or customer credential.

        - `type: optional "system_actor"`

          default: system_actor

        - `service: optional string or null`

          Name of the automated process that performed the action, when known.

      - `AgentActor object`

        An agent acting under its own identity rather than a user's.

        - `type: optional "agent_actor"`

          default: agent_actor

        - `agent_id: string`

          The agent's ID, such as "cagt_01HX...".

      - `AdminAPIKeyActor object`

        - `type: optional "admin_api_key_actor"`

          default: admin_api_key_actor

        - `admin_api_key_id: string`

        - `ip_address: string`

        - `user_agent: string`

      - `ServiceAccountActor object`

        - `type: optional "service_account_actor"`

          default: service_account_actor

        - `ip_address: string`

        - `service_account_id: string`

        - `user_agent: string`

      - `ScimDirectorySyncActor object`

        - `type: optional "scim_directory_sync_actor"`

          default: scim_directory_sync_actor

        - `directory_id: string`

        - `workos_event_id: string`

        - `idp_connection_type: optional string or null`

      - `FederatedIdentityActor object`

        A federated external workload authenticated via a verified OIDC token.

        Carries the verified issuer, subject, and audience claims from the
        presented JWT.

        - `type: optional "federated_identity_actor"`

          default: federated_identity_actor

        - `issuer: string`

        - `subject: string`

        - `audience: optional array of string`

        - `ip_address: optional string or null`

        - `user_agent: optional string or null`

      - `FederatedActor object`

        An external identity asserted by a trusted provider — a cloud-provider
        gateway or a customer-registered federation issuer — acting without an
        Anthropic-provisioned account or service account.

        - `type: optional "federated_actor"`

          default: federated_actor

        - `provider: Aws or Azure or Gcp or Oidc`

          - `Aws object`

            Asserting party: the AWS account the organization is bound to.

            - `type: optional "aws"`

              default: aws

            - `account_id: string`

            - `signed_principal: string`

              The AWS-signed ARN of the IAM principal that requested the token.

          - `Azure object`

            Asserting party: the Azure subscription the organization is bound to.

            - `type: optional "azure"`

              default: azure

            - `subscription_id: string`

          - `Gcp object`

            Asserting party: the GCP project the organization is bound to.

            - `type: optional "gcp"`

              default: gcp

            - `project_number: string`

          - `Oidc object`

            Asserting party: a customer-registered OIDC federation issuer.

            - `type: optional "oidc"`

              default: oidc

            - `issuer: optional string or null`

              The federation issuer's URL. Null when the presented credential failed verification.

        - `ip_address: optional string or null`

        - `subject: optional string or null`

          The provider's verified identifier for the caller; its form depends on the provider.

        - `user_agent: optional string or null`

      - `AttestedDeviceActor object`

        An attested mobile device authenticated via Apple App Attest.

        - `type: optional "attested_device_actor"`

          default: attested_device_actor

        - `external_client_id: string`

        - `kid_hash: string`

        - `ip_address: optional string or null`

        - `user_agent: optional string or null`

    - `terms_content_hash: string`

      SHA-256 digest (hex) of the terms that were accepted.

    - `terms_version_label: string`

      Version label of the terms that were accepted, e.g. "2026-10-02".

    - `id: optional string`

      Unique identifier for the activity e.g. 'activity_abcd1234'

    - `created_at: optional string`

      When this activity occurred.

      format: date-time

    - `organization_id: optional string or null`

      Organization ID this activity is associated with

    - `organization_uuid: optional string or null`

      Organization UUID where the activity occurred. Null when the activity is not tied to an organization (for example, login and logout events or calls to the Compliance API).

  - `OrgHipaaClaudeCodeCoworkRestrictionsDeferred object`

    The HIPAA configuration for Claude Code (local mode) and Cowork (local mode) was left off for the organization when the configuration launched, and stays off until it is applied.

    - `type: optional "org_hipaa_claude_code_cowork_restrictions_deferred"`

      default: org_hipaa_claude_code_cowork_restrictions_deferred

    - `actor: APIActor or UserActor or UnauthenticatedUserActor or 9 more`

      - `APIActor object`

        - `type: optional "api_actor"`

          default: api_actor

        - `api_key_id: string`

        - `ip_address: string`

        - `user_agent: string`

      - `UserActor object`

        - `type: optional "user_actor"`

          default: user_actor

        - `email_address: string`

          format: email

        - `ip_address: string`

        - `user_agent: string`

        - `user_id: string`

      - `UnauthenticatedUserActor object`

        - `type: optional "unauthenticated_user_actor"`

          default: unauthenticated_user_actor

        - `ip_address: string`

        - `user_agent: string`

        - `unauthenticated_email_address: optional string or null`

          format: email

      - `AnthropicActor object`

        - `type: optional "anthropic_actor"`

          default: anthropic_actor

        - `email_address: optional string or null`

          format: email

      - `SystemActor object`

        Automated background processing performed by Anthropic systems, acting
        without a user or customer credential.

        - `type: optional "system_actor"`

          default: system_actor

        - `service: optional string or null`

          Name of the automated process that performed the action, when known.

      - `AgentActor object`

        An agent acting under its own identity rather than a user's.

        - `type: optional "agent_actor"`

          default: agent_actor

        - `agent_id: string`

          The agent's ID, such as "cagt_01HX...".

      - `AdminAPIKeyActor object`

        - `type: optional "admin_api_key_actor"`

          default: admin_api_key_actor

        - `admin_api_key_id: string`

        - `ip_address: string`

        - `user_agent: string`

      - `ServiceAccountActor object`

        - `type: optional "service_account_actor"`

          default: service_account_actor

        - `ip_address: string`

        - `service_account_id: string`

        - `user_agent: string`

      - `ScimDirectorySyncActor object`

        - `type: optional "scim_directory_sync_actor"`

          default: scim_directory_sync_actor

        - `directory_id: string`

        - `workos_event_id: string`

        - `idp_connection_type: optional string or null`

      - `FederatedIdentityActor object`

        A federated external workload authenticated via a verified OIDC token.

        Carries the verified issuer, subject, and audience claims from the
        presented JWT.

        - `type: optional "federated_identity_actor"`

          default: federated_identity_actor

        - `issuer: string`

        - `subject: string`

        - `audience: optional array of string`

        - `ip_address: optional string or null`

        - `user_agent: optional string or null`

      - `FederatedActor object`

        An external identity asserted by a trusted provider — a cloud-provider
        gateway or a customer-registered federation issuer — acting without an
        Anthropic-provisioned account or service account.

        - `type: optional "federated_actor"`

          default: federated_actor

        - `provider: Aws or Azure or Gcp or Oidc`

          - `Aws object`

            Asserting party: the AWS account the organization is bound to.

            - `type: optional "aws"`

              default: aws

            - `account_id: string`

            - `signed_principal: string`

              The AWS-signed ARN of the IAM principal that requested the token.

          - `Azure object`

            Asserting party: the Azure subscription the organization is bound to.

            - `type: optional "azure"`

              default: azure

            - `subscription_id: string`

          - `Gcp object`

            Asserting party: the GCP project the organization is bound to.

            - `type: optional "gcp"`

              default: gcp

            - `project_number: string`

          - `Oidc object`

            Asserting party: a customer-registered OIDC federation issuer.

            - `type: optional "oidc"`

              default: oidc

            - `issuer: optional string or null`

              The federation issuer's URL. Null when the presented credential failed verification.

        - `ip_address: optional string or null`

        - `subject: optional string or null`

          The provider's verified identifier for the caller; its form depends on the provider.

        - `user_agent: optional string or null`

      - `AttestedDeviceActor object`

        An attested mobile device authenticated via Apple App Attest.

        - `type: optional "attested_device_actor"`

          default: attested_device_actor

        - `external_client_id: string`

        - `kid_hash: string`

        - `ip_address: optional string or null`

        - `user_agent: optional string or null`

    - `id: optional string`

      Unique identifier for the activity e.g. 'activity_abcd1234'

    - `created_at: optional string`

      When this activity occurred.

      format: date-time

    - `organization_id: optional string or null`

      Organization ID this activity is associated with

    - `organization_uuid: optional string or null`

      Organization UUID where the activity occurred. Null when the activity is not tied to an organization (for example, login and logout events or calls to the Compliance API).

  - `OrgHipaaClaudeCodeCoworkRestrictionsEnabled object`

    The HIPAA configuration was applied to Claude Code (local mode) and Cowork (local mode) for the organization.

    - `type: optional "org_hipaa_claude_code_cowork_restrictions_enabled"`

      default: org_hipaa_claude_code_cowork_restrictions_enabled

    - `actor: APIActor or UserActor or UnauthenticatedUserActor or 9 more`

      - `APIActor object`

        - `type: optional "api_actor"`

          default: api_actor

        - `api_key_id: string`

        - `ip_address: string`

        - `user_agent: string`

      - `UserActor object`

        - `type: optional "user_actor"`

          default: user_actor

        - `email_address: string`

          format: email

        - `ip_address: string`

        - `user_agent: string`

        - `user_id: string`

      - `UnauthenticatedUserActor object`

        - `type: optional "unauthenticated_user_actor"`

          default: unauthenticated_user_actor

        - `ip_address: string`

        - `user_agent: string`

        - `unauthenticated_email_address: optional string or null`

          format: email

      - `AnthropicActor object`

        - `type: optional "anthropic_actor"`

          default: anthropic_actor

        - `email_address: optional string or null`

          format: email

      - `SystemActor object`

        Automated background processing performed by Anthropic systems, acting
        without a user or customer credential.

        - `type: optional "system_actor"`

          default: system_actor

        - `service: optional string or null`

          Name of the automated process that performed the action, when known.

      - `AgentActor object`

        An agent acting under its own identity rather than a user's.

        - `type: optional "agent_actor"`

          default: agent_actor

        - `agent_id: string`

          The agent's ID, such as "cagt_01HX...".

      - `AdminAPIKeyActor object`

        - `type: optional "admin_api_key_actor"`

          default: admin_api_key_actor

        - `admin_api_key_id: string`

        - `ip_address: string`

        - `user_agent: string`

      - `ServiceAccountActor object`

        - `type: optional "service_account_actor"`

          default: service_account_actor

        - `ip_address: string`

        - `service_account_id: string`

        - `user_agent: string`

      - `ScimDirectorySyncActor object`

        - `type: optional "scim_directory_sync_actor"`

          default: scim_directory_sync_actor

        - `directory_id: string`

        - `workos_event_id: string`

        - `idp_connection_type: optional string or null`

      - `FederatedIdentityActor object`

        A federated external workload authenticated via a verified OIDC token.

        Carries the verified issuer, subject, and audience claims from the
        presented JWT.

        - `type: optional "federated_identity_actor"`

          default: federated_identity_actor

        - `issuer: string`

        - `subject: string`

        - `audience: optional array of string`

        - `ip_address: optional string or null`

        - `user_agent: optional string or null`

      - `FederatedActor object`

        An external identity asserted by a trusted provider — a cloud-provider
        gateway or a customer-registered federation issuer — acting without an
        Anthropic-provisioned account or service account.

        - `type: optional "federated_actor"`

          default: federated_actor

        - `provider: Aws or Azure or Gcp or Oidc`

          - `Aws object`

            Asserting party: the AWS account the organization is bound to.

            - `type: optional "aws"`

              default: aws

            - `account_id: string`

            - `signed_principal: string`

              The AWS-signed ARN of the IAM principal that requested the token.

          - `Azure object`

            Asserting party: the Azure subscription the organization is bound to.

            - `type: optional "azure"`

              default: azure

            - `subscription_id: string`

          - `Gcp object`

            Asserting party: the GCP project the organization is bound to.

            - `type: optional "gcp"`

              default: gcp

            - `project_number: string`

          - `Oidc object`

            Asserting party: a customer-registered OIDC federation issuer.

            - `type: optional "oidc"`

              default: oidc

            - `issuer: optional string or null`

              The federation issuer's URL. Null when the presented credential failed verification.

        - `ip_address: optional string or null`

        - `subject: optional string or null`

          The provider's verified identifier for the caller; its form depends on the provider.

        - `user_agent: optional string or null`

      - `AttestedDeviceActor object`

        An attested mobile device authenticated via Apple App Attest.

        - `type: optional "attested_device_actor"`

          default: attested_device_actor

        - `external_client_id: string`

        - `kid_hash: string`

        - `ip_address: optional string or null`

        - `user_agent: optional string or null`

    - `reason: "admin_opt_in" or "enabled_by_anthropic" or "unspecified"`

      Why the HIPAA configuration was applied: "admin_opt_in" when an administrator of the organization applied it, "enabled_by_anthropic" when Anthropic applied it for the organization.

      - `"admin_opt_in"`

      - `"enabled_by_anthropic"`

      - `"unspecified"`

    - `id: optional string`

      Unique identifier for the activity e.g. 'activity_abcd1234'

    - `created_at: optional string`

      When this activity occurred.

      format: date-time

    - `organization_id: optional string or null`

      Organization ID this activity is associated with

    - `organization_uuid: optional string or null`

      Organization UUID where the activity occurred. Null when the activity is not tied to an organization (for example, login and logout events or calls to the Compliance API).

  - `OrgHipaaFullConfigurationEnabled object`

    The unified HIPAA configuration, which extends the HIPAA configuration to unified Claude, Claude Code cloud sessions and other cloud features, was enabled for the organization.

    - `type: optional "org_hipaa_full_configuration_enabled"`

      default: org_hipaa_full_configuration_enabled

    - `actor: APIActor or UserActor or UnauthenticatedUserActor or 9 more`

      - `APIActor object`

        - `type: optional "api_actor"`

          default: api_actor

        - `api_key_id: string`

        - `ip_address: string`

        - `user_agent: string`

      - `UserActor object`

        - `type: optional "user_actor"`

          default: user_actor

        - `email_address: string`

          format: email

        - `ip_address: string`

        - `user_agent: string`

        - `user_id: string`

      - `UnauthenticatedUserActor object`

        - `type: optional "unauthenticated_user_actor"`

          default: unauthenticated_user_actor

        - `ip_address: string`

        - `user_agent: string`

        - `unauthenticated_email_address: optional string or null`

          format: email

      - `AnthropicActor object`

        - `type: optional "anthropic_actor"`

          default: anthropic_actor

        - `email_address: optional string or null`

          format: email

      - `SystemActor object`

        Automated background processing performed by Anthropic systems, acting
        without a user or customer credential.

        - `type: optional "system_actor"`

          default: system_actor

        - `service: optional string or null`

          Name of the automated process that performed the action, when known.

      - `AgentActor object`

        An agent acting under its own identity rather than a user's.

        - `type: optional "agent_actor"`

          default: agent_actor

        - `agent_id: string`

          The agent's ID, such as "cagt_01HX...".

      - `AdminAPIKeyActor object`

        - `type: optional "admin_api_key_actor"`

          default: admin_api_key_actor

        - `admin_api_key_id: string`

        - `ip_address: string`

        - `user_agent: string`

      - `ServiceAccountActor object`

        - `type: optional "service_account_actor"`

          default: service_account_actor

        - `ip_address: string`

        - `service_account_id: string`

        - `user_agent: string`

      - `ScimDirectorySyncActor object`

        - `type: optional "scim_directory_sync_actor"`

          default: scim_directory_sync_actor

        - `directory_id: string`

        - `workos_event_id: string`

        - `idp_connection_type: optional string or null`

      - `FederatedIdentityActor object`

        A federated external workload authenticated via a verified OIDC token.

        Carries the verified issuer, subject, and audience claims from the
        presented JWT.

        - `type: optional "federated_identity_actor"`

          default: federated_identity_actor

        - `issuer: string`

        - `subject: string`

        - `audience: optional array of string`

        - `ip_address: optional string or null`

        - `user_agent: optional string or null`

      - `FederatedActor object`

        An external identity asserted by a trusted provider — a cloud-provider
        gateway or a customer-registered federation issuer — acting without an
        Anthropic-provisioned account or service account.

        - `type: optional "federated_actor"`

          default: federated_actor

        - `provider: Aws or Azure or Gcp or Oidc`

          - `Aws object`

            Asserting party: the AWS account the organization is bound to.

            - `type: optional "aws"`

              default: aws

            - `account_id: string`

            - `signed_principal: string`

              The AWS-signed ARN of the IAM principal that requested the token.

          - `Azure object`

            Asserting party: the Azure subscription the organization is bound to.

            - `type: optional "azure"`

              default: azure

            - `subscription_id: string`

          - `Gcp object`

            Asserting party: the GCP project the organization is bound to.

            - `type: optional "gcp"`

              default: gcp

            - `project_number: string`

          - `Oidc object`

            Asserting party: a customer-registered OIDC federation issuer.

            - `type: optional "oidc"`

              default: oidc

            - `issuer: optional string or null`

              The federation issuer's URL. Null when the presented credential failed verification.

        - `ip_address: optional string or null`

        - `subject: optional string or null`

          The provider's verified identifier for the caller; its form depends on the provider.

        - `user_agent: optional string or null`

      - `AttestedDeviceActor object`

        An attested mobile device authenticated via Apple App Attest.

        - `type: optional "attested_device_actor"`

          default: attested_device_actor

        - `external_client_id: string`

        - `kid_hash: string`

        - `ip_address: optional string or null`

        - `user_agent: optional string or null`

    - `reason: "admin_opt_in" or "enabled_by_anthropic" or "unspecified"`

      Why the unified HIPAA configuration was enabled: "admin_opt_in" when an administrator of the organization enabled it, "enabled_by_anthropic" when Anthropic enabled it for the organization.

      - `"admin_opt_in"`

      - `"enabled_by_anthropic"`

      - `"unspecified"`

    - `id: optional string`

      Unique identifier for the activity e.g. 'activity_abcd1234'

    - `acknowledgement_version_label: optional string or null`

      Version label of the acknowledgement text that the administrator was shown and agreed to when enabling the unified HIPAA configuration; absent when Anthropic enabled the configuration.

    - `baa_content_hash: optional string or null`

      SHA-256 digest (hex) of the Business Associate Agreement that the administrator accepted when enabling the unified HIPAA configuration; absent when no agreement was accepted at that step, for example because Anthropic enabled the configuration.

    - `baa_version_label: optional string or null`

      Version label of the Business Associate Agreement that the administrator accepted when enabling the unified HIPAA configuration, e.g. "2026-05-06"; absent when no agreement was accepted at that step, for example because Anthropic enabled the configuration.

    - `created_at: optional string`

      When this activity occurred.

      format: date-time

    - `organization_id: optional string or null`

      Organization ID this activity is associated with

    - `organization_uuid: optional string or null`

      Organization UUID where the activity occurred. Null when the activity is not tied to an organization (for example, login and logout events or calls to the Compliance API).

  - `OrgHipaaSelfServeEnabled object`

    A primary owner accepted the Business Associate Agreement and enabled the HIPAA configuration for the organization through the self-serve flow.

    - `type: optional "org_hipaa_self_serve_enabled"`

      default: org_hipaa_self_serve_enabled

    - `actor: APIActor or UserActor or UnauthenticatedUserActor or 9 more`

      - `APIActor object`

        - `type: optional "api_actor"`

          default: api_actor

        - `api_key_id: string`

        - `ip_address: string`

        - `user_agent: string`

      - `UserActor object`

        - `type: optional "user_actor"`

          default: user_actor

        - `email_address: string`

          format: email

        - `ip_address: string`

        - `user_agent: string`

        - `user_id: string`

      - `UnauthenticatedUserActor object`

        - `type: optional "unauthenticated_user_actor"`

          default: unauthenticated_user_actor

        - `ip_address: string`

        - `user_agent: string`

        - `unauthenticated_email_address: optional string or null`

          format: email

      - `AnthropicActor object`

        - `type: optional "anthropic_actor"`

          default: anthropic_actor

        - `email_address: optional string or null`

          format: email

      - `SystemActor object`

        Automated background processing performed by Anthropic systems, acting
        without a user or customer credential.

        - `type: optional "system_actor"`

          default: system_actor

        - `service: optional string or null`

          Name of the automated process that performed the action, when known.

      - `AgentActor object`

        An agent acting under its own identity rather than a user's.

        - `type: optional "agent_actor"`

          default: agent_actor

        - `agent_id: string`

          The agent's ID, such as "cagt_01HX...".

      - `AdminAPIKeyActor object`

        - `type: optional "admin_api_key_actor"`

          default: admin_api_key_actor

        - `admin_api_key_id: string`

        - `ip_address: string`

        - `user_agent: string`

      - `ServiceAccountActor object`

        - `type: optional "service_account_actor"`

          default: service_account_actor

        - `ip_address: string`

        - `service_account_id: string`

        - `user_agent: string`

      - `ScimDirectorySyncActor object`

        - `type: optional "scim_directory_sync_actor"`

          default: scim_directory_sync_actor

        - `directory_id: string`

        - `workos_event_id: string`

        - `idp_connection_type: optional string or null`

      - `FederatedIdentityActor object`

        A federated external workload authenticated via a verified OIDC token.

        Carries the verified issuer, subject, and audience claims from the
        presented JWT.

        - `type: optional "federated_identity_actor"`

          default: federated_identity_actor

        - `issuer: string`

        - `subject: string`

        - `audience: optional array of string`

        - `ip_address: optional string or null`

        - `user_agent: optional string or null`

      - `FederatedActor object`

        An external identity asserted by a trusted provider — a cloud-provider
        gateway or a customer-registered federation issuer — acting without an
        Anthropic-provisioned account or service account.

        - `type: optional "federated_actor"`

          default: federated_actor

        - `provider: Aws or Azure or Gcp or Oidc`

          - `Aws object`

            Asserting party: the AWS account the organization is bound to.

            - `type: optional "aws"`

              default: aws

            - `account_id: string`

            - `signed_principal: string`

              The AWS-signed ARN of the IAM principal that requested the token.

          - `Azure object`

            Asserting party: the Azure subscription the organization is bound to.

            - `type: optional "azure"`

              default: azure

            - `subscription_id: string`

          - `Gcp object`

            Asserting party: the GCP project the organization is bound to.

            - `type: optional "gcp"`

              default: gcp

            - `project_number: string`

          - `Oidc object`

            Asserting party: a customer-registered OIDC federation issuer.

            - `type: optional "oidc"`

              default: oidc

            - `issuer: optional string or null`

              The federation issuer's URL. Null when the presented credential failed verification.

        - `ip_address: optional string or null`

        - `subject: optional string or null`

          The provider's verified identifier for the caller; its form depends on the provider.

        - `user_agent: optional string or null`

      - `AttestedDeviceActor object`

        An attested mobile device authenticated via Apple App Attest.

        - `type: optional "attested_device_actor"`

          default: attested_device_actor

        - `external_client_id: string`

        - `kid_hash: string`

        - `ip_address: optional string or null`

        - `user_agent: optional string or null`

    - `baa_content_hash: string`

      SHA-256 digest (hex) of the Business Associate Agreement that was accepted.

    - `baa_version_label: string`

      Version label of the Business Associate Agreement that was accepted, e.g. "2026-05-06".

    - `setup_guide_content_hash: string`

      SHA-256 digest (hex) of the HIPAA setup guide that was current when the HIPAA configuration was enabled.

    - `id: optional string`

      Unique identifier for the activity e.g. 'activity_abcd1234'

    - `created_at: optional string`

      When this activity occurred.

      format: date-time

    - `organization_id: optional string or null`

      Organization ID this activity is associated with

    - `organization_uuid: optional string or null`

      Organization UUID where the activity occurred. Null when the activity is not tied to an organization (for example, login and logout events or calls to the Compliance API).

  - `OrgIPRestrictionCreated object`

    Organization IP restriction was created.

    - `type: optional "org_ip_restriction_created"`

      default: org_ip_restriction_created

    - `actor: APIActor or UserActor or UnauthenticatedUserActor or 9 more`

      - `APIActor object`

        - `type: optional "api_actor"`

          default: api_actor

        - `api_key_id: string`

        - `ip_address: string`

        - `user_agent: string`

      - `UserActor object`

        - `type: optional "user_actor"`

          default: user_actor

        - `email_address: string`

          format: email

        - `ip_address: string`

        - `user_agent: string`

        - `user_id: string`

      - `UnauthenticatedUserActor object`

        - `type: optional "unauthenticated_user_actor"`

          default: unauthenticated_user_actor

        - `ip_address: string`

        - `user_agent: string`

        - `unauthenticated_email_address: optional string or null`

          format: email

      - `AnthropicActor object`

        - `type: optional "anthropic_actor"`

          default: anthropic_actor

        - `email_address: optional string or null`

          format: email

      - `SystemActor object`

        Automated background processing performed by Anthropic systems, acting
        without a user or customer credential.

        - `type: optional "system_actor"`

          default: system_actor

        - `service: optional string or null`

          Name of the automated process that performed the action, when known.

      - `AgentActor object`

        An agent acting under its own identity rather than a user's.

        - `type: optional "agent_actor"`

          default: agent_actor

        - `agent_id: string`

          The agent's ID, such as "cagt_01HX...".

      - `AdminAPIKeyActor object`

        - `type: optional "admin_api_key_actor"`

          default: admin_api_key_actor

        - `admin_api_key_id: string`

        - `ip_address: string`

        - `user_agent: string`

      - `ServiceAccountActor object`

        - `type: optional "service_account_actor"`

          default: service_account_actor

        - `ip_address: string`

        - `service_account_id: string`

        - `user_agent: string`

      - `ScimDirectorySyncActor object`

        - `type: optional "scim_directory_sync_actor"`

          default: scim_directory_sync_actor

        - `directory_id: string`

        - `workos_event_id: string`

        - `idp_connection_type: optional string or null`

      - `FederatedIdentityActor object`

        A federated external workload authenticated via a verified OIDC token.

        Carries the verified issuer, subject, and audience claims from the
        presented JWT.

        - `type: optional "federated_identity_actor"`

          default: federated_identity_actor

        - `issuer: string`

        - `subject: string`

        - `audience: optional array of string`

        - `ip_address: optional string or null`

        - `user_agent: optional string or null`

      - `FederatedActor object`

        An external identity asserted by a trusted provider — a cloud-provider
        gateway or a customer-registered federation issuer — acting without an
        Anthropic-provisioned account or service account.

        - `type: optional "federated_actor"`

          default: federated_actor

        - `provider: Aws or Azure or Gcp or Oidc`

          - `Aws object`

            Asserting party: the AWS account the organization is bound to.

            - `type: optional "aws"`

              default: aws

            - `account_id: string`

            - `signed_principal: string`

              The AWS-signed ARN of the IAM principal that requested the token.

          - `Azure object`

            Asserting party: the Azure subscription the organization is bound to.

            - `type: optional "azure"`

              default: azure

            - `subscription_id: string`

          - `Gcp object`

            Asserting party: the GCP project the organization is bound to.

            - `type: optional "gcp"`

              default: gcp

            - `project_number: string`

          - `Oidc object`

            Asserting party: a customer-registered OIDC federation issuer.

            - `type: optional "oidc"`

              default: oidc

            - `issuer: optional string or null`

              The federation issuer's URL. Null when the presented credential failed verification.

        - `ip_address: optional string or null`

        - `subject: optional string or null`

          The provider's verified identifier for the caller; its form depends on the provider.

        - `user_agent: optional string or null`

      - `AttestedDeviceActor object`

        An attested mobile device authenticated via Apple App Attest.

        - `type: optional "attested_device_actor"`

          default: attested_device_actor

        - `external_client_id: string`

        - `kid_hash: string`

        - `ip_address: optional string or null`

        - `user_agent: optional string or null`

    - `id: optional string`

      Unique identifier for the activity e.g. 'activity_abcd1234'

    - `created_at: optional string`

      When this activity occurred.

      format: date-time

    - `ip_range: optional string or null`

      The IP range added to the allowlist, e.g. "192.0.2.0/24", which is not enforced while it is inactive or the IP allowlist is turned off; absent for activities recorded before this field was added.

    - `ip_range_active: optional boolean or null`

      Whether the IP range is active on the allowlist (true) or saved but inactive (false) when it was added; absent for activities recorded before this field was added.

    - `organization_id: optional string or null`

      Organization ID this activity is associated with

    - `organization_uuid: optional string or null`

      Organization UUID where the activity occurred. Null when the activity is not tied to an organization (for example, login and logout events or calls to the Compliance API).

  - `OrgIPRestrictionDeleted object`

    Organization IP restriction was deleted.

    - `type: optional "org_ip_restriction_deleted"`

      default: org_ip_restriction_deleted

    - `actor: APIActor or UserActor or UnauthenticatedUserActor or 9 more`

      - `APIActor object`

        - `type: optional "api_actor"`

          default: api_actor

        - `api_key_id: string`

        - `ip_address: string`

        - `user_agent: string`

      - `UserActor object`

        - `type: optional "user_actor"`

          default: user_actor

        - `email_address: string`

          format: email

        - `ip_address: string`

        - `user_agent: string`

        - `user_id: string`

      - `UnauthenticatedUserActor object`

        - `type: optional "unauthenticated_user_actor"`

          default: unauthenticated_user_actor

        - `ip_address: string`

        - `user_agent: string`

        - `unauthenticated_email_address: optional string or null`

          format: email

      - `AnthropicActor object`

        - `type: optional "anthropic_actor"`

          default: anthropic_actor

        - `email_address: optional string or null`

          format: email

      - `SystemActor object`

        Automated background processing performed by Anthropic systems, acting
        without a user or customer credential.

        - `type: optional "system_actor"`

          default: system_actor

        - `service: optional string or null`

          Name of the automated process that performed the action, when known.

      - `AgentActor object`

        An agent acting under its own identity rather than a user's.

        - `type: optional "agent_actor"`

          default: agent_actor

        - `agent_id: string`

          The agent's ID, such as "cagt_01HX...".

      - `AdminAPIKeyActor object`

        - `type: optional "admin_api_key_actor"`

          default: admin_api_key_actor

        - `admin_api_key_id: string`

        - `ip_address: string`

        - `user_agent: string`

      - `ServiceAccountActor object`

        - `type: optional "service_account_actor"`

          default: service_account_actor

        - `ip_address: string`

        - `service_account_id: string`

        - `user_agent: string`

      - `ScimDirectorySyncActor object`

        - `type: optional "scim_directory_sync_actor"`

          default: scim_directory_sync_actor

        - `directory_id: string`

        - `workos_event_id: string`

        - `idp_connection_type: optional string or null`

      - `FederatedIdentityActor object`

        A federated external workload authenticated via a verified OIDC token.

        Carries the verified issuer, subject, and audience claims from the
        presented JWT.

        - `type: optional "federated_identity_actor"`

          default: federated_identity_actor

        - `issuer: string`

        - `subject: string`

        - `audience: optional array of string`

        - `ip_address: optional string or null`

        - `user_agent: optional string or null`

      - `FederatedActor object`

        An external identity asserted by a trusted provider — a cloud-provider
        gateway or a customer-registered federation issuer — acting without an
        Anthropic-provisioned account or service account.

        - `type: optional "federated_actor"`

          default: federated_actor

        - `provider: Aws or Azure or Gcp or Oidc`

          - `Aws object`

            Asserting party: the AWS account the organization is bound to.

            - `type: optional "aws"`

              default: aws

            - `account_id: string`

            - `signed_principal: string`

              The AWS-signed ARN of the IAM principal that requested the token.

          - `Azure object`

            Asserting party: the Azure subscription the organization is bound to.

            - `type: optional "azure"`

              default: azure

            - `subscription_id: string`

          - `Gcp object`

            Asserting party: the GCP project the organization is bound to.

            - `type: optional "gcp"`

              default: gcp

            - `project_number: string`

          - `Oidc object`

            Asserting party: a customer-registered OIDC federation issuer.

            - `type: optional "oidc"`

              default: oidc

            - `issuer: optional string or null`

              The federation issuer's URL. Null when the presented credential failed verification.

        - `ip_address: optional string or null`

        - `subject: optional string or null`

          The provider's verified identifier for the caller; its form depends on the provider.

        - `user_agent: optional string or null`

      - `AttestedDeviceActor object`

        An attested mobile device authenticated via Apple App Attest.

        - `type: optional "attested_device_actor"`

          default: attested_device_actor

        - `external_client_id: string`

        - `kid_hash: string`

        - `ip_address: optional string or null`

        - `user_agent: optional string or null`

    - `id: optional string`

      Unique identifier for the activity e.g. 'activity_abcd1234'

    - `created_at: optional string`

      When this activity occurred.

      format: date-time

    - `ip_range: optional string or null`

      The IP range removed from the allowlist, e.g. "192.0.2.0/24"; absent for activities recorded before this field was added.

    - `ip_range_active: optional boolean or null`

      Whether the IP range was active on the allowlist (true) or saved but inactive (false) before it was removed; absent for activities recorded before this field was added.

    - `organization_id: optional string or null`

      Organization ID this activity is associated with

    - `organization_uuid: optional string or null`

      Organization UUID where the activity occurred. Null when the activity is not tied to an organization (for example, login and logout events or calls to the Compliance API).

  - `OrgIPRestrictionUpdated object`

    Organization IP restriction was updated.

    - `type: optional "org_ip_restriction_updated"`

      default: org_ip_restriction_updated

    - `actor: APIActor or UserActor or UnauthenticatedUserActor or 9 more`

      - `APIActor object`

        - `type: optional "api_actor"`

          default: api_actor

        - `api_key_id: string`

        - `ip_address: string`

        - `user_agent: string`

      - `UserActor object`

        - `type: optional "user_actor"`

          default: user_actor

        - `email_address: string`

          format: email

        - `ip_address: string`

        - `user_agent: string`

        - `user_id: string`

      - `UnauthenticatedUserActor object`

        - `type: optional "unauthenticated_user_actor"`

          default: unauthenticated_user_actor

        - `ip_address: string`

        - `user_agent: string`

        - `unauthenticated_email_address: optional string or null`

          format: email

      - `AnthropicActor object`

        - `type: optional "anthropic_actor"`

          default: anthropic_actor

        - `email_address: optional string or null`

          format: email

      - `SystemActor object`

        Automated background processing performed by Anthropic systems, acting
        without a user or customer credential.

        - `type: optional "system_actor"`

          default: system_actor

        - `service: optional string or null`

          Name of the automated process that performed the action, when known.

      - `AgentActor object`

        An agent acting under its own identity rather than a user's.

        - `type: optional "agent_actor"`

          default: agent_actor

        - `agent_id: string`

          The agent's ID, such as "cagt_01HX...".

      - `AdminAPIKeyActor object`

        - `type: optional "admin_api_key_actor"`

          default: admin_api_key_actor

        - `admin_api_key_id: string`

        - `ip_address: string`

        - `user_agent: string`

      - `ServiceAccountActor object`

        - `type: optional "service_account_actor"`

          default: service_account_actor

        - `ip_address: string`

        - `service_account_id: string`

        - `user_agent: string`

      - `ScimDirectorySyncActor object`

        - `type: optional "scim_directory_sync_actor"`

          default: scim_directory_sync_actor

        - `directory_id: string`

        - `workos_event_id: string`

        - `idp_connection_type: optional string or null`

      - `FederatedIdentityActor object`

        A federated external workload authenticated via a verified OIDC token.

        Carries the verified issuer, subject, and audience claims from the
        presented JWT.

        - `type: optional "federated_identity_actor"`

          default: federated_identity_actor

        - `issuer: string`

        - `subject: string`

        - `audience: optional array of string`

        - `ip_address: optional string or null`

        - `user_agent: optional string or null`

      - `FederatedActor object`

        An external identity asserted by a trusted provider — a cloud-provider
        gateway or a customer-registered federation issuer — acting without an
        Anthropic-provisioned account or service account.

        - `type: optional "federated_actor"`

          default: federated_actor

        - `provider: Aws or Azure or Gcp or Oidc`

          - `Aws object`

            Asserting party: the AWS account the organization is bound to.

            - `type: optional "aws"`

              default: aws

            - `account_id: string`

            - `signed_principal: string`

              The AWS-signed ARN of the IAM principal that requested the token.

          - `Azure object`

            Asserting party: the Azure subscription the organization is bound to.

            - `type: optional "azure"`

              default: azure

            - `subscription_id: string`

          - `Gcp object`

            Asserting party: the GCP project the organization is bound to.

            - `type: optional "gcp"`

              default: gcp

            - `project_number: string`

          - `Oidc object`

            Asserting party: a customer-registered OIDC federation issuer.

            - `type: optional "oidc"`

              default: oidc

            - `issuer: optional string or null`

              The federation issuer's URL. Null when the presented credential failed verification.

        - `ip_address: optional string or null`

        - `subject: optional string or null`

          The provider's verified identifier for the caller; its form depends on the provider.

        - `user_agent: optional string or null`

      - `AttestedDeviceActor object`

        An attested mobile device authenticated via Apple App Attest.

        - `type: optional "attested_device_actor"`

          default: attested_device_actor

        - `external_client_id: string`

        - `kid_hash: string`

        - `ip_address: optional string or null`

        - `user_agent: optional string or null`

    - `id: optional string`

      Unique identifier for the activity e.g. 'activity_abcd1234'

    - `created_at: optional string`

      When this activity occurred.

      format: date-time

    - `ip_allowlist_console_enforced: optional boolean or null`

      Whether the organization's IP allowlist also applies to its IP allowlist settings page (true), or people who can change the allowlist may open that page from any address (false), after this change; absent when the change was not to this setting, and for activities recorded before this field was added.

    - `ip_allowlist_enabled: optional boolean or null`

      Whether the organization's IP allowlist is turned on (true) or off (false) after this change; absent when the change did not turn the IP allowlist on or off, and for activities recorded before this field was added.

    - `ip_range: optional string or null`

      The IP range this change applied to, as it is after the change, e.g. "192.0.2.0/24"; absent when the change was not to an individual IP range, and for activities recorded before this field was added.

    - `ip_range_active: optional boolean or null`

      Whether the IP range is active on the allowlist (true) or saved but inactive (false) after this change; absent when the change did not turn the range on or off.

    - `organization_id: optional string or null`

      Organization ID this activity is associated with

    - `organization_uuid: optional string or null`

      Organization UUID where the activity occurred. Null when the activity is not tied to an organization (for example, login and logout events or calls to the Compliance API).

    - `previous_ip_range: optional string or null`

      The IP range before this change; absent unless the range itself was changed.

  - `OrgIdpConnectionCreated object`

    An identity provider connection was added to the parent organization.

    - `type: optional "org_idp_connection_created"`

      default: org_idp_connection_created

    - `actor: APIActor or UserActor or UnauthenticatedUserActor or 9 more`

      - `APIActor object`

        - `type: optional "api_actor"`

          default: api_actor

        - `api_key_id: string`

        - `ip_address: string`

        - `user_agent: string`

      - `UserActor object`

        - `type: optional "user_actor"`

          default: user_actor

        - `email_address: string`

          format: email

        - `ip_address: string`

        - `user_agent: string`

        - `user_id: string`

      - `UnauthenticatedUserActor object`

        - `type: optional "unauthenticated_user_actor"`

          default: unauthenticated_user_actor

        - `ip_address: string`

        - `user_agent: string`

        - `unauthenticated_email_address: optional string or null`

          format: email

      - `AnthropicActor object`

        - `type: optional "anthropic_actor"`

          default: anthropic_actor

        - `email_address: optional string or null`

          format: email

      - `SystemActor object`

        Automated background processing performed by Anthropic systems, acting
        without a user or customer credential.

        - `type: optional "system_actor"`

          default: system_actor

        - `service: optional string or null`

          Name of the automated process that performed the action, when known.

      - `AgentActor object`

        An agent acting under its own identity rather than a user's.

        - `type: optional "agent_actor"`

          default: agent_actor

        - `agent_id: string`

          The agent's ID, such as "cagt_01HX...".

      - `AdminAPIKeyActor object`

        - `type: optional "admin_api_key_actor"`

          default: admin_api_key_actor

        - `admin_api_key_id: string`

        - `ip_address: string`

        - `user_agent: string`

      - `ServiceAccountActor object`

        - `type: optional "service_account_actor"`

          default: service_account_actor

        - `ip_address: string`

        - `service_account_id: string`

        - `user_agent: string`

      - `ScimDirectorySyncActor object`

        - `type: optional "scim_directory_sync_actor"`

          default: scim_directory_sync_actor

        - `directory_id: string`

        - `workos_event_id: string`

        - `idp_connection_type: optional string or null`

      - `FederatedIdentityActor object`

        A federated external workload authenticated via a verified OIDC token.

        Carries the verified issuer, subject, and audience claims from the
        presented JWT.

        - `type: optional "federated_identity_actor"`

          default: federated_identity_actor

        - `issuer: string`

        - `subject: string`

        - `audience: optional array of string`

        - `ip_address: optional string or null`

        - `user_agent: optional string or null`

      - `FederatedActor object`

        An external identity asserted by a trusted provider — a cloud-provider
        gateway or a customer-registered federation issuer — acting without an
        Anthropic-provisioned account or service account.

        - `type: optional "federated_actor"`

          default: federated_actor

        - `provider: Aws or Azure or Gcp or Oidc`

          - `Aws object`

            Asserting party: the AWS account the organization is bound to.

            - `type: optional "aws"`

              default: aws

            - `account_id: string`

            - `signed_principal: string`

              The AWS-signed ARN of the IAM principal that requested the token.

          - `Azure object`

            Asserting party: the Azure subscription the organization is bound to.

            - `type: optional "azure"`

              default: azure

            - `subscription_id: string`

          - `Gcp object`

            Asserting party: the GCP project the organization is bound to.

            - `type: optional "gcp"`

              default: gcp

            - `project_number: string`

          - `Oidc object`

            Asserting party: a customer-registered OIDC federation issuer.

            - `type: optional "oidc"`

              default: oidc

            - `issuer: optional string or null`

              The federation issuer's URL. Null when the presented credential failed verification.

        - `ip_address: optional string or null`

        - `subject: optional string or null`

          The provider's verified identifier for the caller; its form depends on the provider.

        - `user_agent: optional string or null`

      - `AttestedDeviceActor object`

        An attested mobile device authenticated via Apple App Attest.

        - `type: optional "attested_device_actor"`

          default: attested_device_actor

        - `external_client_id: string`

        - `kid_hash: string`

        - `ip_address: optional string or null`

        - `user_agent: optional string or null`

    - `display_name: string`

      The display name the administrator gave the connection.

    - `idp_connection_id: string`

      The identity provider connection that was created, e.g. "idpc_01Ab...".

    - `id: optional string`

      Unique identifier for the activity e.g. 'activity_abcd1234'

    - `created_at: optional string`

      When this activity occurred.

      format: date-time

    - `organization_id: optional string or null`

      Organization ID this activity is associated with

    - `organization_uuid: optional string or null`

      Organization UUID where the activity occurred. Null when the activity is not tied to an organization (for example, login and logout events or calls to the Compliance API).

  - `OrgIdpConnectionDeleted object`

    An identity provider connection was removed from the parent organization, along with the settings that referenced it.

    - `type: optional "org_idp_connection_deleted"`

      default: org_idp_connection_deleted

    - `actor: APIActor or UserActor or UnauthenticatedUserActor or 9 more`

      - `APIActor object`

        - `type: optional "api_actor"`

          default: api_actor

        - `api_key_id: string`

        - `ip_address: string`

        - `user_agent: string`

      - `UserActor object`

        - `type: optional "user_actor"`

          default: user_actor

        - `email_address: string`

          format: email

        - `ip_address: string`

        - `user_agent: string`

        - `user_id: string`

      - `UnauthenticatedUserActor object`

        - `type: optional "unauthenticated_user_actor"`

          default: unauthenticated_user_actor

        - `ip_address: string`

        - `user_agent: string`

        - `unauthenticated_email_address: optional string or null`

          format: email

      - `AnthropicActor object`

        - `type: optional "anthropic_actor"`

          default: anthropic_actor

        - `email_address: optional string or null`

          format: email

      - `SystemActor object`

        Automated background processing performed by Anthropic systems, acting
        without a user or customer credential.

        - `type: optional "system_actor"`

          default: system_actor

        - `service: optional string or null`

          Name of the automated process that performed the action, when known.

      - `AgentActor object`

        An agent acting under its own identity rather than a user's.

        - `type: optional "agent_actor"`

          default: agent_actor

        - `agent_id: string`

          The agent's ID, such as "cagt_01HX...".

      - `AdminAPIKeyActor object`

        - `type: optional "admin_api_key_actor"`

          default: admin_api_key_actor

        - `admin_api_key_id: string`

        - `ip_address: string`

        - `user_agent: string`

      - `ServiceAccountActor object`

        - `type: optional "service_account_actor"`

          default: service_account_actor

        - `ip_address: string`

        - `service_account_id: string`

        - `user_agent: string`

      - `ScimDirectorySyncActor object`

        - `type: optional "scim_directory_sync_actor"`

          default: scim_directory_sync_actor

        - `directory_id: string`

        - `workos_event_id: string`

        - `idp_connection_type: optional string or null`

      - `FederatedIdentityActor object`

        A federated external workload authenticated via a verified OIDC token.

        Carries the verified issuer, subject, and audience claims from the
        presented JWT.

        - `type: optional "federated_identity_actor"`

          default: federated_identity_actor

        - `issuer: string`

        - `subject: string`

        - `audience: optional array of string`

        - `ip_address: optional string or null`

        - `user_agent: optional string or null`

      - `FederatedActor object`

        An external identity asserted by a trusted provider — a cloud-provider
        gateway or a customer-registered federation issuer — acting without an
        Anthropic-provisioned account or service account.

        - `type: optional "federated_actor"`

          default: federated_actor

        - `provider: Aws or Azure or Gcp or Oidc`

          - `Aws object`

            Asserting party: the AWS account the organization is bound to.

            - `type: optional "aws"`

              default: aws

            - `account_id: string`

            - `signed_principal: string`

              The AWS-signed ARN of the IAM principal that requested the token.

          - `Azure object`

            Asserting party: the Azure subscription the organization is bound to.

            - `type: optional "azure"`

              default: azure

            - `subscription_id: string`

          - `Gcp object`

            Asserting party: the GCP project the organization is bound to.

            - `type: optional "gcp"`

              default: gcp

            - `project_number: string`

          - `Oidc object`

            Asserting party: a customer-registered OIDC federation issuer.

            - `type: optional "oidc"`

              default: oidc

            - `issuer: optional string or null`

              The federation issuer's URL. Null when the presented credential failed verification.

        - `ip_address: optional string or null`

        - `subject: optional string or null`

          The provider's verified identifier for the caller; its form depends on the provider.

        - `user_agent: optional string or null`

      - `AttestedDeviceActor object`

        An attested mobile device authenticated via Apple App Attest.

        - `type: optional "attested_device_actor"`

          default: attested_device_actor

        - `external_client_id: string`

        - `kid_hash: string`

        - `ip_address: optional string or null`

        - `user_agent: optional string or null`

    - `directory_removed: boolean`

      Whether a directory sync connection was removed with the connection.

    - `display_name: string`

      The connection's display name at the time of deletion.

    - `idp_connection_id: string`

      The identity provider connection that was deleted, e.g. "idpc_01Ab...".

    - `id: optional string`

      Unique identifier for the activity e.g. 'activity_abcd1234'

    - `created_at: optional string`

      When this activity occurred.

      format: date-time

    - `organization_id: optional string or null`

      Organization ID this activity is associated with

    - `organization_uuid: optional string or null`

      Organization UUID where the activity occurred. Null when the activity is not tied to an organization (for example, login and logout events or calls to the Compliance API).

    - `role_mappings_removed: optional array of object`

      Group-to-role mappings that were removed with the connection.

      - `idp_group_name: string`

        Name of the identity provider group the mapping matched.

      - `role: string`

        The role members of the group were given.

      - `organization_uuid: optional string or null`

        The UUID of the organization the mapping belonged to. Not set on events recorded before this field existed.

      - `organization_id: string`

        **Deprecated**

        The organization the mapping belonged to, e.g. "org_01Ab...". Deprecated: use organization_uuid instead.

    - `seat_tier_mappings_removed: optional array of object`

      Group-to-seat-tier mappings that were removed with the connection.

      - `idp_group_name: string`

        Name of the identity provider group the mapping matched.

      - `seat_tier: string`

        The seat tier members of the group were given.

      - `organization_uuid: optional string or null`

        The UUID of the organization the mapping belonged to. Not set on events recorded before this field existed.

      - `organization_id: string`

        **Deprecated**

        The organization the mapping belonged to, e.g. "org_01Ab...". Deprecated: use organization_uuid instead.

    - `unrouted_domains: optional array of string`

      Verified domains whose single sign-on was routed through this connection; they no longer route anywhere.

  - `OrgIdpConnectionUpdated object`

    An identity provider connection's settings were changed.

    - `type: optional "org_idp_connection_updated"`

      default: org_idp_connection_updated

    - `action: "renamed" or "shown_at_sign_in_changed" or "sso_restricted_to_scim_directory_members_changed" or "unspecified"`

      Which setting was changed.

      - `"renamed"`

      - `"shown_at_sign_in_changed"`

      - `"sso_restricted_to_scim_directory_members_changed"`

      - `"unspecified"`

    - `actor: APIActor or UserActor or UnauthenticatedUserActor or 9 more`

      - `APIActor object`

        - `type: optional "api_actor"`

          default: api_actor

        - `api_key_id: string`

        - `ip_address: string`

        - `user_agent: string`

      - `UserActor object`

        - `type: optional "user_actor"`

          default: user_actor

        - `email_address: string`

          format: email

        - `ip_address: string`

        - `user_agent: string`

        - `user_id: string`

      - `UnauthenticatedUserActor object`

        - `type: optional "unauthenticated_user_actor"`

          default: unauthenticated_user_actor

        - `ip_address: string`

        - `user_agent: string`

        - `unauthenticated_email_address: optional string or null`

          format: email

      - `AnthropicActor object`

        - `type: optional "anthropic_actor"`

          default: anthropic_actor

        - `email_address: optional string or null`

          format: email

      - `SystemActor object`

        Automated background processing performed by Anthropic systems, acting
        without a user or customer credential.

        - `type: optional "system_actor"`

          default: system_actor

        - `service: optional string or null`

          Name of the automated process that performed the action, when known.

      - `AgentActor object`

        An agent acting under its own identity rather than a user's.

        - `type: optional "agent_actor"`

          default: agent_actor

        - `agent_id: string`

          The agent's ID, such as "cagt_01HX...".

      - `AdminAPIKeyActor object`

        - `type: optional "admin_api_key_actor"`

          default: admin_api_key_actor

        - `admin_api_key_id: string`

        - `ip_address: string`

        - `user_agent: string`

      - `ServiceAccountActor object`

        - `type: optional "service_account_actor"`

          default: service_account_actor

        - `ip_address: string`

        - `service_account_id: string`

        - `user_agent: string`

      - `ScimDirectorySyncActor object`

        - `type: optional "scim_directory_sync_actor"`

          default: scim_directory_sync_actor

        - `directory_id: string`

        - `workos_event_id: string`

        - `idp_connection_type: optional string or null`

      - `FederatedIdentityActor object`

        A federated external workload authenticated via a verified OIDC token.

        Carries the verified issuer, subject, and audience claims from the
        presented JWT.

        - `type: optional "federated_identity_actor"`

          default: federated_identity_actor

        - `issuer: string`

        - `subject: string`

        - `audience: optional array of string`

        - `ip_address: optional string or null`

        - `user_agent: optional string or null`

      - `FederatedActor object`

        An external identity asserted by a trusted provider — a cloud-provider
        gateway or a customer-registered federation issuer — acting without an
        Anthropic-provisioned account or service account.

        - `type: optional "federated_actor"`

          default: federated_actor

        - `provider: Aws or Azure or Gcp or Oidc`

          - `Aws object`

            Asserting party: the AWS account the organization is bound to.

            - `type: optional "aws"`

              default: aws

            - `account_id: string`

            - `signed_principal: string`

              The AWS-signed ARN of the IAM principal that requested the token.

          - `Azure object`

            Asserting party: the Azure subscription the organization is bound to.

            - `type: optional "azure"`

              default: azure

            - `subscription_id: string`

          - `Gcp object`

            Asserting party: the GCP project the organization is bound to.

            - `type: optional "gcp"`

              default: gcp

            - `project_number: string`

          - `Oidc object`

            Asserting party: a customer-registered OIDC federation issuer.

            - `type: optional "oidc"`

              default: oidc

            - `issuer: optional string or null`

              The federation issuer's URL. Null when the presented credential failed verification.

        - `ip_address: optional string or null`

        - `subject: optional string or null`

          The provider's verified identifier for the caller; its form depends on the provider.

        - `user_agent: optional string or null`

      - `AttestedDeviceActor object`

        An attested mobile device authenticated via Apple App Attest.

        - `type: optional "attested_device_actor"`

          default: attested_device_actor

        - `external_client_id: string`

        - `kid_hash: string`

        - `ip_address: optional string or null`

        - `user_agent: optional string or null`

    - `display_name: string`

      The connection's display name after the change.

    - `idp_connection_id: string`

      The identity provider connection that was changed, e.g. "idpc_01Ab...".

    - `id: optional string`

      Unique identifier for the activity e.g. 'activity_abcd1234'

    - `created_at: optional string`

      When this activity occurred.

      format: date-time

    - `organization_id: optional string or null`

      Organization ID this activity is associated with

    - `organization_uuid: optional string or null`

      Organization UUID where the activity occurred. Null when the activity is not tied to an organization (for example, login and logout events or calls to the Compliance API).

    - `shown_at_sign_in: optional boolean or null`

      After the change, whether the sign-in page offers the connection. Set only when action is shown_at_sign_in_changed.

    - `sso_restricted_to_scim_directory_members: optional boolean or null`

      After the change, whether sign-in with the connection is limited to the people its SCIM directory lists as active, apart from primary owners and parent organization owners. Set only when action is sso_restricted_to_scim_directory_members_changed.

  - `OrgInviteLinkDisabled object`

    Organization invite link was disabled.

    - `type: optional "org_invite_link_disabled"`

      default: org_invite_link_disabled

    - `actor: APIActor or UserActor or UnauthenticatedUserActor or 9 more`

      - `APIActor object`

        - `type: optional "api_actor"`

          default: api_actor

        - `api_key_id: string`

        - `ip_address: string`

        - `user_agent: string`

      - `UserActor object`

        - `type: optional "user_actor"`

          default: user_actor

        - `email_address: string`

          format: email

        - `ip_address: string`

        - `user_agent: string`

        - `user_id: string`

      - `UnauthenticatedUserActor object`

        - `type: optional "unauthenticated_user_actor"`

          default: unauthenticated_user_actor

        - `ip_address: string`

        - `user_agent: string`

        - `unauthenticated_email_address: optional string or null`

          format: email

      - `AnthropicActor object`

        - `type: optional "anthropic_actor"`

          default: anthropic_actor

        - `email_address: optional string or null`

          format: email

      - `SystemActor object`

        Automated background processing performed by Anthropic systems, acting
        without a user or customer credential.

        - `type: optional "system_actor"`

          default: system_actor

        - `service: optional string or null`

          Name of the automated process that performed the action, when known.

      - `AgentActor object`

        An agent acting under its own identity rather than a user's.

        - `type: optional "agent_actor"`

          default: agent_actor

        - `agent_id: string`

          The agent's ID, such as "cagt_01HX...".

      - `AdminAPIKeyActor object`

        - `type: optional "admin_api_key_actor"`

          default: admin_api_key_actor

        - `admin_api_key_id: string`

        - `ip_address: string`

        - `user_agent: string`

      - `ServiceAccountActor object`

        - `type: optional "service_account_actor"`

          default: service_account_actor

        - `ip_address: string`

        - `service_account_id: string`

        - `user_agent: string`

      - `ScimDirectorySyncActor object`

        - `type: optional "scim_directory_sync_actor"`

          default: scim_directory_sync_actor

        - `directory_id: string`

        - `workos_event_id: string`

        - `idp_connection_type: optional string or null`

      - `FederatedIdentityActor object`

        A federated external workload authenticated via a verified OIDC token.

        Carries the verified issuer, subject, and audience claims from the
        presented JWT.

        - `type: optional "federated_identity_actor"`

          default: federated_identity_actor

        - `issuer: string`

        - `subject: string`

        - `audience: optional array of string`

        - `ip_address: optional string or null`

        - `user_agent: optional string or null`

      - `FederatedActor object`

        An external identity asserted by a trusted provider — a cloud-provider
        gateway or a customer-registered federation issuer — acting without an
        Anthropic-provisioned account or service account.

        - `type: optional "federated_actor"`

          default: federated_actor

        - `provider: Aws or Azure or Gcp or Oidc`

          - `Aws object`

            Asserting party: the AWS account the organization is bound to.

            - `type: optional "aws"`

              default: aws

            - `account_id: string`

            - `signed_principal: string`

              The AWS-signed ARN of the IAM principal that requested the token.

          - `Azure object`

            Asserting party: the Azure subscription the organization is bound to.

            - `type: optional "azure"`

              default: azure

            - `subscription_id: string`

          - `Gcp object`

            Asserting party: the GCP project the organization is bound to.

            - `type: optional "gcp"`

              default: gcp

            - `project_number: string`

          - `Oidc object`

            Asserting party: a customer-registered OIDC federation issuer.

            - `type: optional "oidc"`

              default: oidc

            - `issuer: optional string or null`

              The federation issuer's URL. Null when the presented credential failed verification.

        - `ip_address: optional string or null`

        - `subject: optional string or null`

          The provider's verified identifier for the caller; its form depends on the provider.

        - `user_agent: optional string or null`

      - `AttestedDeviceActor object`

        An attested mobile device authenticated via Apple App Attest.

        - `type: optional "attested_device_actor"`

          default: attested_device_actor

        - `external_client_id: string`

        - `kid_hash: string`

        - `ip_address: optional string or null`

        - `user_agent: optional string or null`

    - `id: optional string`

      Unique identifier for the activity e.g. 'activity_abcd1234'

    - `created_at: optional string`

      When this activity occurred.

      format: date-time

    - `organization_id: optional string or null`

      Organization ID this activity is associated with

    - `organization_uuid: optional string or null`

      Organization UUID where the activity occurred. Null when the activity is not tied to an organization (for example, login and logout events or calls to the Compliance API).

  - `OrgInviteLinkGenerated object`

    Organization invite link was generated.

    - `type: optional "org_invite_link_generated"`

      default: org_invite_link_generated

    - `actor: APIActor or UserActor or UnauthenticatedUserActor or 9 more`

      - `APIActor object`

        - `type: optional "api_actor"`

          default: api_actor

        - `api_key_id: string`

        - `ip_address: string`

        - `user_agent: string`

      - `UserActor object`

        - `type: optional "user_actor"`

          default: user_actor

        - `email_address: string`

          format: email

        - `ip_address: string`

        - `user_agent: string`

        - `user_id: string`

      - `UnauthenticatedUserActor object`

        - `type: optional "unauthenticated_user_actor"`

          default: unauthenticated_user_actor

        - `ip_address: string`

        - `user_agent: string`

        - `unauthenticated_email_address: optional string or null`

          format: email

      - `AnthropicActor object`

        - `type: optional "anthropic_actor"`

          default: anthropic_actor

        - `email_address: optional string or null`

          format: email

      - `SystemActor object`

        Automated background processing performed by Anthropic systems, acting
        without a user or customer credential.

        - `type: optional "system_actor"`

          default: system_actor

        - `service: optional string or null`

          Name of the automated process that performed the action, when known.

      - `AgentActor object`

        An agent acting under its own identity rather than a user's.

        - `type: optional "agent_actor"`

          default: agent_actor

        - `agent_id: string`

          The agent's ID, such as "cagt_01HX...".

      - `AdminAPIKeyActor object`

        - `type: optional "admin_api_key_actor"`

          default: admin_api_key_actor

        - `admin_api_key_id: string`

        - `ip_address: string`

        - `user_agent: string`

      - `ServiceAccountActor object`

        - `type: optional "service_account_actor"`

          default: service_account_actor

        - `ip_address: string`

        - `service_account_id: string`

        - `user_agent: string`

      - `ScimDirectorySyncActor object`

        - `type: optional "scim_directory_sync_actor"`

          default: scim_directory_sync_actor

        - `directory_id: string`

        - `workos_event_id: string`

        - `idp_connection_type: optional string or null`

      - `FederatedIdentityActor object`

        A federated external workload authenticated via a verified OIDC token.

        Carries the verified issuer, subject, and audience claims from the
        presented JWT.

        - `type: optional "federated_identity_actor"`

          default: federated_identity_actor

        - `issuer: string`

        - `subject: string`

        - `audience: optional array of string`

        - `ip_address: optional string or null`

        - `user_agent: optional string or null`

      - `FederatedActor object`

        An external identity asserted by a trusted provider — a cloud-provider
        gateway or a customer-registered federation issuer — acting without an
        Anthropic-provisioned account or service account.

        - `type: optional "federated_actor"`

          default: federated_actor

        - `provider: Aws or Azure or Gcp or Oidc`

          - `Aws object`

            Asserting party: the AWS account the organization is bound to.

            - `type: optional "aws"`

              default: aws

            - `account_id: string`

            - `signed_principal: string`

              The AWS-signed ARN of the IAM principal that requested the token.

          - `Azure object`

            Asserting party: the Azure subscription the organization is bound to.

            - `type: optional "azure"`

              default: azure

            - `subscription_id: string`

          - `Gcp object`

            Asserting party: the GCP project the organization is bound to.

            - `type: optional "gcp"`

              default: gcp

            - `project_number: string`

          - `Oidc object`

            Asserting party: a customer-registered OIDC federation issuer.

            - `type: optional "oidc"`

              default: oidc

            - `issuer: optional string or null`

              The federation issuer's URL. Null when the presented credential failed verification.

        - `ip_address: optional string or null`

        - `subject: optional string or null`

          The provider's verified identifier for the caller; its form depends on the provider.

        - `user_agent: optional string or null`

      - `AttestedDeviceActor object`

        An attested mobile device authenticated via Apple App Attest.

        - `type: optional "attested_device_actor"`

          default: attested_device_actor

        - `external_client_id: string`

        - `kid_hash: string`

        - `ip_address: optional string or null`

        - `user_agent: optional string or null`

    - `id: optional string`

      Unique identifier for the activity e.g. 'activity_abcd1234'

    - `created_at: optional string`

      When this activity occurred.

      format: date-time

    - `organization_id: optional string or null`

      Organization ID this activity is associated with

    - `organization_uuid: optional string or null`

      Organization UUID where the activity occurred. Null when the activity is not tied to an organization (for example, login and logout events or calls to the Compliance API).

  - `OrgInviteLinkRegenerated object`

    Organization invite link was regenerated (previous link invalidated).

    - `type: optional "org_invite_link_regenerated"`

      default: org_invite_link_regenerated

    - `actor: APIActor or UserActor or UnauthenticatedUserActor or 9 more`

      - `APIActor object`

        - `type: optional "api_actor"`

          default: api_actor

        - `api_key_id: string`

        - `ip_address: string`

        - `user_agent: string`

      - `UserActor object`

        - `type: optional "user_actor"`

          default: user_actor

        - `email_address: string`

          format: email

        - `ip_address: string`

        - `user_agent: string`

        - `user_id: string`

      - `UnauthenticatedUserActor object`

        - `type: optional "unauthenticated_user_actor"`

          default: unauthenticated_user_actor

        - `ip_address: string`

        - `user_agent: string`

        - `unauthenticated_email_address: optional string or null`

          format: email

      - `AnthropicActor object`

        - `type: optional "anthropic_actor"`

          default: anthropic_actor

        - `email_address: optional string or null`

          format: email

      - `SystemActor object`

        Automated background processing performed by Anthropic systems, acting
        without a user or customer credential.

        - `type: optional "system_actor"`

          default: system_actor

        - `service: optional string or null`

          Name of the automated process that performed the action, when known.

      - `AgentActor object`

        An agent acting under its own identity rather than a user's.

        - `type: optional "agent_actor"`

          default: agent_actor

        - `agent_id: string`

          The agent's ID, such as "cagt_01HX...".

      - `AdminAPIKeyActor object`

        - `type: optional "admin_api_key_actor"`

          default: admin_api_key_actor

        - `admin_api_key_id: string`

        - `ip_address: string`

        - `user_agent: string`

      - `ServiceAccountActor object`

        - `type: optional "service_account_actor"`

          default: service_account_actor

        - `ip_address: string`

        - `service_account_id: string`

        - `user_agent: string`

      - `ScimDirectorySyncActor object`

        - `type: optional "scim_directory_sync_actor"`

          default: scim_directory_sync_actor

        - `directory_id: string`

        - `workos_event_id: string`

        - `idp_connection_type: optional string or null`

      - `FederatedIdentityActor object`

        A federated external workload authenticated via a verified OIDC token.

        Carries the verified issuer, subject, and audience claims from the
        presented JWT.

        - `type: optional "federated_identity_actor"`

          default: federated_identity_actor

        - `issuer: string`

        - `subject: string`

        - `audience: optional array of string`

        - `ip_address: optional string or null`

        - `user_agent: optional string or null`

      - `FederatedActor object`

        An external identity asserted by a trusted provider — a cloud-provider
        gateway or a customer-registered federation issuer — acting without an
        Anthropic-provisioned account or service account.

        - `type: optional "federated_actor"`

          default: federated_actor

        - `provider: Aws or Azure or Gcp or Oidc`

          - `Aws object`

            Asserting party: the AWS account the organization is bound to.

            - `type: optional "aws"`

              default: aws

            - `account_id: string`

            - `signed_principal: string`

              The AWS-signed ARN of the IAM principal that requested the token.

          - `Azure object`

            Asserting party: the Azure subscription the organization is bound to.

            - `type: optional "azure"`

              default: azure

            - `subscription_id: string`

          - `Gcp object`

            Asserting party: the GCP project the organization is bound to.

            - `type: optional "gcp"`

              default: gcp

            - `project_number: string`

          - `Oidc object`

            Asserting party: a customer-registered OIDC federation issuer.

            - `type: optional "oidc"`

              default: oidc

            - `issuer: optional string or null`

              The federation issuer's URL. Null when the presented credential failed verification.

        - `ip_address: optional string or null`

        - `subject: optional string or null`

          The provider's verified identifier for the caller; its form depends on the provider.

        - `user_agent: optional string or null`

      - `AttestedDeviceActor object`

        An attested mobile device authenticated via Apple App Attest.

        - `type: optional "attested_device_actor"`

          default: attested_device_actor

        - `external_client_id: string`

        - `kid_hash: string`

        - `ip_address: optional string or null`

        - `user_agent: optional string or null`

    - `id: optional string`

      Unique identifier for the activity e.g. 'activity_abcd1234'

    - `created_at: optional string`

      When this activity occurred.

      format: date-time

    - `organization_id: optional string or null`

      Organization ID this activity is associated with

    - `organization_uuid: optional string or null`

      Organization UUID where the activity occurred. Null when the activity is not tied to an organization (for example, login and logout events or calls to the Compliance API).

  - `OrgInviteViewed object`

    An organization invite was viewed.

    - `type: optional "org_invite_viewed"`

      default: org_invite_viewed

    - `actor: APIActor or UserActor or UnauthenticatedUserActor or 9 more`

      - `APIActor object`

        - `type: optional "api_actor"`

          default: api_actor

        - `api_key_id: string`

        - `ip_address: string`

        - `user_agent: string`

      - `UserActor object`

        - `type: optional "user_actor"`

          default: user_actor

        - `email_address: string`

          format: email

        - `ip_address: string`

        - `user_agent: string`

        - `user_id: string`

      - `UnauthenticatedUserActor object`

        - `type: optional "unauthenticated_user_actor"`

          default: unauthenticated_user_actor

        - `ip_address: string`

        - `user_agent: string`

        - `unauthenticated_email_address: optional string or null`

          format: email

      - `AnthropicActor object`

        - `type: optional "anthropic_actor"`

          default: anthropic_actor

        - `email_address: optional string or null`

          format: email

      - `SystemActor object`

        Automated background processing performed by Anthropic systems, acting
        without a user or customer credential.

        - `type: optional "system_actor"`

          default: system_actor

        - `service: optional string or null`

          Name of the automated process that performed the action, when known.

      - `AgentActor object`

        An agent acting under its own identity rather than a user's.

        - `type: optional "agent_actor"`

          default: agent_actor

        - `agent_id: string`

          The agent's ID, such as "cagt_01HX...".

      - `AdminAPIKeyActor object`

        - `type: optional "admin_api_key_actor"`

          default: admin_api_key_actor

        - `admin_api_key_id: string`

        - `ip_address: string`

        - `user_agent: string`

      - `ServiceAccountActor object`

        - `type: optional "service_account_actor"`

          default: service_account_actor

        - `ip_address: string`

        - `service_account_id: string`

        - `user_agent: string`

      - `ScimDirectorySyncActor object`

        - `type: optional "scim_directory_sync_actor"`

          default: scim_directory_sync_actor

        - `directory_id: string`

        - `workos_event_id: string`

        - `idp_connection_type: optional string or null`

      - `FederatedIdentityActor object`

        A federated external workload authenticated via a verified OIDC token.

        Carries the verified issuer, subject, and audience claims from the
        presented JWT.

        - `type: optional "federated_identity_actor"`

          default: federated_identity_actor

        - `issuer: string`

        - `subject: string`

        - `audience: optional array of string`

        - `ip_address: optional string or null`

        - `user_agent: optional string or null`

      - `FederatedActor object`

        An external identity asserted by a trusted provider — a cloud-provider
        gateway or a customer-registered federation issuer — acting without an
        Anthropic-provisioned account or service account.

        - `type: optional "federated_actor"`

          default: federated_actor

        - `provider: Aws or Azure or Gcp or Oidc`

          - `Aws object`

            Asserting party: the AWS account the organization is bound to.

            - `type: optional "aws"`

              default: aws

            - `account_id: string`

            - `signed_principal: string`

              The AWS-signed ARN of the IAM principal that requested the token.

          - `Azure object`

            Asserting party: the Azure subscription the organization is bound to.

            - `type: optional "azure"`

              default: azure

            - `subscription_id: string`

          - `Gcp object`

            Asserting party: the GCP project the organization is bound to.

            - `type: optional "gcp"`

              default: gcp

            - `project_number: string`

          - `Oidc object`

            Asserting party: a customer-registered OIDC federation issuer.

            - `type: optional "oidc"`

              default: oidc

            - `issuer: optional string or null`

              The federation issuer's URL. Null when the presented credential failed verification.

        - `ip_address: optional string or null`

        - `subject: optional string or null`

          The provider's verified identifier for the caller; its form depends on the provider.

        - `user_agent: optional string or null`

      - `AttestedDeviceActor object`

        An attested mobile device authenticated via Apple App Attest.

        - `type: optional "attested_device_actor"`

          default: attested_device_actor

        - `external_client_id: string`

        - `kid_hash: string`

        - `ip_address: optional string or null`

        - `user_agent: optional string or null`

    - `invite_id: string`

      Tagged ID of the viewed invite

    - `id: optional string`

      Unique identifier for the activity e.g. 'activity_abcd1234'

    - `created_at: optional string`

      When this activity occurred.

      format: date-time

    - `organization_id: optional string or null`

      Organization ID this activity is associated with

    - `organization_uuid: optional string or null`

      Organization UUID where the activity occurred. Null when the activity is not tied to an organization (for example, login and logout events or calls to the Compliance API).

  - `OrgInvitesListed object`

    Organization invites were listed.

    - `type: optional "org_invites_listed"`

      default: org_invites_listed

    - `actor: APIActor or UserActor or UnauthenticatedUserActor or 9 more`

      - `APIActor object`

        - `type: optional "api_actor"`

          default: api_actor

        - `api_key_id: string`

        - `ip_address: string`

        - `user_agent: string`

      - `UserActor object`

        - `type: optional "user_actor"`

          default: user_actor

        - `email_address: string`

          format: email

        - `ip_address: string`

        - `user_agent: string`

        - `user_id: string`

      - `UnauthenticatedUserActor object`

        - `type: optional "unauthenticated_user_actor"`

          default: unauthenticated_user_actor

        - `ip_address: string`

        - `user_agent: string`

        - `unauthenticated_email_address: optional string or null`

          format: email

      - `AnthropicActor object`

        - `type: optional "anthropic_actor"`

          default: anthropic_actor

        - `email_address: optional string or null`

          format: email

      - `SystemActor object`

        Automated background processing performed by Anthropic systems, acting
        without a user or customer credential.

        - `type: optional "system_actor"`

          default: system_actor

        - `service: optional string or null`

          Name of the automated process that performed the action, when known.

      - `AgentActor object`

        An agent acting under its own identity rather than a user's.

        - `type: optional "agent_actor"`

          default: agent_actor

        - `agent_id: string`

          The agent's ID, such as "cagt_01HX...".

      - `AdminAPIKeyActor object`

        - `type: optional "admin_api_key_actor"`

          default: admin_api_key_actor

        - `admin_api_key_id: string`

        - `ip_address: string`

        - `user_agent: string`

      - `ServiceAccountActor object`

        - `type: optional "service_account_actor"`

          default: service_account_actor

        - `ip_address: string`

        - `service_account_id: string`

        - `user_agent: string`

      - `ScimDirectorySyncActor object`

        - `type: optional "scim_directory_sync_actor"`

          default: scim_directory_sync_actor

        - `directory_id: string`

        - `workos_event_id: string`

        - `idp_connection_type: optional string or null`

      - `FederatedIdentityActor object`

        A federated external workload authenticated via a verified OIDC token.

        Carries the verified issuer, subject, and audience claims from the
        presented JWT.

        - `type: optional "federated_identity_actor"`

          default: federated_identity_actor

        - `issuer: string`

        - `subject: string`

        - `audience: optional array of string`

        - `ip_address: optional string or null`

        - `user_agent: optional string or null`

      - `FederatedActor object`

        An external identity asserted by a trusted provider — a cloud-provider
        gateway or a customer-registered federation issuer — acting without an
        Anthropic-provisioned account or service account.

        - `type: optional "federated_actor"`

          default: federated_actor

        - `provider: Aws or Azure or Gcp or Oidc`

          - `Aws object`

            Asserting party: the AWS account the organization is bound to.

            - `type: optional "aws"`

              default: aws

            - `account_id: string`

            - `signed_principal: string`

              The AWS-signed ARN of the IAM principal that requested the token.

          - `Azure object`

            Asserting party: the Azure subscription the organization is bound to.

            - `type: optional "azure"`

              default: azure

            - `subscription_id: string`

          - `Gcp object`

            Asserting party: the GCP project the organization is bound to.

            - `type: optional "gcp"`

              default: gcp

            - `project_number: string`

          - `Oidc object`

            Asserting party: a customer-registered OIDC federation issuer.

            - `type: optional "oidc"`

              default: oidc

            - `issuer: optional string or null`

              The federation issuer's URL. Null when the presented credential failed verification.

        - `ip_address: optional string or null`

        - `subject: optional string or null`

          The provider's verified identifier for the caller; its form depends on the provider.

        - `user_agent: optional string or null`

      - `AttestedDeviceActor object`

        An attested mobile device authenticated via Apple App Attest.

        - `type: optional "attested_device_actor"`

          default: attested_device_actor

        - `external_client_id: string`

        - `kid_hash: string`

        - `ip_address: optional string or null`

        - `user_agent: optional string or null`

    - `id: optional string`

      Unique identifier for the activity e.g. 'activity_abcd1234'

    - `created_at: optional string`

      When this activity occurred.

      format: date-time

    - `organization_id: optional string or null`

      Organization ID this activity is associated with

    - `organization_uuid: optional string or null`

      Organization UUID where the activity occurred. Null when the activity is not tied to an organization (for example, login and logout events or calls to the Compliance API).

  - `OrgJoinProposalDecided object`

    Approve or reject decision on a parent-org join proposal.

    - `type: optional "org_join_proposal_decided"`

      default: org_join_proposal_decided

    - `actor: APIActor or UserActor or UnauthenticatedUserActor or 9 more`

      - `APIActor object`

        - `type: optional "api_actor"`

          default: api_actor

        - `api_key_id: string`

        - `ip_address: string`

        - `user_agent: string`

      - `UserActor object`

        - `type: optional "user_actor"`

          default: user_actor

        - `email_address: string`

          format: email

        - `ip_address: string`

        - `user_agent: string`

        - `user_id: string`

      - `UnauthenticatedUserActor object`

        - `type: optional "unauthenticated_user_actor"`

          default: unauthenticated_user_actor

        - `ip_address: string`

        - `user_agent: string`

        - `unauthenticated_email_address: optional string or null`

          format: email

      - `AnthropicActor object`

        - `type: optional "anthropic_actor"`

          default: anthropic_actor

        - `email_address: optional string or null`

          format: email

      - `SystemActor object`

        Automated background processing performed by Anthropic systems, acting
        without a user or customer credential.

        - `type: optional "system_actor"`

          default: system_actor

        - `service: optional string or null`

          Name of the automated process that performed the action, when known.

      - `AgentActor object`

        An agent acting under its own identity rather than a user's.

        - `type: optional "agent_actor"`

          default: agent_actor

        - `agent_id: string`

          The agent's ID, such as "cagt_01HX...".

      - `AdminAPIKeyActor object`

        - `type: optional "admin_api_key_actor"`

          default: admin_api_key_actor

        - `admin_api_key_id: string`

        - `ip_address: string`

        - `user_agent: string`

      - `ServiceAccountActor object`

        - `type: optional "service_account_actor"`

          default: service_account_actor

        - `ip_address: string`

        - `service_account_id: string`

        - `user_agent: string`

      - `ScimDirectorySyncActor object`

        - `type: optional "scim_directory_sync_actor"`

          default: scim_directory_sync_actor

        - `directory_id: string`

        - `workos_event_id: string`

        - `idp_connection_type: optional string or null`

      - `FederatedIdentityActor object`

        A federated external workload authenticated via a verified OIDC token.

        Carries the verified issuer, subject, and audience claims from the
        presented JWT.

        - `type: optional "federated_identity_actor"`

          default: federated_identity_actor

        - `issuer: string`

        - `subject: string`

        - `audience: optional array of string`

        - `ip_address: optional string or null`

        - `user_agent: optional string or null`

      - `FederatedActor object`

        An external identity asserted by a trusted provider — a cloud-provider
        gateway or a customer-registered federation issuer — acting without an
        Anthropic-provisioned account or service account.

        - `type: optional "federated_actor"`

          default: federated_actor

        - `provider: Aws or Azure or Gcp or Oidc`

          - `Aws object`

            Asserting party: the AWS account the organization is bound to.

            - `type: optional "aws"`

              default: aws

            - `account_id: string`

            - `signed_principal: string`

              The AWS-signed ARN of the IAM principal that requested the token.

          - `Azure object`

            Asserting party: the Azure subscription the organization is bound to.

            - `type: optional "azure"`

              default: azure

            - `subscription_id: string`

          - `Gcp object`

            Asserting party: the GCP project the organization is bound to.

            - `type: optional "gcp"`

              default: gcp

            - `project_number: string`

          - `Oidc object`

            Asserting party: a customer-registered OIDC federation issuer.

            - `type: optional "oidc"`

              default: oidc

            - `issuer: optional string or null`

              The federation issuer's URL. Null when the presented credential failed verification.

        - `ip_address: optional string or null`

        - `subject: optional string or null`

          The provider's verified identifier for the caller; its form depends on the provider.

        - `user_agent: optional string or null`

      - `AttestedDeviceActor object`

        An attested mobile device authenticated via Apple App Attest.

        - `type: optional "attested_device_actor"`

          default: attested_device_actor

        - `external_client_id: string`

        - `kid_hash: string`

        - `ip_address: optional string or null`

        - `user_agent: optional string or null`

    - `approved: boolean`

    - `id: optional string`

      Unique identifier for the activity e.g. 'activity_abcd1234'

    - `created_at: optional string`

      When this activity occurred.

      format: date-time

    - `incoming_organization_uuid: optional string or null`

      The UUID of the organization proposed to join the parent organization. Not set on events recorded before this field existed.

    - `organization_id: optional string or null`

      Organization ID this activity is associated with

    - `organization_uuid: optional string or null`

      Organization UUID where the activity occurred. Null when the activity is not tied to an organization (for example, login and logout events or calls to the Compliance API).

    - `incoming_organization_id: optional string or null`

      **Deprecated**

      The organization proposed to join the parent organization, e.g. "org_01HX...". Not set on events recorded before this field existed. Deprecated: use incoming_organization_uuid instead.

  - `OrgJoinRequestApproved object`

    Admin approved a join request.

    - `type: optional "org_join_request_approved"`

      default: org_join_request_approved

    - `actor: APIActor or UserActor or UnauthenticatedUserActor or 9 more`

      - `APIActor object`

        - `type: optional "api_actor"`

          default: api_actor

        - `api_key_id: string`

        - `ip_address: string`

        - `user_agent: string`

      - `UserActor object`

        - `type: optional "user_actor"`

          default: user_actor

        - `email_address: string`

          format: email

        - `ip_address: string`

        - `user_agent: string`

        - `user_id: string`

      - `UnauthenticatedUserActor object`

        - `type: optional "unauthenticated_user_actor"`

          default: unauthenticated_user_actor

        - `ip_address: string`

        - `user_agent: string`

        - `unauthenticated_email_address: optional string or null`

          format: email

      - `AnthropicActor object`

        - `type: optional "anthropic_actor"`

          default: anthropic_actor

        - `email_address: optional string or null`

          format: email

      - `SystemActor object`

        Automated background processing performed by Anthropic systems, acting
        without a user or customer credential.

        - `type: optional "system_actor"`

          default: system_actor

        - `service: optional string or null`

          Name of the automated process that performed the action, when known.

      - `AgentActor object`

        An agent acting under its own identity rather than a user's.

        - `type: optional "agent_actor"`

          default: agent_actor

        - `agent_id: string`

          The agent's ID, such as "cagt_01HX...".

      - `AdminAPIKeyActor object`

        - `type: optional "admin_api_key_actor"`

          default: admin_api_key_actor

        - `admin_api_key_id: string`

        - `ip_address: string`

        - `user_agent: string`

      - `ServiceAccountActor object`

        - `type: optional "service_account_actor"`

          default: service_account_actor

        - `ip_address: string`

        - `service_account_id: string`

        - `user_agent: string`

      - `ScimDirectorySyncActor object`

        - `type: optional "scim_directory_sync_actor"`

          default: scim_directory_sync_actor

        - `directory_id: string`

        - `workos_event_id: string`

        - `idp_connection_type: optional string or null`

      - `FederatedIdentityActor object`

        A federated external workload authenticated via a verified OIDC token.

        Carries the verified issuer, subject, and audience claims from the
        presented JWT.

        - `type: optional "federated_identity_actor"`

          default: federated_identity_actor

        - `issuer: string`

        - `subject: string`

        - `audience: optional array of string`

        - `ip_address: optional string or null`

        - `user_agent: optional string or null`

      - `FederatedActor object`

        An external identity asserted by a trusted provider — a cloud-provider
        gateway or a customer-registered federation issuer — acting without an
        Anthropic-provisioned account or service account.

        - `type: optional "federated_actor"`

          default: federated_actor

        - `provider: Aws or Azure or Gcp or Oidc`

          - `Aws object`

            Asserting party: the AWS account the organization is bound to.

            - `type: optional "aws"`

              default: aws

            - `account_id: string`

            - `signed_principal: string`

              The AWS-signed ARN of the IAM principal that requested the token.

          - `Azure object`

            Asserting party: the Azure subscription the organization is bound to.

            - `type: optional "azure"`

              default: azure

            - `subscription_id: string`

          - `Gcp object`

            Asserting party: the GCP project the organization is bound to.

            - `type: optional "gcp"`

              default: gcp

            - `project_number: string`

          - `Oidc object`

            Asserting party: a customer-registered OIDC federation issuer.

            - `type: optional "oidc"`

              default: oidc

            - `issuer: optional string or null`

              The federation issuer's URL. Null when the presented credential failed verification.

        - `ip_address: optional string or null`

        - `subject: optional string or null`

          The provider's verified identifier for the caller; its form depends on the provider.

        - `user_agent: optional string or null`

      - `AttestedDeviceActor object`

        An attested mobile device authenticated via Apple App Attest.

        - `type: optional "attested_device_actor"`

          default: attested_device_actor

        - `external_client_id: string`

        - `kid_hash: string`

        - `ip_address: optional string or null`

        - `user_agent: optional string or null`

    - `id: optional string`

      Unique identifier for the activity e.g. 'activity_abcd1234'

    - `created_at: optional string`

      When this activity occurred.

      format: date-time

    - `organization_id: optional string or null`

      Organization ID this activity is associated with

    - `organization_uuid: optional string or null`

      Organization UUID where the activity occurred. Null when the activity is not tied to an organization (for example, login and logout events or calls to the Compliance API).

  - `OrgJoinRequestCreated object`

    User requested to join an organization.

    - `type: optional "org_join_request_created"`

      default: org_join_request_created

    - `actor: APIActor or UserActor or UnauthenticatedUserActor or 9 more`

      - `APIActor object`

        - `type: optional "api_actor"`

          default: api_actor

        - `api_key_id: string`

        - `ip_address: string`

        - `user_agent: string`

      - `UserActor object`

        - `type: optional "user_actor"`

          default: user_actor

        - `email_address: string`

          format: email

        - `ip_address: string`

        - `user_agent: string`

        - `user_id: string`

      - `UnauthenticatedUserActor object`

        - `type: optional "unauthenticated_user_actor"`

          default: unauthenticated_user_actor

        - `ip_address: string`

        - `user_agent: string`

        - `unauthenticated_email_address: optional string or null`

          format: email

      - `AnthropicActor object`

        - `type: optional "anthropic_actor"`

          default: anthropic_actor

        - `email_address: optional string or null`

          format: email

      - `SystemActor object`

        Automated background processing performed by Anthropic systems, acting
        without a user or customer credential.

        - `type: optional "system_actor"`

          default: system_actor

        - `service: optional string or null`

          Name of the automated process that performed the action, when known.

      - `AgentActor object`

        An agent acting under its own identity rather than a user's.

        - `type: optional "agent_actor"`

          default: agent_actor

        - `agent_id: string`

          The agent's ID, such as "cagt_01HX...".

      - `AdminAPIKeyActor object`

        - `type: optional "admin_api_key_actor"`

          default: admin_api_key_actor

        - `admin_api_key_id: string`

        - `ip_address: string`

        - `user_agent: string`

      - `ServiceAccountActor object`

        - `type: optional "service_account_actor"`

          default: service_account_actor

        - `ip_address: string`

        - `service_account_id: string`

        - `user_agent: string`

      - `ScimDirectorySyncActor object`

        - `type: optional "scim_directory_sync_actor"`

          default: scim_directory_sync_actor

        - `directory_id: string`

        - `workos_event_id: string`

        - `idp_connection_type: optional string or null`

      - `FederatedIdentityActor object`

        A federated external workload authenticated via a verified OIDC token.

        Carries the verified issuer, subject, and audience claims from the
        presented JWT.

        - `type: optional "federated_identity_actor"`

          default: federated_identity_actor

        - `issuer: string`

        - `subject: string`

        - `audience: optional array of string`

        - `ip_address: optional string or null`

        - `user_agent: optional string or null`

      - `FederatedActor object`

        An external identity asserted by a trusted provider — a cloud-provider
        gateway or a customer-registered federation issuer — acting without an
        Anthropic-provisioned account or service account.

        - `type: optional "federated_actor"`

          default: federated_actor

        - `provider: Aws or Azure or Gcp or Oidc`

          - `Aws object`

            Asserting party: the AWS account the organization is bound to.

            - `type: optional "aws"`

              default: aws

            - `account_id: string`

            - `signed_principal: string`

              The AWS-signed ARN of the IAM principal that requested the token.

          - `Azure object`

            Asserting party: the Azure subscription the organization is bound to.

            - `type: optional "azure"`

              default: azure

            - `subscription_id: string`

          - `Gcp object`

            Asserting party: the GCP project the organization is bound to.

            - `type: optional "gcp"`

              default: gcp

            - `project_number: string`

          - `Oidc object`

            Asserting party: a customer-registered OIDC federation issuer.

            - `type: optional "oidc"`

              default: oidc

            - `issuer: optional string or null`

              The federation issuer's URL. Null when the presented credential failed verification.

        - `ip_address: optional string or null`

        - `subject: optional string or null`

          The provider's verified identifier for the caller; its form depends on the provider.

        - `user_agent: optional string or null`

      - `AttestedDeviceActor object`

        An attested mobile device authenticated via Apple App Attest.

        - `type: optional "attested_device_actor"`

          default: attested_device_actor

        - `external_client_id: string`

        - `kid_hash: string`

        - `ip_address: optional string or null`

        - `user_agent: optional string or null`

    - `id: optional string`

      Unique identifier for the activity e.g. 'activity_abcd1234'

    - `created_at: optional string`

      When this activity occurred.

      format: date-time

    - `organization_id: optional string or null`

      Organization ID this activity is associated with

    - `organization_uuid: optional string or null`

      Organization UUID where the activity occurred. Null when the activity is not tied to an organization (for example, login and logout events or calls to the Compliance API).

  - `OrgJoinRequestDismissed object`

    Admin dismissed a join request.

    - `type: optional "org_join_request_dismissed"`

      default: org_join_request_dismissed

    - `actor: APIActor or UserActor or UnauthenticatedUserActor or 9 more`

      - `APIActor object`

        - `type: optional "api_actor"`

          default: api_actor

        - `api_key_id: string`

        - `ip_address: string`

        - `user_agent: string`

      - `UserActor object`

        - `type: optional "user_actor"`

          default: user_actor

        - `email_address: string`

          format: email

        - `ip_address: string`

        - `user_agent: string`

        - `user_id: string`

      - `UnauthenticatedUserActor object`

        - `type: optional "unauthenticated_user_actor"`

          default: unauthenticated_user_actor

        - `ip_address: string`

        - `user_agent: string`

        - `unauthenticated_email_address: optional string or null`

          format: email

      - `AnthropicActor object`

        - `type: optional "anthropic_actor"`

          default: anthropic_actor

        - `email_address: optional string or null`

          format: email

      - `SystemActor object`

        Automated background processing performed by Anthropic systems, acting
        without a user or customer credential.

        - `type: optional "system_actor"`

          default: system_actor

        - `service: optional string or null`

          Name of the automated process that performed the action, when known.

      - `AgentActor object`

        An agent acting under its own identity rather than a user's.

        - `type: optional "agent_actor"`

          default: agent_actor

        - `agent_id: string`

          The agent's ID, such as "cagt_01HX...".

      - `AdminAPIKeyActor object`

        - `type: optional "admin_api_key_actor"`

          default: admin_api_key_actor

        - `admin_api_key_id: string`

        - `ip_address: string`

        - `user_agent: string`

      - `ServiceAccountActor object`

        - `type: optional "service_account_actor"`

          default: service_account_actor

        - `ip_address: string`

        - `service_account_id: string`

        - `user_agent: string`

      - `ScimDirectorySyncActor object`

        - `type: optional "scim_directory_sync_actor"`

          default: scim_directory_sync_actor

        - `directory_id: string`

        - `workos_event_id: string`

        - `idp_connection_type: optional string or null`

      - `FederatedIdentityActor object`

        A federated external workload authenticated via a verified OIDC token.

        Carries the verified issuer, subject, and audience claims from the
        presented JWT.

        - `type: optional "federated_identity_actor"`

          default: federated_identity_actor

        - `issuer: string`

        - `subject: string`

        - `audience: optional array of string`

        - `ip_address: optional string or null`

        - `user_agent: optional string or null`

      - `FederatedActor object`

        An external identity asserted by a trusted provider — a cloud-provider
        gateway or a customer-registered federation issuer — acting without an
        Anthropic-provisioned account or service account.

        - `type: optional "federated_actor"`

          default: federated_actor

        - `provider: Aws or Azure or Gcp or Oidc`

          - `Aws object`

            Asserting party: the AWS account the organization is bound to.

            - `type: optional "aws"`

              default: aws

            - `account_id: string`

            - `signed_principal: string`

              The AWS-signed ARN of the IAM principal that requested the token.

          - `Azure object`

            Asserting party: the Azure subscription the organization is bound to.

            - `type: optional "azure"`

              default: azure

            - `subscription_id: string`

          - `Gcp object`

            Asserting party: the GCP project the organization is bound to.

            - `type: optional "gcp"`

              default: gcp

            - `project_number: string`

          - `Oidc object`

            Asserting party: a customer-registered OIDC federation issuer.

            - `type: optional "oidc"`

              default: oidc

            - `issuer: optional string or null`

              The federation issuer's URL. Null when the presented credential failed verification.

        - `ip_address: optional string or null`

        - `subject: optional string or null`

          The provider's verified identifier for the caller; its form depends on the provider.

        - `user_agent: optional string or null`

      - `AttestedDeviceActor object`

        An attested mobile device authenticated via Apple App Attest.

        - `type: optional "attested_device_actor"`

          default: attested_device_actor

        - `external_client_id: string`

        - `kid_hash: string`

        - `ip_address: optional string or null`

        - `user_agent: optional string or null`

    - `id: optional string`

      Unique identifier for the activity e.g. 'activity_abcd1234'

    - `created_at: optional string`

      When this activity occurred.

      format: date-time

    - `organization_id: optional string or null`

      Organization ID this activity is associated with

    - `organization_uuid: optional string or null`

      Organization UUID where the activity occurred. Null when the activity is not tied to an organization (for example, login and logout events or calls to the Compliance API).

  - `OrgJoinRequestInstantApproved object`

    Join request was instantly approved.

    - `type: optional "org_join_request_instant_approved"`

      default: org_join_request_instant_approved

    - `actor: APIActor or UserActor or UnauthenticatedUserActor or 9 more`

      - `APIActor object`

        - `type: optional "api_actor"`

          default: api_actor

        - `api_key_id: string`

        - `ip_address: string`

        - `user_agent: string`

      - `UserActor object`

        - `type: optional "user_actor"`

          default: user_actor

        - `email_address: string`

          format: email

        - `ip_address: string`

        - `user_agent: string`

        - `user_id: string`

      - `UnauthenticatedUserActor object`

        - `type: optional "unauthenticated_user_actor"`

          default: unauthenticated_user_actor

        - `ip_address: string`

        - `user_agent: string`

        - `unauthenticated_email_address: optional string or null`

          format: email

      - `AnthropicActor object`

        - `type: optional "anthropic_actor"`

          default: anthropic_actor

        - `email_address: optional string or null`

          format: email

      - `SystemActor object`

        Automated background processing performed by Anthropic systems, acting
        without a user or customer credential.

        - `type: optional "system_actor"`

          default: system_actor

        - `service: optional string or null`

          Name of the automated process that performed the action, when known.

      - `AgentActor object`

        An agent acting under its own identity rather than a user's.

        - `type: optional "agent_actor"`

          default: agent_actor

        - `agent_id: string`

          The agent's ID, such as "cagt_01HX...".

      - `AdminAPIKeyActor object`

        - `type: optional "admin_api_key_actor"`

          default: admin_api_key_actor

        - `admin_api_key_id: string`

        - `ip_address: string`

        - `user_agent: string`

      - `ServiceAccountActor object`

        - `type: optional "service_account_actor"`

          default: service_account_actor

        - `ip_address: string`

        - `service_account_id: string`

        - `user_agent: string`

      - `ScimDirectorySyncActor object`

        - `type: optional "scim_directory_sync_actor"`

          default: scim_directory_sync_actor

        - `directory_id: string`

        - `workos_event_id: string`

        - `idp_connection_type: optional string or null`

      - `FederatedIdentityActor object`

        A federated external workload authenticated via a verified OIDC token.

        Carries the verified issuer, subject, and audience claims from the
        presented JWT.

        - `type: optional "federated_identity_actor"`

          default: federated_identity_actor

        - `issuer: string`

        - `subject: string`

        - `audience: optional array of string`

        - `ip_address: optional string or null`

        - `user_agent: optional string or null`

      - `FederatedActor object`

        An external identity asserted by a trusted provider — a cloud-provider
        gateway or a customer-registered federation issuer — acting without an
        Anthropic-provisioned account or service account.

        - `type: optional "federated_actor"`

          default: federated_actor

        - `provider: Aws or Azure or Gcp or Oidc`

          - `Aws object`

            Asserting party: the AWS account the organization is bound to.

            - `type: optional "aws"`

              default: aws

            - `account_id: string`

            - `signed_principal: string`

              The AWS-signed ARN of the IAM principal that requested the token.

          - `Azure object`

            Asserting party: the Azure subscription the organization is bound to.

            - `type: optional "azure"`

              default: azure

            - `subscription_id: string`

          - `Gcp object`

            Asserting party: the GCP project the organization is bound to.

            - `type: optional "gcp"`

              default: gcp

            - `project_number: string`

          - `Oidc object`

            Asserting party: a customer-registered OIDC federation issuer.

            - `type: optional "oidc"`

              default: oidc

            - `issuer: optional string or null`

              The federation issuer's URL. Null when the presented credential failed verification.

        - `ip_address: optional string or null`

        - `subject: optional string or null`

          The provider's verified identifier for the caller; its form depends on the provider.

        - `user_agent: optional string or null`

      - `AttestedDeviceActor object`

        An attested mobile device authenticated via Apple App Attest.

        - `type: optional "attested_device_actor"`

          default: attested_device_actor

        - `external_client_id: string`

        - `kid_hash: string`

        - `ip_address: optional string or null`

        - `user_agent: optional string or null`

    - `id: optional string`

      Unique identifier for the activity e.g. 'activity_abcd1234'

    - `created_at: optional string`

      When this activity occurred.

      format: date-time

    - `organization_id: optional string or null`

      Organization ID this activity is associated with

    - `organization_uuid: optional string or null`

      Organization UUID where the activity occurred. Null when the activity is not tied to an organization (for example, login and logout events or calls to the Compliance API).

  - `OrgJoinRequestsBulkDismissed object`

    Admin bulk-dismissed join requests.

    - `type: optional "org_join_requests_bulk_dismissed"`

      default: org_join_requests_bulk_dismissed

    - `actor: APIActor or UserActor or UnauthenticatedUserActor or 9 more`

      - `APIActor object`

        - `type: optional "api_actor"`

          default: api_actor

        - `api_key_id: string`

        - `ip_address: string`

        - `user_agent: string`

      - `UserActor object`

        - `type: optional "user_actor"`

          default: user_actor

        - `email_address: string`

          format: email

        - `ip_address: string`

        - `user_agent: string`

        - `user_id: string`

      - `UnauthenticatedUserActor object`

        - `type: optional "unauthenticated_user_actor"`

          default: unauthenticated_user_actor

        - `ip_address: string`

        - `user_agent: string`

        - `unauthenticated_email_address: optional string or null`

          format: email

      - `AnthropicActor object`

        - `type: optional "anthropic_actor"`

          default: anthropic_actor

        - `email_address: optional string or null`

          format: email

      - `SystemActor object`

        Automated background processing performed by Anthropic systems, acting
        without a user or customer credential.

        - `type: optional "system_actor"`

          default: system_actor

        - `service: optional string or null`

          Name of the automated process that performed the action, when known.

      - `AgentActor object`

        An agent acting under its own identity rather than a user's.

        - `type: optional "agent_actor"`

          default: agent_actor

        - `agent_id: string`

          The agent's ID, such as "cagt_01HX...".

      - `AdminAPIKeyActor object`

        - `type: optional "admin_api_key_actor"`

          default: admin_api_key_actor

        - `admin_api_key_id: string`

        - `ip_address: string`

        - `user_agent: string`

      - `ServiceAccountActor object`

        - `type: optional "service_account_actor"`

          default: service_account_actor

        - `ip_address: string`

        - `service_account_id: string`

        - `user_agent: string`

      - `ScimDirectorySyncActor object`

        - `type: optional "scim_directory_sync_actor"`

          default: scim_directory_sync_actor

        - `directory_id: string`

        - `workos_event_id: string`

        - `idp_connection_type: optional string or null`

      - `FederatedIdentityActor object`

        A federated external workload authenticated via a verified OIDC token.

        Carries the verified issuer, subject, and audience claims from the
        presented JWT.

        - `type: optional "federated_identity_actor"`

          default: federated_identity_actor

        - `issuer: string`

        - `subject: string`

        - `audience: optional array of string`

        - `ip_address: optional string or null`

        - `user_agent: optional string or null`

      - `FederatedActor object`

        An external identity asserted by a trusted provider — a cloud-provider
        gateway or a customer-registered federation issuer — acting without an
        Anthropic-provisioned account or service account.

        - `type: optional "federated_actor"`

          default: federated_actor

        - `provider: Aws or Azure or Gcp or Oidc`

          - `Aws object`

            Asserting party: the AWS account the organization is bound to.

            - `type: optional "aws"`

              default: aws

            - `account_id: string`

            - `signed_principal: string`

              The AWS-signed ARN of the IAM principal that requested the token.

          - `Azure object`

            Asserting party: the Azure subscription the organization is bound to.

            - `type: optional "azure"`

              default: azure

            - `subscription_id: string`

          - `Gcp object`

            Asserting party: the GCP project the organization is bound to.

            - `type: optional "gcp"`

              default: gcp

            - `project_number: string`

          - `Oidc object`

            Asserting party: a customer-registered OIDC federation issuer.

            - `type: optional "oidc"`

              default: oidc

            - `issuer: optional string or null`

              The federation issuer's URL. Null when the presented credential failed verification.

        - `ip_address: optional string or null`

        - `subject: optional string or null`

          The provider's verified identifier for the caller; its form depends on the provider.

        - `user_agent: optional string or null`

      - `AttestedDeviceActor object`

        An attested mobile device authenticated via Apple App Attest.

        - `type: optional "attested_device_actor"`

          default: attested_device_actor

        - `external_client_id: string`

        - `kid_hash: string`

        - `ip_address: optional string or null`

        - `user_agent: optional string or null`

    - `id: optional string`

      Unique identifier for the activity e.g. 'activity_abcd1234'

    - `created_at: optional string`

      When this activity occurred.

      format: date-time

    - `organization_id: optional string or null`

      Organization ID this activity is associated with

    - `organization_uuid: optional string or null`

      Organization UUID where the activity occurred. Null when the activity is not tied to an organization (for example, login and logout events or calls to the Compliance API).

  - `OrgLibrarySubmissionCreated object`

    A member submitted one of their own skills or plugins for publication into the organization library.

    - `type: optional "org_library_submission_created"`

      default: org_library_submission_created

    - `actor: APIActor or UserActor or UnauthenticatedUserActor or 9 more`

      - `APIActor object`

        - `type: optional "api_actor"`

          default: api_actor

        - `api_key_id: string`

        - `ip_address: string`

        - `user_agent: string`

      - `UserActor object`

        - `type: optional "user_actor"`

          default: user_actor

        - `email_address: string`

          format: email

        - `ip_address: string`

        - `user_agent: string`

        - `user_id: string`

      - `UnauthenticatedUserActor object`

        - `type: optional "unauthenticated_user_actor"`

          default: unauthenticated_user_actor

        - `ip_address: string`

        - `user_agent: string`

        - `unauthenticated_email_address: optional string or null`

          format: email

      - `AnthropicActor object`

        - `type: optional "anthropic_actor"`

          default: anthropic_actor

        - `email_address: optional string or null`

          format: email

      - `SystemActor object`

        Automated background processing performed by Anthropic systems, acting
        without a user or customer credential.

        - `type: optional "system_actor"`

          default: system_actor

        - `service: optional string or null`

          Name of the automated process that performed the action, when known.

      - `AgentActor object`

        An agent acting under its own identity rather than a user's.

        - `type: optional "agent_actor"`

          default: agent_actor

        - `agent_id: string`

          The agent's ID, such as "cagt_01HX...".

      - `AdminAPIKeyActor object`

        - `type: optional "admin_api_key_actor"`

          default: admin_api_key_actor

        - `admin_api_key_id: string`

        - `ip_address: string`

        - `user_agent: string`

      - `ServiceAccountActor object`

        - `type: optional "service_account_actor"`

          default: service_account_actor

        - `ip_address: string`

        - `service_account_id: string`

        - `user_agent: string`

      - `ScimDirectorySyncActor object`

        - `type: optional "scim_directory_sync_actor"`

          default: scim_directory_sync_actor

        - `directory_id: string`

        - `workos_event_id: string`

        - `idp_connection_type: optional string or null`

      - `FederatedIdentityActor object`

        A federated external workload authenticated via a verified OIDC token.

        Carries the verified issuer, subject, and audience claims from the
        presented JWT.

        - `type: optional "federated_identity_actor"`

          default: federated_identity_actor

        - `issuer: string`

        - `subject: string`

        - `audience: optional array of string`

        - `ip_address: optional string or null`

        - `user_agent: optional string or null`

      - `FederatedActor object`

        An external identity asserted by a trusted provider — a cloud-provider
        gateway or a customer-registered federation issuer — acting without an
        Anthropic-provisioned account or service account.

        - `type: optional "federated_actor"`

          default: federated_actor

        - `provider: Aws or Azure or Gcp or Oidc`

          - `Aws object`

            Asserting party: the AWS account the organization is bound to.

            - `type: optional "aws"`

              default: aws

            - `account_id: string`

            - `signed_principal: string`

              The AWS-signed ARN of the IAM principal that requested the token.

          - `Azure object`

            Asserting party: the Azure subscription the organization is bound to.

            - `type: optional "azure"`

              default: azure

            - `subscription_id: string`

          - `Gcp object`

            Asserting party: the GCP project the organization is bound to.

            - `type: optional "gcp"`

              default: gcp

            - `project_number: string`

          - `Oidc object`

            Asserting party: a customer-registered OIDC federation issuer.

            - `type: optional "oidc"`

              default: oidc

            - `issuer: optional string or null`

              The federation issuer's URL. Null when the presented credential failed verification.

        - `ip_address: optional string or null`

        - `subject: optional string or null`

          The provider's verified identifier for the caller; its form depends on the provider.

        - `user_agent: optional string or null`

      - `AttestedDeviceActor object`

        An attested mobile device authenticated via Apple App Attest.

        - `type: optional "attested_device_actor"`

          default: attested_device_actor

        - `external_client_id: string`

        - `kid_hash: string`

        - `ip_address: optional string or null`

        - `user_agent: optional string or null`

    - `library_submission_id: string`

      The submission.

    - `publish_policy: "off" or "open" or "review" or "unspecified"`

      The organization's Publishing setting when the submission was made: "review" (Requires review) or "open" (Open). Any decision, and whether a reviewer made it, is recorded as org_library_submission_resolved with the same library_submission_id.

      - `"off"`

      - `"open"`

      - `"review"`

      - `"unspecified"`

    - `source_kind: "plugin" or "skill" or "unspecified"`

      Whether the item was submitted as a skill or as a plugin.

      - `"plugin"`

      - `"skill"`

      - `"unspecified"`

    - `source_plugin_id: string`

      The member's own skill or plugin that was submitted.

    - `source_plugin_version_id: string`

      The exact version that was submitted.

    - `id: optional string`

      Unique identifier for the activity e.g. 'activity_abcd1234'

    - `created_at: optional string`

      When this activity occurred.

      format: date-time

    - `organization_id: optional string or null`

      Organization ID this activity is associated with

    - `organization_uuid: optional string or null`

      Organization UUID where the activity occurred. Null when the activity is not tied to an organization (for example, login and logout events or calls to the Compliance API).

    - `updates_published_plugin_id: optional string or null`

      The existing library entry this submission proposes to update; unset for a new entry.

  - `OrgLibrarySubmissionResolved object`

    A member's submission of a skill or plugin to the organization library was accepted or denied, or an accepted one finished publishing.

    - `type: optional "org_library_submission_resolved"`

      default: org_library_submission_resolved

    - `actor: APIActor or UserActor or UnauthenticatedUserActor or 9 more`

      - `APIActor object`

        - `type: optional "api_actor"`

          default: api_actor

        - `api_key_id: string`

        - `ip_address: string`

        - `user_agent: string`

      - `UserActor object`

        - `type: optional "user_actor"`

          default: user_actor

        - `email_address: string`

          format: email

        - `ip_address: string`

        - `user_agent: string`

        - `user_id: string`

      - `UnauthenticatedUserActor object`

        - `type: optional "unauthenticated_user_actor"`

          default: unauthenticated_user_actor

        - `ip_address: string`

        - `user_agent: string`

        - `unauthenticated_email_address: optional string or null`

          format: email

      - `AnthropicActor object`

        - `type: optional "anthropic_actor"`

          default: anthropic_actor

        - `email_address: optional string or null`

          format: email

      - `SystemActor object`

        Automated background processing performed by Anthropic systems, acting
        without a user or customer credential.

        - `type: optional "system_actor"`

          default: system_actor

        - `service: optional string or null`

          Name of the automated process that performed the action, when known.

      - `AgentActor object`

        An agent acting under its own identity rather than a user's.

        - `type: optional "agent_actor"`

          default: agent_actor

        - `agent_id: string`

          The agent's ID, such as "cagt_01HX...".

      - `AdminAPIKeyActor object`

        - `type: optional "admin_api_key_actor"`

          default: admin_api_key_actor

        - `admin_api_key_id: string`

        - `ip_address: string`

        - `user_agent: string`

      - `ServiceAccountActor object`

        - `type: optional "service_account_actor"`

          default: service_account_actor

        - `ip_address: string`

        - `service_account_id: string`

        - `user_agent: string`

      - `ScimDirectorySyncActor object`

        - `type: optional "scim_directory_sync_actor"`

          default: scim_directory_sync_actor

        - `directory_id: string`

        - `workos_event_id: string`

        - `idp_connection_type: optional string or null`

      - `FederatedIdentityActor object`

        A federated external workload authenticated via a verified OIDC token.

        Carries the verified issuer, subject, and audience claims from the
        presented JWT.

        - `type: optional "federated_identity_actor"`

          default: federated_identity_actor

        - `issuer: string`

        - `subject: string`

        - `audience: optional array of string`

        - `ip_address: optional string or null`

        - `user_agent: optional string or null`

      - `FederatedActor object`

        An external identity asserted by a trusted provider — a cloud-provider
        gateway or a customer-registered federation issuer — acting without an
        Anthropic-provisioned account or service account.

        - `type: optional "federated_actor"`

          default: federated_actor

        - `provider: Aws or Azure or Gcp or Oidc`

          - `Aws object`

            Asserting party: the AWS account the organization is bound to.

            - `type: optional "aws"`

              default: aws

            - `account_id: string`

            - `signed_principal: string`

              The AWS-signed ARN of the IAM principal that requested the token.

          - `Azure object`

            Asserting party: the Azure subscription the organization is bound to.

            - `type: optional "azure"`

              default: azure

            - `subscription_id: string`

          - `Gcp object`

            Asserting party: the GCP project the organization is bound to.

            - `type: optional "gcp"`

              default: gcp

            - `project_number: string`

          - `Oidc object`

            Asserting party: a customer-registered OIDC federation issuer.

            - `type: optional "oidc"`

              default: oidc

            - `issuer: optional string or null`

              The federation issuer's URL. Null when the presented credential failed verification.

        - `ip_address: optional string or null`

        - `subject: optional string or null`

          The provider's verified identifier for the caller; its form depends on the provider.

        - `user_agent: optional string or null`

      - `AttestedDeviceActor object`

        An attested mobile device authenticated via Apple App Attest.

        - `type: optional "attested_device_actor"`

          default: attested_device_actor

        - `external_client_id: string`

        - `kid_hash: string`

        - `ip_address: optional string or null`

        - `user_agent: optional string or null`

    - `audience: "groups" or "organization" or "unspecified"`

      Who can see the published entry: the whole organization, or only the groups in installation_preference_group_ids. Unspecified on a denial, and on an accepted update to an existing library entry that kept that entry's audience.

      - `"groups"`

      - `"organization"`

      - `"unspecified"`

    - `content_hash: string`

      SHA-256 digest (hex) of the submitted version's archive, as submitted. Set only on a record whose publish_completed is true, and may be empty even there. A digest of the content, never the content itself.

    - `decision: "accepted" or "denied" or "unspecified"`

      Whether the submission was accepted into the library or denied.

      - `"accepted"`

      - `"denied"`

      - `"unspecified"`

    - `destination_marketplace_id: string`

      The marketplace the submission was accepted into. Empty on a denial.

    - `publish_completed: boolean`

      Whether publication had completed when this record was written. If it completed with the acceptance, there is one accepted record and this is true. Otherwise this is false, and if publication completes later, a second accepted record with the same library_submission_id follows with this set to true.

    - `published_plugin_version_id: string`

      The published version. Empty when publish_completed is false.

    - `source_plugin_id: string`

      The member's own skill or plugin that was submitted.

    - `source_plugin_version_id: string`

      The exact version that was decided on.

    - `id: optional string`

      Unique identifier for the activity e.g. 'activity_abcd1234'

    - `attestations: optional array of object`

      Legal attestations given with the decision, such as "safe_for_phi"; empty when none were given, and on a second accepted record.

      - `type: string`

        Attestation type, such as "safe_for_phi" (acceptance of the HIPAA notice shown for the change).

      - `content_hash: string`

        Digest of the legal text that was accepted, identifying its version, as the actor's client reported it (not verified against a known document).

    - `created_at: optional string`

      When this activity occurred.

      format: date-time

    - `installation_preference: optional string or null`

      The installation preference the submission was accepted with: "available", "auto_install" or "required". Unset on a denial, and when an update to an existing library entry was accepted without one.

    - `installation_preference_group_ids: optional array of string`

      The groups chosen to receive the accepted entry at its installation_preference; when audience is "groups" they are the only members who can see it. Empty on a denial and when no groups were chosen.

    - `library_submission_id: optional string or null`

      The submission that was decided on.

    - `organization_id: optional string or null`

      Organization ID this activity is associated with

    - `organization_uuid: optional string or null`

      Organization UUID where the activity occurred. Null when the activity is not tied to an organization (for example, login and logout events or calls to the Compliance API).

    - `publish_policy: optional "off" or "open" or "review" or "unspecified" or null`

      How this submission was resolved, whatever the organization's setting: "review" when a library reviewer accepted or denied it, "open" when it was accepted on submission with no reviewer.

      - `"off"`

      - `"open"`

      - `"review"`

      - `"unspecified"`

    - `reviewed_by_user_id: optional string or null`

      The library reviewer who made the decision; unset when the submission was accepted without review (publish_policy "open"), or if the reviewer's account had been deleted when this record was written.

    - `submitted_by_user_id: optional string or null`

      The member who made the submission.

  - `OrgLibrarySubmissionWithdrawn object`

    A pending submission to the organization library was withdrawn before any reviewer decided on it.

    - `type: optional "org_library_submission_withdrawn"`

      default: org_library_submission_withdrawn

    - `actor: APIActor or UserActor or UnauthenticatedUserActor or 9 more`

      - `APIActor object`

        - `type: optional "api_actor"`

          default: api_actor

        - `api_key_id: string`

        - `ip_address: string`

        - `user_agent: string`

      - `UserActor object`

        - `type: optional "user_actor"`

          default: user_actor

        - `email_address: string`

          format: email

        - `ip_address: string`

        - `user_agent: string`

        - `user_id: string`

      - `UnauthenticatedUserActor object`

        - `type: optional "unauthenticated_user_actor"`

          default: unauthenticated_user_actor

        - `ip_address: string`

        - `user_agent: string`

        - `unauthenticated_email_address: optional string or null`

          format: email

      - `AnthropicActor object`

        - `type: optional "anthropic_actor"`

          default: anthropic_actor

        - `email_address: optional string or null`

          format: email

      - `SystemActor object`

        Automated background processing performed by Anthropic systems, acting
        without a user or customer credential.

        - `type: optional "system_actor"`

          default: system_actor

        - `service: optional string or null`

          Name of the automated process that performed the action, when known.

      - `AgentActor object`

        An agent acting under its own identity rather than a user's.

        - `type: optional "agent_actor"`

          default: agent_actor

        - `agent_id: string`

          The agent's ID, such as "cagt_01HX...".

      - `AdminAPIKeyActor object`

        - `type: optional "admin_api_key_actor"`

          default: admin_api_key_actor

        - `admin_api_key_id: string`

        - `ip_address: string`

        - `user_agent: string`

      - `ServiceAccountActor object`

        - `type: optional "service_account_actor"`

          default: service_account_actor

        - `ip_address: string`

        - `service_account_id: string`

        - `user_agent: string`

      - `ScimDirectorySyncActor object`

        - `type: optional "scim_directory_sync_actor"`

          default: scim_directory_sync_actor

        - `directory_id: string`

        - `workos_event_id: string`

        - `idp_connection_type: optional string or null`

      - `FederatedIdentityActor object`

        A federated external workload authenticated via a verified OIDC token.

        Carries the verified issuer, subject, and audience claims from the
        presented JWT.

        - `type: optional "federated_identity_actor"`

          default: federated_identity_actor

        - `issuer: string`

        - `subject: string`

        - `audience: optional array of string`

        - `ip_address: optional string or null`

        - `user_agent: optional string or null`

      - `FederatedActor object`

        An external identity asserted by a trusted provider — a cloud-provider
        gateway or a customer-registered federation issuer — acting without an
        Anthropic-provisioned account or service account.

        - `type: optional "federated_actor"`

          default: federated_actor

        - `provider: Aws or Azure or Gcp or Oidc`

          - `Aws object`

            Asserting party: the AWS account the organization is bound to.

            - `type: optional "aws"`

              default: aws

            - `account_id: string`

            - `signed_principal: string`

              The AWS-signed ARN of the IAM principal that requested the token.

          - `Azure object`

            Asserting party: the Azure subscription the organization is bound to.

            - `type: optional "azure"`

              default: azure

            - `subscription_id: string`

          - `Gcp object`

            Asserting party: the GCP project the organization is bound to.

            - `type: optional "gcp"`

              default: gcp

            - `project_number: string`

          - `Oidc object`

            Asserting party: a customer-registered OIDC federation issuer.

            - `type: optional "oidc"`

              default: oidc

            - `issuer: optional string or null`

              The federation issuer's URL. Null when the presented credential failed verification.

        - `ip_address: optional string or null`

        - `subject: optional string or null`

          The provider's verified identifier for the caller; its form depends on the provider.

        - `user_agent: optional string or null`

      - `AttestedDeviceActor object`

        An attested mobile device authenticated via Apple App Attest.

        - `type: optional "attested_device_actor"`

          default: attested_device_actor

        - `external_client_id: string`

        - `kid_hash: string`

        - `ip_address: optional string or null`

        - `user_agent: optional string or null`

    - `library_submission_id: string`

      The submission.

    - `reason: "requester" or "source_removed" or "unspecified"`

      Why the submission was withdrawn.

      - `"requester"`

      - `"source_removed"`

      - `"unspecified"`

    - `source_kind: "plugin" or "skill" or "unspecified"`

      Whether the withdrawn item had been submitted as a skill or as a plugin.

      - `"plugin"`

      - `"skill"`

      - `"unspecified"`

    - `source_plugin_id: string`

      The member's own skill or plugin that had been submitted.

    - `source_plugin_version_id: string`

      The version that had been submitted.

    - `id: optional string`

      Unique identifier for the activity e.g. 'activity_abcd1234'

    - `created_at: optional string`

      When this activity occurred.

      format: date-time

    - `organization_id: optional string or null`

      Organization ID this activity is associated with

    - `organization_uuid: optional string or null`

      Organization UUID where the activity occurred. Null when the activity is not tied to an organization (for example, login and logout events or calls to the Compliance API).

  - `OrgMagicLinkSecondFactorToggled object`

    Organization magic link second factor was toggled.

    - `type: optional "org_magic_link_second_factor_toggled"`

      default: org_magic_link_second_factor_toggled

    - `actor: APIActor or UserActor or UnauthenticatedUserActor or 9 more`

      - `APIActor object`

        - `type: optional "api_actor"`

          default: api_actor

        - `api_key_id: string`

        - `ip_address: string`

        - `user_agent: string`

      - `UserActor object`

        - `type: optional "user_actor"`

          default: user_actor

        - `email_address: string`

          format: email

        - `ip_address: string`

        - `user_agent: string`

        - `user_id: string`

      - `UnauthenticatedUserActor object`

        - `type: optional "unauthenticated_user_actor"`

          default: unauthenticated_user_actor

        - `ip_address: string`

        - `user_agent: string`

        - `unauthenticated_email_address: optional string or null`

          format: email

      - `AnthropicActor object`

        - `type: optional "anthropic_actor"`

          default: anthropic_actor

        - `email_address: optional string or null`

          format: email

      - `SystemActor object`

        Automated background processing performed by Anthropic systems, acting
        without a user or customer credential.

        - `type: optional "system_actor"`

          default: system_actor

        - `service: optional string or null`

          Name of the automated process that performed the action, when known.

      - `AgentActor object`

        An agent acting under its own identity rather than a user's.

        - `type: optional "agent_actor"`

          default: agent_actor

        - `agent_id: string`

          The agent's ID, such as "cagt_01HX...".

      - `AdminAPIKeyActor object`

        - `type: optional "admin_api_key_actor"`

          default: admin_api_key_actor

        - `admin_api_key_id: string`

        - `ip_address: string`

        - `user_agent: string`

      - `ServiceAccountActor object`

        - `type: optional "service_account_actor"`

          default: service_account_actor

        - `ip_address: string`

        - `service_account_id: string`

        - `user_agent: string`

      - `ScimDirectorySyncActor object`

        - `type: optional "scim_directory_sync_actor"`

          default: scim_directory_sync_actor

        - `directory_id: string`

        - `workos_event_id: string`

        - `idp_connection_type: optional string or null`

      - `FederatedIdentityActor object`

        A federated external workload authenticated via a verified OIDC token.

        Carries the verified issuer, subject, and audience claims from the
        presented JWT.

        - `type: optional "federated_identity_actor"`

          default: federated_identity_actor

        - `issuer: string`

        - `subject: string`

        - `audience: optional array of string`

        - `ip_address: optional string or null`

        - `user_agent: optional string or null`

      - `FederatedActor object`

        An external identity asserted by a trusted provider — a cloud-provider
        gateway or a customer-registered federation issuer — acting without an
        Anthropic-provisioned account or service account.

        - `type: optional "federated_actor"`

          default: federated_actor

        - `provider: Aws or Azure or Gcp or Oidc`

          - `Aws object`

            Asserting party: the AWS account the organization is bound to.

            - `type: optional "aws"`

              default: aws

            - `account_id: string`

            - `signed_principal: string`

              The AWS-signed ARN of the IAM principal that requested the token.

          - `Azure object`

            Asserting party: the Azure subscription the organization is bound to.

            - `type: optional "azure"`

              default: azure

            - `subscription_id: string`

          - `Gcp object`

            Asserting party: the GCP project the organization is bound to.

            - `type: optional "gcp"`

              default: gcp

            - `project_number: string`

          - `Oidc object`

            Asserting party: a customer-registered OIDC federation issuer.

            - `type: optional "oidc"`

              default: oidc

            - `issuer: optional string or null`

              The federation issuer's URL. Null when the presented credential failed verification.

        - `ip_address: optional string or null`

        - `subject: optional string or null`

          The provider's verified identifier for the caller; its form depends on the provider.

        - `user_agent: optional string or null`

      - `AttestedDeviceActor object`

        An attested mobile device authenticated via Apple App Attest.

        - `type: optional "attested_device_actor"`

          default: attested_device_actor

        - `external_client_id: string`

        - `kid_hash: string`

        - `ip_address: optional string or null`

        - `user_agent: optional string or null`

    - `enabled: boolean`

      Whether members signing in with SSO must also complete a magic link as a second factor, after this change.

    - `id: optional string`

      Unique identifier for the activity e.g. 'activity_abcd1234'

    - `created_at: optional string`

      When this activity occurred.

      format: date-time

    - `organization_id: optional string or null`

      Organization ID this activity is associated with

    - `organization_uuid: optional string or null`

      Organization UUID where the activity occurred. Null when the activity is not tied to an organization (for example, login and logout events or calls to the Compliance API).

  - `OrgMemberAvatarRemoved object`

    An administrator removed another member's profile picture.

    - `type: optional "org_member_avatar_removed"`

      default: org_member_avatar_removed

    - `actor: APIActor or UserActor or UnauthenticatedUserActor or 9 more`

      - `APIActor object`

        - `type: optional "api_actor"`

          default: api_actor

        - `api_key_id: string`

        - `ip_address: string`

        - `user_agent: string`

      - `UserActor object`

        - `type: optional "user_actor"`

          default: user_actor

        - `email_address: string`

          format: email

        - `ip_address: string`

        - `user_agent: string`

        - `user_id: string`

      - `UnauthenticatedUserActor object`

        - `type: optional "unauthenticated_user_actor"`

          default: unauthenticated_user_actor

        - `ip_address: string`

        - `user_agent: string`

        - `unauthenticated_email_address: optional string or null`

          format: email

      - `AnthropicActor object`

        - `type: optional "anthropic_actor"`

          default: anthropic_actor

        - `email_address: optional string or null`

          format: email

      - `SystemActor object`

        Automated background processing performed by Anthropic systems, acting
        without a user or customer credential.

        - `type: optional "system_actor"`

          default: system_actor

        - `service: optional string or null`

          Name of the automated process that performed the action, when known.

      - `AgentActor object`

        An agent acting under its own identity rather than a user's.

        - `type: optional "agent_actor"`

          default: agent_actor

        - `agent_id: string`

          The agent's ID, such as "cagt_01HX...".

      - `AdminAPIKeyActor object`

        - `type: optional "admin_api_key_actor"`

          default: admin_api_key_actor

        - `admin_api_key_id: string`

        - `ip_address: string`

        - `user_agent: string`

      - `ServiceAccountActor object`

        - `type: optional "service_account_actor"`

          default: service_account_actor

        - `ip_address: string`

        - `service_account_id: string`

        - `user_agent: string`

      - `ScimDirectorySyncActor object`

        - `type: optional "scim_directory_sync_actor"`

          default: scim_directory_sync_actor

        - `directory_id: string`

        - `workos_event_id: string`

        - `idp_connection_type: optional string or null`

      - `FederatedIdentityActor object`

        A federated external workload authenticated via a verified OIDC token.

        Carries the verified issuer, subject, and audience claims from the
        presented JWT.

        - `type: optional "federated_identity_actor"`

          default: federated_identity_actor

        - `issuer: string`

        - `subject: string`

        - `audience: optional array of string`

        - `ip_address: optional string or null`

        - `user_agent: optional string or null`

      - `FederatedActor object`

        An external identity asserted by a trusted provider — a cloud-provider
        gateway or a customer-registered federation issuer — acting without an
        Anthropic-provisioned account or service account.

        - `type: optional "federated_actor"`

          default: federated_actor

        - `provider: Aws or Azure or Gcp or Oidc`

          - `Aws object`

            Asserting party: the AWS account the organization is bound to.

            - `type: optional "aws"`

              default: aws

            - `account_id: string`

            - `signed_principal: string`

              The AWS-signed ARN of the IAM principal that requested the token.

          - `Azure object`

            Asserting party: the Azure subscription the organization is bound to.

            - `type: optional "azure"`

              default: azure

            - `subscription_id: string`

          - `Gcp object`

            Asserting party: the GCP project the organization is bound to.

            - `type: optional "gcp"`

              default: gcp

            - `project_number: string`

          - `Oidc object`

            Asserting party: a customer-registered OIDC federation issuer.

            - `type: optional "oidc"`

              default: oidc

            - `issuer: optional string or null`

              The federation issuer's URL. Null when the presented credential failed verification.

        - `ip_address: optional string or null`

        - `subject: optional string or null`

          The provider's verified identifier for the caller; its form depends on the provider.

        - `user_agent: optional string or null`

      - `AttestedDeviceActor object`

        An attested mobile device authenticated via Apple App Attest.

        - `type: optional "attested_device_actor"`

          default: attested_device_actor

        - `external_client_id: string`

        - `kid_hash: string`

        - `ip_address: optional string or null`

        - `user_agent: optional string or null`

    - `user_id: string`

      Tagged ID of the member whose profile picture was removed.

    - `id: optional string`

      Unique identifier for the activity e.g. 'activity_abcd1234'

    - `created_at: optional string`

      When this activity occurred.

      format: date-time

    - `organization_id: optional string or null`

      Organization ID this activity is associated with

    - `organization_uuid: optional string or null`

      Organization UUID where the activity occurred. Null when the activity is not tied to an organization (for example, login and logout events or calls to the Compliance API).

  - `OrgMemberInvitesDisabled object`

    Admin disabled member invites for the organization.

    - `type: optional "org_member_invites_disabled"`

      default: org_member_invites_disabled

    - `actor: APIActor or UserActor or UnauthenticatedUserActor or 9 more`

      - `APIActor object`

        - `type: optional "api_actor"`

          default: api_actor

        - `api_key_id: string`

        - `ip_address: string`

        - `user_agent: string`

      - `UserActor object`

        - `type: optional "user_actor"`

          default: user_actor

        - `email_address: string`

          format: email

        - `ip_address: string`

        - `user_agent: string`

        - `user_id: string`

      - `UnauthenticatedUserActor object`

        - `type: optional "unauthenticated_user_actor"`

          default: unauthenticated_user_actor

        - `ip_address: string`

        - `user_agent: string`

        - `unauthenticated_email_address: optional string or null`

          format: email

      - `AnthropicActor object`

        - `type: optional "anthropic_actor"`

          default: anthropic_actor

        - `email_address: optional string or null`

          format: email

      - `SystemActor object`

        Automated background processing performed by Anthropic systems, acting
        without a user or customer credential.

        - `type: optional "system_actor"`

          default: system_actor

        - `service: optional string or null`

          Name of the automated process that performed the action, when known.

      - `AgentActor object`

        An agent acting under its own identity rather than a user's.

        - `type: optional "agent_actor"`

          default: agent_actor

        - `agent_id: string`

          The agent's ID, such as "cagt_01HX...".

      - `AdminAPIKeyActor object`

        - `type: optional "admin_api_key_actor"`

          default: admin_api_key_actor

        - `admin_api_key_id: string`

        - `ip_address: string`

        - `user_agent: string`

      - `ServiceAccountActor object`

        - `type: optional "service_account_actor"`

          default: service_account_actor

        - `ip_address: string`

        - `service_account_id: string`

        - `user_agent: string`

      - `ScimDirectorySyncActor object`

        - `type: optional "scim_directory_sync_actor"`

          default: scim_directory_sync_actor

        - `directory_id: string`

        - `workos_event_id: string`

        - `idp_connection_type: optional string or null`

      - `FederatedIdentityActor object`

        A federated external workload authenticated via a verified OIDC token.

        Carries the verified issuer, subject, and audience claims from the
        presented JWT.

        - `type: optional "federated_identity_actor"`

          default: federated_identity_actor

        - `issuer: string`

        - `subject: string`

        - `audience: optional array of string`

        - `ip_address: optional string or null`

        - `user_agent: optional string or null`

      - `FederatedActor object`

        An external identity asserted by a trusted provider — a cloud-provider
        gateway or a customer-registered federation issuer — acting without an
        Anthropic-provisioned account or service account.

        - `type: optional "federated_actor"`

          default: federated_actor

        - `provider: Aws or Azure or Gcp or Oidc`

          - `Aws object`

            Asserting party: the AWS account the organization is bound to.

            - `type: optional "aws"`

              default: aws

            - `account_id: string`

            - `signed_principal: string`

              The AWS-signed ARN of the IAM principal that requested the token.

          - `Azure object`

            Asserting party: the Azure subscription the organization is bound to.

            - `type: optional "azure"`

              default: azure

            - `subscription_id: string`

          - `Gcp object`

            Asserting party: the GCP project the organization is bound to.

            - `type: optional "gcp"`

              default: gcp

            - `project_number: string`

          - `Oidc object`

            Asserting party: a customer-registered OIDC federation issuer.

            - `type: optional "oidc"`

              default: oidc

            - `issuer: optional string or null`

              The federation issuer's URL. Null when the presented credential failed verification.

        - `ip_address: optional string or null`

        - `subject: optional string or null`

          The provider's verified identifier for the caller; its form depends on the provider.

        - `user_agent: optional string or null`

      - `AttestedDeviceActor object`

        An attested mobile device authenticated via Apple App Attest.

        - `type: optional "attested_device_actor"`

          default: attested_device_actor

        - `external_client_id: string`

        - `kid_hash: string`

        - `ip_address: optional string or null`

        - `user_agent: optional string or null`

    - `id: optional string`

      Unique identifier for the activity e.g. 'activity_abcd1234'

    - `created_at: optional string`

      When this activity occurred.

      format: date-time

    - `organization_id: optional string or null`

      Organization ID this activity is associated with

    - `organization_uuid: optional string or null`

      Organization UUID where the activity occurred. Null when the activity is not tied to an organization (for example, login and logout events or calls to the Compliance API).

  - `OrgMemberInvitesEnabled object`

    Admin enabled member invites for the organization.

    - `type: optional "org_member_invites_enabled"`

      default: org_member_invites_enabled

    - `actor: APIActor or UserActor or UnauthenticatedUserActor or 9 more`

      - `APIActor object`

        - `type: optional "api_actor"`

          default: api_actor

        - `api_key_id: string`

        - `ip_address: string`

        - `user_agent: string`

      - `UserActor object`

        - `type: optional "user_actor"`

          default: user_actor

        - `email_address: string`

          format: email

        - `ip_address: string`

        - `user_agent: string`

        - `user_id: string`

      - `UnauthenticatedUserActor object`

        - `type: optional "unauthenticated_user_actor"`

          default: unauthenticated_user_actor

        - `ip_address: string`

        - `user_agent: string`

        - `unauthenticated_email_address: optional string or null`

          format: email

      - `AnthropicActor object`

        - `type: optional "anthropic_actor"`

          default: anthropic_actor

        - `email_address: optional string or null`

          format: email

      - `SystemActor object`

        Automated background processing performed by Anthropic systems, acting
        without a user or customer credential.

        - `type: optional "system_actor"`

          default: system_actor

        - `service: optional string or null`

          Name of the automated process that performed the action, when known.

      - `AgentActor object`

        An agent acting under its own identity rather than a user's.

        - `type: optional "agent_actor"`

          default: agent_actor

        - `agent_id: string`

          The agent's ID, such as "cagt_01HX...".

      - `AdminAPIKeyActor object`

        - `type: optional "admin_api_key_actor"`

          default: admin_api_key_actor

        - `admin_api_key_id: string`

        - `ip_address: string`

        - `user_agent: string`

      - `ServiceAccountActor object`

        - `type: optional "service_account_actor"`

          default: service_account_actor

        - `ip_address: string`

        - `service_account_id: string`

        - `user_agent: string`

      - `ScimDirectorySyncActor object`

        - `type: optional "scim_directory_sync_actor"`

          default: scim_directory_sync_actor

        - `directory_id: string`

        - `workos_event_id: string`

        - `idp_connection_type: optional string or null`

      - `FederatedIdentityActor object`

        A federated external workload authenticated via a verified OIDC token.

        Carries the verified issuer, subject, and audience claims from the
        presented JWT.

        - `type: optional "federated_identity_actor"`

          default: federated_identity_actor

        - `issuer: string`

        - `subject: string`

        - `audience: optional array of string`

        - `ip_address: optional string or null`

        - `user_agent: optional string or null`

      - `FederatedActor object`

        An external identity asserted by a trusted provider — a cloud-provider
        gateway or a customer-registered federation issuer — acting without an
        Anthropic-provisioned account or service account.

        - `type: optional "federated_actor"`

          default: federated_actor

        - `provider: Aws or Azure or Gcp or Oidc`

          - `Aws object`

            Asserting party: the AWS account the organization is bound to.

            - `type: optional "aws"`

              default: aws

            - `account_id: string`

            - `signed_principal: string`

              The AWS-signed ARN of the IAM principal that requested the token.

          - `Azure object`

            Asserting party: the Azure subscription the organization is bound to.

            - `type: optional "azure"`

              default: azure

            - `subscription_id: string`

          - `Gcp object`

            Asserting party: the GCP project the organization is bound to.

            - `type: optional "gcp"`

              default: gcp

            - `project_number: string`

          - `Oidc object`

            Asserting party: a customer-registered OIDC federation issuer.

            - `type: optional "oidc"`

              default: oidc

            - `issuer: optional string or null`

              The federation issuer's URL. Null when the presented credential failed verification.

        - `ip_address: optional string or null`

        - `subject: optional string or null`

          The provider's verified identifier for the caller; its form depends on the provider.

        - `user_agent: optional string or null`

      - `AttestedDeviceActor object`

        An attested mobile device authenticated via Apple App Attest.

        - `type: optional "attested_device_actor"`

          default: attested_device_actor

        - `external_client_id: string`

        - `kid_hash: string`

        - `ip_address: optional string or null`

        - `user_agent: optional string or null`

    - `id: optional string`

      Unique identifier for the activity e.g. 'activity_abcd1234'

    - `created_at: optional string`

      When this activity occurred.

      format: date-time

    - `organization_id: optional string or null`

      Organization ID this activity is associated with

    - `organization_uuid: optional string or null`

      Organization UUID where the activity occurred. Null when the activity is not tied to an organization (for example, login and logout events or calls to the Compliance API).

  - `OrgMembersExported object`

    Organization members list was exported as CSV.

    - `type: optional "org_members_exported"`

      default: org_members_exported

    - `actor: APIActor or UserActor or UnauthenticatedUserActor or 9 more`

      - `APIActor object`

        - `type: optional "api_actor"`

          default: api_actor

        - `api_key_id: string`

        - `ip_address: string`

        - `user_agent: string`

      - `UserActor object`

        - `type: optional "user_actor"`

          default: user_actor

        - `email_address: string`

          format: email

        - `ip_address: string`

        - `user_agent: string`

        - `user_id: string`

      - `UnauthenticatedUserActor object`

        - `type: optional "unauthenticated_user_actor"`

          default: unauthenticated_user_actor

        - `ip_address: string`

        - `user_agent: string`

        - `unauthenticated_email_address: optional string or null`

          format: email

      - `AnthropicActor object`

        - `type: optional "anthropic_actor"`

          default: anthropic_actor

        - `email_address: optional string or null`

          format: email

      - `SystemActor object`

        Automated background processing performed by Anthropic systems, acting
        without a user or customer credential.

        - `type: optional "system_actor"`

          default: system_actor

        - `service: optional string or null`

          Name of the automated process that performed the action, when known.

      - `AgentActor object`

        An agent acting under its own identity rather than a user's.

        - `type: optional "agent_actor"`

          default: agent_actor

        - `agent_id: string`

          The agent's ID, such as "cagt_01HX...".

      - `AdminAPIKeyActor object`

        - `type: optional "admin_api_key_actor"`

          default: admin_api_key_actor

        - `admin_api_key_id: string`

        - `ip_address: string`

        - `user_agent: string`

      - `ServiceAccountActor object`

        - `type: optional "service_account_actor"`

          default: service_account_actor

        - `ip_address: string`

        - `service_account_id: string`

        - `user_agent: string`

      - `ScimDirectorySyncActor object`

        - `type: optional "scim_directory_sync_actor"`

          default: scim_directory_sync_actor

        - `directory_id: string`

        - `workos_event_id: string`

        - `idp_connection_type: optional string or null`

      - `FederatedIdentityActor object`

        A federated external workload authenticated via a verified OIDC token.

        Carries the verified issuer, subject, and audience claims from the
        presented JWT.

        - `type: optional "federated_identity_actor"`

          default: federated_identity_actor

        - `issuer: string`

        - `subject: string`

        - `audience: optional array of string`

        - `ip_address: optional string or null`

        - `user_agent: optional string or null`

      - `FederatedActor object`

        An external identity asserted by a trusted provider — a cloud-provider
        gateway or a customer-registered federation issuer — acting without an
        Anthropic-provisioned account or service account.

        - `type: optional "federated_actor"`

          default: federated_actor

        - `provider: Aws or Azure or Gcp or Oidc`

          - `Aws object`

            Asserting party: the AWS account the organization is bound to.

            - `type: optional "aws"`

              default: aws

            - `account_id: string`

            - `signed_principal: string`

              The AWS-signed ARN of the IAM principal that requested the token.

          - `Azure object`

            Asserting party: the Azure subscription the organization is bound to.

            - `type: optional "azure"`

              default: azure

            - `subscription_id: string`

          - `Gcp object`

            Asserting party: the GCP project the organization is bound to.

            - `type: optional "gcp"`

              default: gcp

            - `project_number: string`

          - `Oidc object`

            Asserting party: a customer-registered OIDC federation issuer.

            - `type: optional "oidc"`

              default: oidc

            - `issuer: optional string or null`

              The federation issuer's URL. Null when the presented credential failed verification.

        - `ip_address: optional string or null`

        - `subject: optional string or null`

          The provider's verified identifier for the caller; its form depends on the provider.

        - `user_agent: optional string or null`

      - `AttestedDeviceActor object`

        An attested mobile device authenticated via Apple App Attest.

        - `type: optional "attested_device_actor"`

          default: attested_device_actor

        - `external_client_id: string`

        - `kid_hash: string`

        - `ip_address: optional string or null`

        - `user_agent: optional string or null`

    - `id: optional string`

      Unique identifier for the activity e.g. 'activity_abcd1234'

    - `created_at: optional string`

      When this activity occurred.

      format: date-time

    - `organization_id: optional string or null`

      Organization ID this activity is associated with

    - `organization_uuid: optional string or null`

      Organization UUID where the activity occurred. Null when the activity is not tied to an organization (for example, login and logout events or calls to the Compliance API).

  - `OrgModelDefaultUpdated object`

    An organization or role default model setting was changed by an administrator.

    - `type: optional "org_model_default_updated"`

      default: org_model_default_updated

    - `action: "cleared" or "set" or "unspecified"`

      Whether the default model was set or cleared

      - `"cleared"`

      - `"set"`

      - `"unspecified"`

    - `actor: APIActor or UserActor or UnauthenticatedUserActor or 9 more`

      - `APIActor object`

        - `type: optional "api_actor"`

          default: api_actor

        - `api_key_id: string`

        - `ip_address: string`

        - `user_agent: string`

      - `UserActor object`

        - `type: optional "user_actor"`

          default: user_actor

        - `email_address: string`

          format: email

        - `ip_address: string`

        - `user_agent: string`

        - `user_id: string`

      - `UnauthenticatedUserActor object`

        - `type: optional "unauthenticated_user_actor"`

          default: unauthenticated_user_actor

        - `ip_address: string`

        - `user_agent: string`

        - `unauthenticated_email_address: optional string or null`

          format: email

      - `AnthropicActor object`

        - `type: optional "anthropic_actor"`

          default: anthropic_actor

        - `email_address: optional string or null`

          format: email

      - `SystemActor object`

        Automated background processing performed by Anthropic systems, acting
        without a user or customer credential.

        - `type: optional "system_actor"`

          default: system_actor

        - `service: optional string or null`

          Name of the automated process that performed the action, when known.

      - `AgentActor object`

        An agent acting under its own identity rather than a user's.

        - `type: optional "agent_actor"`

          default: agent_actor

        - `agent_id: string`

          The agent's ID, such as "cagt_01HX...".

      - `AdminAPIKeyActor object`

        - `type: optional "admin_api_key_actor"`

          default: admin_api_key_actor

        - `admin_api_key_id: string`

        - `ip_address: string`

        - `user_agent: string`

      - `ServiceAccountActor object`

        - `type: optional "service_account_actor"`

          default: service_account_actor

        - `ip_address: string`

        - `service_account_id: string`

        - `user_agent: string`

      - `ScimDirectorySyncActor object`

        - `type: optional "scim_directory_sync_actor"`

          default: scim_directory_sync_actor

        - `directory_id: string`

        - `workos_event_id: string`

        - `idp_connection_type: optional string or null`

      - `FederatedIdentityActor object`

        A federated external workload authenticated via a verified OIDC token.

        Carries the verified issuer, subject, and audience claims from the
        presented JWT.

        - `type: optional "federated_identity_actor"`

          default: federated_identity_actor

        - `issuer: string`

        - `subject: string`

        - `audience: optional array of string`

        - `ip_address: optional string or null`

        - `user_agent: optional string or null`

      - `FederatedActor object`

        An external identity asserted by a trusted provider — a cloud-provider
        gateway or a customer-registered federation issuer — acting without an
        Anthropic-provisioned account or service account.

        - `type: optional "federated_actor"`

          default: federated_actor

        - `provider: Aws or Azure or Gcp or Oidc`

          - `Aws object`

            Asserting party: the AWS account the organization is bound to.

            - `type: optional "aws"`

              default: aws

            - `account_id: string`

            - `signed_principal: string`

              The AWS-signed ARN of the IAM principal that requested the token.

          - `Azure object`

            Asserting party: the Azure subscription the organization is bound to.

            - `type: optional "azure"`

              default: azure

            - `subscription_id: string`

          - `Gcp object`

            Asserting party: the GCP project the organization is bound to.

            - `type: optional "gcp"`

              default: gcp

            - `project_number: string`

          - `Oidc object`

            Asserting party: a customer-registered OIDC federation issuer.

            - `type: optional "oidc"`

              default: oidc

            - `issuer: optional string or null`

              The federation issuer's URL. Null when the presented credential failed verification.

        - `ip_address: optional string or null`

        - `subject: optional string or null`

          The provider's verified identifier for the caller; its form depends on the provider.

        - `user_agent: optional string or null`

      - `AttestedDeviceActor object`

        An attested mobile device authenticated via Apple App Attest.

        - `type: optional "attested_device_actor"`

          default: attested_device_actor

        - `external_client_id: string`

        - `kid_hash: string`

        - `ip_address: optional string or null`

        - `user_agent: optional string or null`

    - `override_user_selection: boolean`

      Whether the default is enforced as a fixed default, resetting members' own model selections at the start of each new conversation

    - `principal_id: string`

      Tagged ID of the organization or role the default applies to

    - `principal_type: "org" or "rbac_role" or "unspecified"`

      Whether the default applies to the whole organization or to a single role

      - `"org"`

      - `"rbac_role"`

      - `"unspecified"`

    - `id: optional string`

      Unique identifier for the activity e.g. 'activity_abcd1234'

    - `created_at: optional string`

      When this activity occurred.

      format: date-time

    - `default_model: optional string or null`

      The model set as the default, when the action is set

    - `model_access: optional array of object`

      The per-model access overrides set for this principal; absent when no overrides are configured

      - `api_name: string`

        The model the decision applies to

      - `enabled: boolean`

        Whether members with this principal may select the model

      - `max_effort_level: optional string or null`

        The highest effort level members may select for this model, when capped

    - `organization_id: optional string or null`

      Organization ID this activity is associated with

    - `organization_uuid: optional string or null`

      Organization UUID where the activity occurred. Null when the activity is not tied to an organization (for example, login and logout events or calls to the Compliance API).

  - `OrgModelLowAgenticModeUpdated object`

    An administrator turned efficient mode for unified Chat and Cowork on or off for an organization or a role.

    - `type: optional "org_model_low_agentic_mode_updated"`

      default: org_model_low_agentic_mode_updated

    - `actor: APIActor or UserActor or UnauthenticatedUserActor or 9 more`

      - `APIActor object`

        - `type: optional "api_actor"`

          default: api_actor

        - `api_key_id: string`

        - `ip_address: string`

        - `user_agent: string`

      - `UserActor object`

        - `type: optional "user_actor"`

          default: user_actor

        - `email_address: string`

          format: email

        - `ip_address: string`

        - `user_agent: string`

        - `user_id: string`

      - `UnauthenticatedUserActor object`

        - `type: optional "unauthenticated_user_actor"`

          default: unauthenticated_user_actor

        - `ip_address: string`

        - `user_agent: string`

        - `unauthenticated_email_address: optional string or null`

          format: email

      - `AnthropicActor object`

        - `type: optional "anthropic_actor"`

          default: anthropic_actor

        - `email_address: optional string or null`

          format: email

      - `SystemActor object`

        Automated background processing performed by Anthropic systems, acting
        without a user or customer credential.

        - `type: optional "system_actor"`

          default: system_actor

        - `service: optional string or null`

          Name of the automated process that performed the action, when known.

      - `AgentActor object`

        An agent acting under its own identity rather than a user's.

        - `type: optional "agent_actor"`

          default: agent_actor

        - `agent_id: string`

          The agent's ID, such as "cagt_01HX...".

      - `AdminAPIKeyActor object`

        - `type: optional "admin_api_key_actor"`

          default: admin_api_key_actor

        - `admin_api_key_id: string`

        - `ip_address: string`

        - `user_agent: string`

      - `ServiceAccountActor object`

        - `type: optional "service_account_actor"`

          default: service_account_actor

        - `ip_address: string`

        - `service_account_id: string`

        - `user_agent: string`

      - `ScimDirectorySyncActor object`

        - `type: optional "scim_directory_sync_actor"`

          default: scim_directory_sync_actor

        - `directory_id: string`

        - `workos_event_id: string`

        - `idp_connection_type: optional string or null`

      - `FederatedIdentityActor object`

        A federated external workload authenticated via a verified OIDC token.

        Carries the verified issuer, subject, and audience claims from the
        presented JWT.

        - `type: optional "federated_identity_actor"`

          default: federated_identity_actor

        - `issuer: string`

        - `subject: string`

        - `audience: optional array of string`

        - `ip_address: optional string or null`

        - `user_agent: optional string or null`

      - `FederatedActor object`

        An external identity asserted by a trusted provider — a cloud-provider
        gateway or a customer-registered federation issuer — acting without an
        Anthropic-provisioned account or service account.

        - `type: optional "federated_actor"`

          default: federated_actor

        - `provider: Aws or Azure or Gcp or Oidc`

          - `Aws object`

            Asserting party: the AWS account the organization is bound to.

            - `type: optional "aws"`

              default: aws

            - `account_id: string`

            - `signed_principal: string`

              The AWS-signed ARN of the IAM principal that requested the token.

          - `Azure object`

            Asserting party: the Azure subscription the organization is bound to.

            - `type: optional "azure"`

              default: azure

            - `subscription_id: string`

          - `Gcp object`

            Asserting party: the GCP project the organization is bound to.

            - `type: optional "gcp"`

              default: gcp

            - `project_number: string`

          - `Oidc object`

            Asserting party: a customer-registered OIDC federation issuer.

            - `type: optional "oidc"`

              default: oidc

            - `issuer: optional string or null`

              The federation issuer's URL. Null when the presented credential failed verification.

        - `ip_address: optional string or null`

        - `subject: optional string or null`

          The provider's verified identifier for the caller; its form depends on the provider.

        - `user_agent: optional string or null`

      - `AttestedDeviceActor object`

        An attested mobile device authenticated via Apple App Attest.

        - `type: optional "attested_device_actor"`

          default: attested_device_actor

        - `external_client_id: string`

        - `kid_hash: string`

        - `ip_address: optional string or null`

        - `user_agent: optional string or null`

    - `enabled: boolean`

      Whether efficient mode for unified Chat and Cowork is now turned on for the organization or role

    - `principal_id: string`

      Tagged ID of the organization or role the change applies to

    - `principal_type: "org" or "rbac_role" or "unspecified"`

      Whether the change applies to the whole organization or to a single role

      - `"org"`

      - `"rbac_role"`

      - `"unspecified"`

    - `id: optional string`

      Unique identifier for the activity e.g. 'activity_abcd1234'

    - `created_at: optional string`

      When this activity occurred.

      format: date-time

    - `organization_id: optional string or null`

      Organization ID this activity is associated with

    - `organization_uuid: optional string or null`

      Organization UUID where the activity occurred. Null when the activity is not tied to an organization (for example, login and logout events or calls to the Compliance API).

  - `OrgModelRouterUpdated object`

    An administrator turned the model router for unified Chat and Cowork on or off for an organization or a role.

    - `type: optional "org_model_router_updated"`

      default: org_model_router_updated

    - `actor: APIActor or UserActor or UnauthenticatedUserActor or 9 more`

      - `APIActor object`

        - `type: optional "api_actor"`

          default: api_actor

        - `api_key_id: string`

        - `ip_address: string`

        - `user_agent: string`

      - `UserActor object`

        - `type: optional "user_actor"`

          default: user_actor

        - `email_address: string`

          format: email

        - `ip_address: string`

        - `user_agent: string`

        - `user_id: string`

      - `UnauthenticatedUserActor object`

        - `type: optional "unauthenticated_user_actor"`

          default: unauthenticated_user_actor

        - `ip_address: string`

        - `user_agent: string`

        - `unauthenticated_email_address: optional string or null`

          format: email

      - `AnthropicActor object`

        - `type: optional "anthropic_actor"`

          default: anthropic_actor

        - `email_address: optional string or null`

          format: email

      - `SystemActor object`

        Automated background processing performed by Anthropic systems, acting
        without a user or customer credential.

        - `type: optional "system_actor"`

          default: system_actor

        - `service: optional string or null`

          Name of the automated process that performed the action, when known.

      - `AgentActor object`

        An agent acting under its own identity rather than a user's.

        - `type: optional "agent_actor"`

          default: agent_actor

        - `agent_id: string`

          The agent's ID, such as "cagt_01HX...".

      - `AdminAPIKeyActor object`

        - `type: optional "admin_api_key_actor"`

          default: admin_api_key_actor

        - `admin_api_key_id: string`

        - `ip_address: string`

        - `user_agent: string`

      - `ServiceAccountActor object`

        - `type: optional "service_account_actor"`

          default: service_account_actor

        - `ip_address: string`

        - `service_account_id: string`

        - `user_agent: string`

      - `ScimDirectorySyncActor object`

        - `type: optional "scim_directory_sync_actor"`

          default: scim_directory_sync_actor

        - `directory_id: string`

        - `workos_event_id: string`

        - `idp_connection_type: optional string or null`

      - `FederatedIdentityActor object`

        A federated external workload authenticated via a verified OIDC token.

        Carries the verified issuer, subject, and audience claims from the
        presented JWT.

        - `type: optional "federated_identity_actor"`

          default: federated_identity_actor

        - `issuer: string`

        - `subject: string`

        - `audience: optional array of string`

        - `ip_address: optional string or null`

        - `user_agent: optional string or null`

      - `FederatedActor object`

        An external identity asserted by a trusted provider — a cloud-provider
        gateway or a customer-registered federation issuer — acting without an
        Anthropic-provisioned account or service account.

        - `type: optional "federated_actor"`

          default: federated_actor

        - `provider: Aws or Azure or Gcp or Oidc`

          - `Aws object`

            Asserting party: the AWS account the organization is bound to.

            - `type: optional "aws"`

              default: aws

            - `account_id: string`

            - `signed_principal: string`

              The AWS-signed ARN of the IAM principal that requested the token.

          - `Azure object`

            Asserting party: the Azure subscription the organization is bound to.

            - `type: optional "azure"`

              default: azure

            - `subscription_id: string`

          - `Gcp object`

            Asserting party: the GCP project the organization is bound to.

            - `type: optional "gcp"`

              default: gcp

            - `project_number: string`

          - `Oidc object`

            Asserting party: a customer-registered OIDC federation issuer.

            - `type: optional "oidc"`

              default: oidc

            - `issuer: optional string or null`

              The federation issuer's URL. Null when the presented credential failed verification.

        - `ip_address: optional string or null`

        - `subject: optional string or null`

          The provider's verified identifier for the caller; its form depends on the provider.

        - `user_agent: optional string or null`

      - `AttestedDeviceActor object`

        An attested mobile device authenticated via Apple App Attest.

        - `type: optional "attested_device_actor"`

          default: attested_device_actor

        - `external_client_id: string`

        - `kid_hash: string`

        - `ip_address: optional string or null`

        - `user_agent: optional string or null`

    - `enabled: boolean`

      Whether the model router for unified Chat and Cowork is now turned on for the organization or role

    - `principal_id: string`

      Tagged ID of the organization or role the change applies to

    - `principal_type: "org" or "rbac_role" or "unspecified"`

      Whether the change applies to the whole organization or to a single role

      - `"org"`

      - `"rbac_role"`

      - `"unspecified"`

    - `id: optional string`

      Unique identifier for the activity e.g. 'activity_abcd1234'

    - `created_at: optional string`

      When this activity occurred.

      format: date-time

    - `enabled_for_admins: optional boolean or null`

      Whether the model router is now selected for the built-in Admin role. When it is selected, `enabled` is false. Null if this update did not change that selection.

    - `enabled_for_owners: optional boolean or null`

      Whether the model router is now selected for the built-in Owner and Primary Owner roles. When it is selected, `enabled` is false. Null if this update did not change that selection.

    - `organization_id: optional string or null`

      Organization ID this activity is associated with

    - `organization_uuid: optional string or null`

      Organization UUID where the activity occurred. Null when the activity is not tied to an organization (for example, login and logout events or calls to the Compliance API).

  - `OrgOfficeAgentsOtlpSettingsUpdated object`

    The organization's Office agents OpenTelemetry monitoring export settings were updated.

    - `type: optional "org_office_agents_otlp_settings_updated"`

      default: org_office_agents_otlp_settings_updated

    - `actor: APIActor or UserActor or UnauthenticatedUserActor or 9 more`

      - `APIActor object`

        - `type: optional "api_actor"`

          default: api_actor

        - `api_key_id: string`

        - `ip_address: string`

        - `user_agent: string`

      - `UserActor object`

        - `type: optional "user_actor"`

          default: user_actor

        - `email_address: string`

          format: email

        - `ip_address: string`

        - `user_agent: string`

        - `user_id: string`

      - `UnauthenticatedUserActor object`

        - `type: optional "unauthenticated_user_actor"`

          default: unauthenticated_user_actor

        - `ip_address: string`

        - `user_agent: string`

        - `unauthenticated_email_address: optional string or null`

          format: email

      - `AnthropicActor object`

        - `type: optional "anthropic_actor"`

          default: anthropic_actor

        - `email_address: optional string or null`

          format: email

      - `SystemActor object`

        Automated background processing performed by Anthropic systems, acting
        without a user or customer credential.

        - `type: optional "system_actor"`

          default: system_actor

        - `service: optional string or null`

          Name of the automated process that performed the action, when known.

      - `AgentActor object`

        An agent acting under its own identity rather than a user's.

        - `type: optional "agent_actor"`

          default: agent_actor

        - `agent_id: string`

          The agent's ID, such as "cagt_01HX...".

      - `AdminAPIKeyActor object`

        - `type: optional "admin_api_key_actor"`

          default: admin_api_key_actor

        - `admin_api_key_id: string`

        - `ip_address: string`

        - `user_agent: string`

      - `ServiceAccountActor object`

        - `type: optional "service_account_actor"`

          default: service_account_actor

        - `ip_address: string`

        - `service_account_id: string`

        - `user_agent: string`

      - `ScimDirectorySyncActor object`

        - `type: optional "scim_directory_sync_actor"`

          default: scim_directory_sync_actor

        - `directory_id: string`

        - `workos_event_id: string`

        - `idp_connection_type: optional string or null`

      - `FederatedIdentityActor object`

        A federated external workload authenticated via a verified OIDC token.

        Carries the verified issuer, subject, and audience claims from the
        presented JWT.

        - `type: optional "federated_identity_actor"`

          default: federated_identity_actor

        - `issuer: string`

        - `subject: string`

        - `audience: optional array of string`

        - `ip_address: optional string or null`

        - `user_agent: optional string or null`

      - `FederatedActor object`

        An external identity asserted by a trusted provider — a cloud-provider
        gateway or a customer-registered federation issuer — acting without an
        Anthropic-provisioned account or service account.

        - `type: optional "federated_actor"`

          default: federated_actor

        - `provider: Aws or Azure or Gcp or Oidc`

          - `Aws object`

            Asserting party: the AWS account the organization is bound to.

            - `type: optional "aws"`

              default: aws

            - `account_id: string`

            - `signed_principal: string`

              The AWS-signed ARN of the IAM principal that requested the token.

          - `Azure object`

            Asserting party: the Azure subscription the organization is bound to.

            - `type: optional "azure"`

              default: azure

            - `subscription_id: string`

          - `Gcp object`

            Asserting party: the GCP project the organization is bound to.

            - `type: optional "gcp"`

              default: gcp

            - `project_number: string`

          - `Oidc object`

            Asserting party: a customer-registered OIDC federation issuer.

            - `type: optional "oidc"`

              default: oidc

            - `issuer: optional string or null`

              The federation issuer's URL. Null when the presented credential failed verification.

        - `ip_address: optional string or null`

        - `subject: optional string or null`

          The provider's verified identifier for the caller; its form depends on the provider.

        - `user_agent: optional string or null`

      - `AttestedDeviceActor object`

        An attested mobile device authenticated via Apple App Attest.

        - `type: optional "attested_device_actor"`

          default: attested_device_actor

        - `external_client_id: string`

        - `kid_hash: string`

        - `ip_address: optional string or null`

        - `user_agent: optional string or null`

    - `id: optional string`

      Unique identifier for the activity e.g. 'activity_abcd1234'

    - `created_at: optional string`

      When this activity occurred.

      format: date-time

    - `new_otlp_protocol: optional string or null`

      The OpenTelemetry export protocol after the change. Null if the protocol is unset or was not itself modified by this update.

    - `organization_id: optional string or null`

      Organization ID this activity is associated with

    - `organization_uuid: optional string or null`

      Organization UUID where the activity occurred. Null when the activity is not tied to an organization (for example, login and logout events or calls to the Compliance API).

    - `otlp_endpoint_change: optional "changed" or "cleared" or "set" or "unspecified" or null`

      Whether the OpenTelemetry export endpoint was set, changed, or cleared. 'set' is recorded when an endpoint is saved where there was none, 'changed' when a saved endpoint is replaced by a different value, and 'cleared' when a saved endpoint is removed. Null if this update did not modify the endpoint. The endpoint itself is never included.

      - `"changed"`

      - `"cleared"`

      - `"set"`

      - `"unspecified"`

    - `otlp_headers_change: optional "cleared" or "set" or "unspecified" or null`

      Whether the OpenTelemetry export headers were set or cleared. 'set' is recorded for any non-empty submission, including resubmission of an unchanged value. Header values are never included. Null if this update did not set or clear the headers.

      - `"cleared"`

      - `"set"`

      - `"unspecified"`

    - `previous_otlp_protocol: optional string or null`

      The OpenTelemetry export protocol before the change. Null if the protocol was previously unset or was not itself modified by this update.

  - `OrgParentJoinProposalCreated object`

    Organization parent join proposal was created.

    - `type: optional "org_parent_join_proposal_created"`

      default: org_parent_join_proposal_created

    - `actor: APIActor or UserActor or UnauthenticatedUserActor or 9 more`

      - `APIActor object`

        - `type: optional "api_actor"`

          default: api_actor

        - `api_key_id: string`

        - `ip_address: string`

        - `user_agent: string`

      - `UserActor object`

        - `type: optional "user_actor"`

          default: user_actor

        - `email_address: string`

          format: email

        - `ip_address: string`

        - `user_agent: string`

        - `user_id: string`

      - `UnauthenticatedUserActor object`

        - `type: optional "unauthenticated_user_actor"`

          default: unauthenticated_user_actor

        - `ip_address: string`

        - `user_agent: string`

        - `unauthenticated_email_address: optional string or null`

          format: email

      - `AnthropicActor object`

        - `type: optional "anthropic_actor"`

          default: anthropic_actor

        - `email_address: optional string or null`

          format: email

      - `SystemActor object`

        Automated background processing performed by Anthropic systems, acting
        without a user or customer credential.

        - `type: optional "system_actor"`

          default: system_actor

        - `service: optional string or null`

          Name of the automated process that performed the action, when known.

      - `AgentActor object`

        An agent acting under its own identity rather than a user's.

        - `type: optional "agent_actor"`

          default: agent_actor

        - `agent_id: string`

          The agent's ID, such as "cagt_01HX...".

      - `AdminAPIKeyActor object`

        - `type: optional "admin_api_key_actor"`

          default: admin_api_key_actor

        - `admin_api_key_id: string`

        - `ip_address: string`

        - `user_agent: string`

      - `ServiceAccountActor object`

        - `type: optional "service_account_actor"`

          default: service_account_actor

        - `ip_address: string`

        - `service_account_id: string`

        - `user_agent: string`

      - `ScimDirectorySyncActor object`

        - `type: optional "scim_directory_sync_actor"`

          default: scim_directory_sync_actor

        - `directory_id: string`

        - `workos_event_id: string`

        - `idp_connection_type: optional string or null`

      - `FederatedIdentityActor object`

        A federated external workload authenticated via a verified OIDC token.

        Carries the verified issuer, subject, and audience claims from the
        presented JWT.

        - `type: optional "federated_identity_actor"`

          default: federated_identity_actor

        - `issuer: string`

        - `subject: string`

        - `audience: optional array of string`

        - `ip_address: optional string or null`

        - `user_agent: optional string or null`

      - `FederatedActor object`

        An external identity asserted by a trusted provider — a cloud-provider
        gateway or a customer-registered federation issuer — acting without an
        Anthropic-provisioned account or service account.

        - `type: optional "federated_actor"`

          default: federated_actor

        - `provider: Aws or Azure or Gcp or Oidc`

          - `Aws object`

            Asserting party: the AWS account the organization is bound to.

            - `type: optional "aws"`

              default: aws

            - `account_id: string`

            - `signed_principal: string`

              The AWS-signed ARN of the IAM principal that requested the token.

          - `Azure object`

            Asserting party: the Azure subscription the organization is bound to.

            - `type: optional "azure"`

              default: azure

            - `subscription_id: string`

          - `Gcp object`

            Asserting party: the GCP project the organization is bound to.

            - `type: optional "gcp"`

              default: gcp

            - `project_number: string`

          - `Oidc object`

            Asserting party: a customer-registered OIDC federation issuer.

            - `type: optional "oidc"`

              default: oidc

            - `issuer: optional string or null`

              The federation issuer's URL. Null when the presented credential failed verification.

        - `ip_address: optional string or null`

        - `subject: optional string or null`

          The provider's verified identifier for the caller; its form depends on the provider.

        - `user_agent: optional string or null`

      - `AttestedDeviceActor object`

        An attested mobile device authenticated via Apple App Attest.

        - `type: optional "attested_device_actor"`

          default: attested_device_actor

        - `external_client_id: string`

        - `kid_hash: string`

        - `ip_address: optional string or null`

        - `user_agent: optional string or null`

    - `id: optional string`

      Unique identifier for the activity e.g. 'activity_abcd1234'

    - `created_at: optional string`

      When this activity occurred.

      format: date-time

    - `incoming_organization_uuid: optional string or null`

      The UUID of the organization proposed to join the parent organization. Not set on events recorded before this field existed.

    - `organization_id: optional string or null`

      Organization ID this activity is associated with

    - `organization_uuid: optional string or null`

      Organization UUID where the activity occurred. Null when the activity is not tied to an organization (for example, login and logout events or calls to the Compliance API).

    - `incoming_organization_id: optional string or null`

      **Deprecated**

      The organization proposed to join the parent organization, e.g. "org_01HX...". Not set on events recorded before this field existed. Deprecated: use incoming_organization_uuid instead.

  - `OrgParentSearchPerformed object`

    Organization parent search was performed.

    - `type: optional "org_parent_search_performed"`

      default: org_parent_search_performed

    - `actor: APIActor or UserActor or UnauthenticatedUserActor or 9 more`

      - `APIActor object`

        - `type: optional "api_actor"`

          default: api_actor

        - `api_key_id: string`

        - `ip_address: string`

        - `user_agent: string`

      - `UserActor object`

        - `type: optional "user_actor"`

          default: user_actor

        - `email_address: string`

          format: email

        - `ip_address: string`

        - `user_agent: string`

        - `user_id: string`

      - `UnauthenticatedUserActor object`

        - `type: optional "unauthenticated_user_actor"`

          default: unauthenticated_user_actor

        - `ip_address: string`

        - `user_agent: string`

        - `unauthenticated_email_address: optional string or null`

          format: email

      - `AnthropicActor object`

        - `type: optional "anthropic_actor"`

          default: anthropic_actor

        - `email_address: optional string or null`

          format: email

      - `SystemActor object`

        Automated background processing performed by Anthropic systems, acting
        without a user or customer credential.

        - `type: optional "system_actor"`

          default: system_actor

        - `service: optional string or null`

          Name of the automated process that performed the action, when known.

      - `AgentActor object`

        An agent acting under its own identity rather than a user's.

        - `type: optional "agent_actor"`

          default: agent_actor

        - `agent_id: string`

          The agent's ID, such as "cagt_01HX...".

      - `AdminAPIKeyActor object`

        - `type: optional "admin_api_key_actor"`

          default: admin_api_key_actor

        - `admin_api_key_id: string`

        - `ip_address: string`

        - `user_agent: string`

      - `ServiceAccountActor object`

        - `type: optional "service_account_actor"`

          default: service_account_actor

        - `ip_address: string`

        - `service_account_id: string`

        - `user_agent: string`

      - `ScimDirectorySyncActor object`

        - `type: optional "scim_directory_sync_actor"`

          default: scim_directory_sync_actor

        - `directory_id: string`

        - `workos_event_id: string`

        - `idp_connection_type: optional string or null`

      - `FederatedIdentityActor object`

        A federated external workload authenticated via a verified OIDC token.

        Carries the verified issuer, subject, and audience claims from the
        presented JWT.

        - `type: optional "federated_identity_actor"`

          default: federated_identity_actor

        - `issuer: string`

        - `subject: string`

        - `audience: optional array of string`

        - `ip_address: optional string or null`

        - `user_agent: optional string or null`

      - `FederatedActor object`

        An external identity asserted by a trusted provider — a cloud-provider
        gateway or a customer-registered federation issuer — acting without an
        Anthropic-provisioned account or service account.

        - `type: optional "federated_actor"`

          default: federated_actor

        - `provider: Aws or Azure or Gcp or Oidc`

          - `Aws object`

            Asserting party: the AWS account the organization is bound to.

            - `type: optional "aws"`

              default: aws

            - `account_id: string`

            - `signed_principal: string`

              The AWS-signed ARN of the IAM principal that requested the token.

          - `Azure object`

            Asserting party: the Azure subscription the organization is bound to.

            - `type: optional "azure"`

              default: azure

            - `subscription_id: string`

          - `Gcp object`

            Asserting party: the GCP project the organization is bound to.

            - `type: optional "gcp"`

              default: gcp

            - `project_number: string`

          - `Oidc object`

            Asserting party: a customer-registered OIDC federation issuer.

            - `type: optional "oidc"`

              default: oidc

            - `issuer: optional string or null`

              The federation issuer's URL. Null when the presented credential failed verification.

        - `ip_address: optional string or null`

        - `subject: optional string or null`

          The provider's verified identifier for the caller; its form depends on the provider.

        - `user_agent: optional string or null`

      - `AttestedDeviceActor object`

        An attested mobile device authenticated via Apple App Attest.

        - `type: optional "attested_device_actor"`

          default: attested_device_actor

        - `external_client_id: string`

        - `kid_hash: string`

        - `ip_address: optional string or null`

        - `user_agent: optional string or null`

    - `id: optional string`

      Unique identifier for the activity e.g. 'activity_abcd1234'

    - `created_at: optional string`

      When this activity occurred.

      format: date-time

    - `organization_id: optional string or null`

      Organization ID this activity is associated with

    - `organization_uuid: optional string or null`

      Organization UUID where the activity occurred. Null when the activity is not tied to an organization (for example, login and logout events or calls to the Compliance API).

  - `OrgProductDataDeletionRequested object`

    Deletion of a product's data for all members of the organization was requested.

    - `type: optional "org_product_data_deletion_requested"`

      default: org_product_data_deletion_requested

    - `actor: APIActor or UserActor or UnauthenticatedUserActor or 9 more`

      - `APIActor object`

        - `type: optional "api_actor"`

          default: api_actor

        - `api_key_id: string`

        - `ip_address: string`

        - `user_agent: string`

      - `UserActor object`

        - `type: optional "user_actor"`

          default: user_actor

        - `email_address: string`

          format: email

        - `ip_address: string`

        - `user_agent: string`

        - `user_id: string`

      - `UnauthenticatedUserActor object`

        - `type: optional "unauthenticated_user_actor"`

          default: unauthenticated_user_actor

        - `ip_address: string`

        - `user_agent: string`

        - `unauthenticated_email_address: optional string or null`

          format: email

      - `AnthropicActor object`

        - `type: optional "anthropic_actor"`

          default: anthropic_actor

        - `email_address: optional string or null`

          format: email

      - `SystemActor object`

        Automated background processing performed by Anthropic systems, acting
        without a user or customer credential.

        - `type: optional "system_actor"`

          default: system_actor

        - `service: optional string or null`

          Name of the automated process that performed the action, when known.

      - `AgentActor object`

        An agent acting under its own identity rather than a user's.

        - `type: optional "agent_actor"`

          default: agent_actor

        - `agent_id: string`

          The agent's ID, such as "cagt_01HX...".

      - `AdminAPIKeyActor object`

        - `type: optional "admin_api_key_actor"`

          default: admin_api_key_actor

        - `admin_api_key_id: string`

        - `ip_address: string`

        - `user_agent: string`

      - `ServiceAccountActor object`

        - `type: optional "service_account_actor"`

          default: service_account_actor

        - `ip_address: string`

        - `service_account_id: string`

        - `user_agent: string`

      - `ScimDirectorySyncActor object`

        - `type: optional "scim_directory_sync_actor"`

          default: scim_directory_sync_actor

        - `directory_id: string`

        - `workos_event_id: string`

        - `idp_connection_type: optional string or null`

      - `FederatedIdentityActor object`

        A federated external workload authenticated via a verified OIDC token.

        Carries the verified issuer, subject, and audience claims from the
        presented JWT.

        - `type: optional "federated_identity_actor"`

          default: federated_identity_actor

        - `issuer: string`

        - `subject: string`

        - `audience: optional array of string`

        - `ip_address: optional string or null`

        - `user_agent: optional string or null`

      - `FederatedActor object`

        An external identity asserted by a trusted provider — a cloud-provider
        gateway or a customer-registered federation issuer — acting without an
        Anthropic-provisioned account or service account.

        - `type: optional "federated_actor"`

          default: federated_actor

        - `provider: Aws or Azure or Gcp or Oidc`

          - `Aws object`

            Asserting party: the AWS account the organization is bound to.

            - `type: optional "aws"`

              default: aws

            - `account_id: string`

            - `signed_principal: string`

              The AWS-signed ARN of the IAM principal that requested the token.

          - `Azure object`

            Asserting party: the Azure subscription the organization is bound to.

            - `type: optional "azure"`

              default: azure

            - `subscription_id: string`

          - `Gcp object`

            Asserting party: the GCP project the organization is bound to.

            - `type: optional "gcp"`

              default: gcp

            - `project_number: string`

          - `Oidc object`

            Asserting party: a customer-registered OIDC federation issuer.

            - `type: optional "oidc"`

              default: oidc

            - `issuer: optional string or null`

              The federation issuer's URL. Null when the presented credential failed verification.

        - `ip_address: optional string or null`

        - `subject: optional string or null`

          The provider's verified identifier for the caller; its form depends on the provider.

        - `user_agent: optional string or null`

      - `AttestedDeviceActor object`

        An attested mobile device authenticated via Apple App Attest.

        - `type: optional "attested_device_actor"`

          default: attested_device_actor

        - `external_client_id: string`

        - `kid_hash: string`

        - `ip_address: optional string or null`

        - `user_agent: optional string or null`

    - `product: "claude_duet" or "unspecified"`

      The product whose data is to be deleted.

      - `"claude_duet"`

      - `"unspecified"`

    - `id: optional string`

      Unique identifier for the activity e.g. 'activity_abcd1234'

    - `created_at: optional string`

      When this activity occurred.

      format: date-time

    - `organization_id: optional string or null`

      Organization ID this activity is associated with

    - `organization_uuid: optional string or null`

      Organization UUID where the activity occurred. Null when the activity is not tied to an organization (for example, login and logout events or calls to the Compliance API).

  - `OrgPurviewSensitivityLabelUpdated object`

    A Microsoft Purview sensitivity label was added to or removed from the organization's list of blocked labels.

    - `type: optional "org_purview_sensitivity_label_updated"`

      default: org_purview_sensitivity_label_updated

    - `action: "blocked" or "unblocked" or "unspecified"`

      "blocked" when the label was added to the organization's list of blocked labels, or "unblocked" when it was removed from it, either on its own or as part of unlinking the tenant.

      - `"blocked"`

      - `"unblocked"`

      - `"unspecified"`

    - `actor: APIActor or UserActor or UnauthenticatedUserActor or 9 more`

      - `APIActor object`

        - `type: optional "api_actor"`

          default: api_actor

        - `api_key_id: string`

        - `ip_address: string`

        - `user_agent: string`

      - `UserActor object`

        - `type: optional "user_actor"`

          default: user_actor

        - `email_address: string`

          format: email

        - `ip_address: string`

        - `user_agent: string`

        - `user_id: string`

      - `UnauthenticatedUserActor object`

        - `type: optional "unauthenticated_user_actor"`

          default: unauthenticated_user_actor

        - `ip_address: string`

        - `user_agent: string`

        - `unauthenticated_email_address: optional string or null`

          format: email

      - `AnthropicActor object`

        - `type: optional "anthropic_actor"`

          default: anthropic_actor

        - `email_address: optional string or null`

          format: email

      - `SystemActor object`

        Automated background processing performed by Anthropic systems, acting
        without a user or customer credential.

        - `type: optional "system_actor"`

          default: system_actor

        - `service: optional string or null`

          Name of the automated process that performed the action, when known.

      - `AgentActor object`

        An agent acting under its own identity rather than a user's.

        - `type: optional "agent_actor"`

          default: agent_actor

        - `agent_id: string`

          The agent's ID, such as "cagt_01HX...".

      - `AdminAPIKeyActor object`

        - `type: optional "admin_api_key_actor"`

          default: admin_api_key_actor

        - `admin_api_key_id: string`

        - `ip_address: string`

        - `user_agent: string`

      - `ServiceAccountActor object`

        - `type: optional "service_account_actor"`

          default: service_account_actor

        - `ip_address: string`

        - `service_account_id: string`

        - `user_agent: string`

      - `ScimDirectorySyncActor object`

        - `type: optional "scim_directory_sync_actor"`

          default: scim_directory_sync_actor

        - `directory_id: string`

        - `workos_event_id: string`

        - `idp_connection_type: optional string or null`

      - `FederatedIdentityActor object`

        A federated external workload authenticated via a verified OIDC token.

        Carries the verified issuer, subject, and audience claims from the
        presented JWT.

        - `type: optional "federated_identity_actor"`

          default: federated_identity_actor

        - `issuer: string`

        - `subject: string`

        - `audience: optional array of string`

        - `ip_address: optional string or null`

        - `user_agent: optional string or null`

      - `FederatedActor object`

        An external identity asserted by a trusted provider — a cloud-provider
        gateway or a customer-registered federation issuer — acting without an
        Anthropic-provisioned account or service account.

        - `type: optional "federated_actor"`

          default: federated_actor

        - `provider: Aws or Azure or Gcp or Oidc`

          - `Aws object`

            Asserting party: the AWS account the organization is bound to.

            - `type: optional "aws"`

              default: aws

            - `account_id: string`

            - `signed_principal: string`

              The AWS-signed ARN of the IAM principal that requested the token.

          - `Azure object`

            Asserting party: the Azure subscription the organization is bound to.

            - `type: optional "azure"`

              default: azure

            - `subscription_id: string`

          - `Gcp object`

            Asserting party: the GCP project the organization is bound to.

            - `type: optional "gcp"`

              default: gcp

            - `project_number: string`

          - `Oidc object`

            Asserting party: a customer-registered OIDC federation issuer.

            - `type: optional "oidc"`

              default: oidc

            - `issuer: optional string or null`

              The federation issuer's URL. Null when the presented credential failed verification.

        - `ip_address: optional string or null`

        - `subject: optional string or null`

          The provider's verified identifier for the caller; its form depends on the provider.

        - `user_agent: optional string or null`

      - `AttestedDeviceActor object`

        An attested mobile device authenticated via Apple App Attest.

        - `type: optional "attested_device_actor"`

          default: attested_device_actor

        - `external_client_id: string`

        - `kid_hash: string`

        - `ip_address: optional string or null`

        - `user_agent: optional string or null`

    - `entra_tenant_id: string`

      Directory (tenant) ID of the Microsoft Entra tenant that the label belongs to.

    - `label_id: string`

      ID of the sensitivity label in Microsoft Purview.

    - `id: optional string`

      Unique identifier for the activity e.g. 'activity_abcd1234'

    - `created_at: optional string`

      When this activity occurred.

      format: date-time

    - `organization_id: optional string or null`

      Organization ID this activity is associated with

    - `organization_uuid: optional string or null`

      Organization UUID where the activity occurred. Null when the activity is not tied to an organization (for example, login and logout events or calls to the Compliance API).

  - `OrgSSOAddInitiated object`

    Organization SSO setup was initiated.

    - `type: optional "org_sso_add_initiated"`

      default: org_sso_add_initiated

    - `actor: APIActor or UserActor or UnauthenticatedUserActor or 9 more`

      - `APIActor object`

        - `type: optional "api_actor"`

          default: api_actor

        - `api_key_id: string`

        - `ip_address: string`

        - `user_agent: string`

      - `UserActor object`

        - `type: optional "user_actor"`

          default: user_actor

        - `email_address: string`

          format: email

        - `ip_address: string`

        - `user_agent: string`

        - `user_id: string`

      - `UnauthenticatedUserActor object`

        - `type: optional "unauthenticated_user_actor"`

          default: unauthenticated_user_actor

        - `ip_address: string`

        - `user_agent: string`

        - `unauthenticated_email_address: optional string or null`

          format: email

      - `AnthropicActor object`

        - `type: optional "anthropic_actor"`

          default: anthropic_actor

        - `email_address: optional string or null`

          format: email

      - `SystemActor object`

        Automated background processing performed by Anthropic systems, acting
        without a user or customer credential.

        - `type: optional "system_actor"`

          default: system_actor

        - `service: optional string or null`

          Name of the automated process that performed the action, when known.

      - `AgentActor object`

        An agent acting under its own identity rather than a user's.

        - `type: optional "agent_actor"`

          default: agent_actor

        - `agent_id: string`

          The agent's ID, such as "cagt_01HX...".

      - `AdminAPIKeyActor object`

        - `type: optional "admin_api_key_actor"`

          default: admin_api_key_actor

        - `admin_api_key_id: string`

        - `ip_address: string`

        - `user_agent: string`

      - `ServiceAccountActor object`

        - `type: optional "service_account_actor"`

          default: service_account_actor

        - `ip_address: string`

        - `service_account_id: string`

        - `user_agent: string`

      - `ScimDirectorySyncActor object`

        - `type: optional "scim_directory_sync_actor"`

          default: scim_directory_sync_actor

        - `directory_id: string`

        - `workos_event_id: string`

        - `idp_connection_type: optional string or null`

      - `FederatedIdentityActor object`

        A federated external workload authenticated via a verified OIDC token.

        Carries the verified issuer, subject, and audience claims from the
        presented JWT.

        - `type: optional "federated_identity_actor"`

          default: federated_identity_actor

        - `issuer: string`

        - `subject: string`

        - `audience: optional array of string`

        - `ip_address: optional string or null`

        - `user_agent: optional string or null`

      - `FederatedActor object`

        An external identity asserted by a trusted provider — a cloud-provider
        gateway or a customer-registered federation issuer — acting without an
        Anthropic-provisioned account or service account.

        - `type: optional "federated_actor"`

          default: federated_actor

        - `provider: Aws or Azure or Gcp or Oidc`

          - `Aws object`

            Asserting party: the AWS account the organization is bound to.

            - `type: optional "aws"`

              default: aws

            - `account_id: string`

            - `signed_principal: string`

              The AWS-signed ARN of the IAM principal that requested the token.

          - `Azure object`

            Asserting party: the Azure subscription the organization is bound to.

            - `type: optional "azure"`

              default: azure

            - `subscription_id: string`

          - `Gcp object`

            Asserting party: the GCP project the organization is bound to.

            - `type: optional "gcp"`

              default: gcp

            - `project_number: string`

          - `Oidc object`

            Asserting party: a customer-registered OIDC federation issuer.

            - `type: optional "oidc"`

              default: oidc

            - `issuer: optional string or null`

              The federation issuer's URL. Null when the presented credential failed verification.

        - `ip_address: optional string or null`

        - `subject: optional string or null`

          The provider's verified identifier for the caller; its form depends on the provider.

        - `user_agent: optional string or null`

      - `AttestedDeviceActor object`

        An attested mobile device authenticated via Apple App Attest.

        - `type: optional "attested_device_actor"`

          default: attested_device_actor

        - `external_client_id: string`

        - `kid_hash: string`

        - `ip_address: optional string or null`

        - `user_agent: optional string or null`

    - `id: optional string`

      Unique identifier for the activity e.g. 'activity_abcd1234'

    - `created_at: optional string`

      When this activity occurred.

      format: date-time

    - `organization_id: optional string or null`

      Organization ID this activity is associated with

    - `organization_uuid: optional string or null`

      Organization UUID where the activity occurred. Null when the activity is not tied to an organization (for example, login and logout events or calls to the Compliance API).

  - `OrgSSOConnectionActivated object`

    Organization SSO connection was activated.

    - `type: optional "org_sso_connection_activated"`

      default: org_sso_connection_activated

    - `actor: APIActor or UserActor or UnauthenticatedUserActor or 9 more`

      - `APIActor object`

        - `type: optional "api_actor"`

          default: api_actor

        - `api_key_id: string`

        - `ip_address: string`

        - `user_agent: string`

      - `UserActor object`

        - `type: optional "user_actor"`

          default: user_actor

        - `email_address: string`

          format: email

        - `ip_address: string`

        - `user_agent: string`

        - `user_id: string`

      - `UnauthenticatedUserActor object`

        - `type: optional "unauthenticated_user_actor"`

          default: unauthenticated_user_actor

        - `ip_address: string`

        - `user_agent: string`

        - `unauthenticated_email_address: optional string or null`

          format: email

      - `AnthropicActor object`

        - `type: optional "anthropic_actor"`

          default: anthropic_actor

        - `email_address: optional string or null`

          format: email

      - `SystemActor object`

        Automated background processing performed by Anthropic systems, acting
        without a user or customer credential.

        - `type: optional "system_actor"`

          default: system_actor

        - `service: optional string or null`

          Name of the automated process that performed the action, when known.

      - `AgentActor object`

        An agent acting under its own identity rather than a user's.

        - `type: optional "agent_actor"`

          default: agent_actor

        - `agent_id: string`

          The agent's ID, such as "cagt_01HX...".

      - `AdminAPIKeyActor object`

        - `type: optional "admin_api_key_actor"`

          default: admin_api_key_actor

        - `admin_api_key_id: string`

        - `ip_address: string`

        - `user_agent: string`

      - `ServiceAccountActor object`

        - `type: optional "service_account_actor"`

          default: service_account_actor

        - `ip_address: string`

        - `service_account_id: string`

        - `user_agent: string`

      - `ScimDirectorySyncActor object`

        - `type: optional "scim_directory_sync_actor"`

          default: scim_directory_sync_actor

        - `directory_id: string`

        - `workos_event_id: string`

        - `idp_connection_type: optional string or null`

      - `FederatedIdentityActor object`

        A federated external workload authenticated via a verified OIDC token.

        Carries the verified issuer, subject, and audience claims from the
        presented JWT.

        - `type: optional "federated_identity_actor"`

          default: federated_identity_actor

        - `issuer: string`

        - `subject: string`

        - `audience: optional array of string`

        - `ip_address: optional string or null`

        - `user_agent: optional string or null`

      - `FederatedActor object`

        An external identity asserted by a trusted provider — a cloud-provider
        gateway or a customer-registered federation issuer — acting without an
        Anthropic-provisioned account or service account.

        - `type: optional "federated_actor"`

          default: federated_actor

        - `provider: Aws or Azure or Gcp or Oidc`

          - `Aws object`

            Asserting party: the AWS account the organization is bound to.

            - `type: optional "aws"`

              default: aws

            - `account_id: string`

            - `signed_principal: string`

              The AWS-signed ARN of the IAM principal that requested the token.

          - `Azure object`

            Asserting party: the Azure subscription the organization is bound to.

            - `type: optional "azure"`

              default: azure

            - `subscription_id: string`

          - `Gcp object`

            Asserting party: the GCP project the organization is bound to.

            - `type: optional "gcp"`

              default: gcp

            - `project_number: string`

          - `Oidc object`

            Asserting party: a customer-registered OIDC federation issuer.

            - `type: optional "oidc"`

              default: oidc

            - `issuer: optional string or null`

              The federation issuer's URL. Null when the presented credential failed verification.

        - `ip_address: optional string or null`

        - `subject: optional string or null`

          The provider's verified identifier for the caller; its form depends on the provider.

        - `user_agent: optional string or null`

      - `AttestedDeviceActor object`

        An attested mobile device authenticated via Apple App Attest.

        - `type: optional "attested_device_actor"`

          default: attested_device_actor

        - `external_client_id: string`

        - `kid_hash: string`

        - `ip_address: optional string or null`

        - `user_agent: optional string or null`

    - `id: optional string`

      Unique identifier for the activity e.g. 'activity_abcd1234'

    - `connection_id: optional string or null`

      Identifier of the SSO connection that was activated.

    - `connection_type: optional string or null`

      The type of SSO connection that was activated, e.g. "OktaSAML" or "GenericOIDC".

    - `created_at: optional string`

      When this activity occurred.

      format: date-time

    - `organization_id: optional string or null`

      Organization ID this activity is associated with

    - `organization_uuid: optional string or null`

      Organization UUID where the activity occurred. Null when the activity is not tied to an organization (for example, login and logout events or calls to the Compliance API).

  - `OrgSSOConnectionDeactivated object`

    Organization SSO connection was deactivated.

    - `type: optional "org_sso_connection_deactivated"`

      default: org_sso_connection_deactivated

    - `actor: APIActor or UserActor or UnauthenticatedUserActor or 9 more`

      - `APIActor object`

        - `type: optional "api_actor"`

          default: api_actor

        - `api_key_id: string`

        - `ip_address: string`

        - `user_agent: string`

      - `UserActor object`

        - `type: optional "user_actor"`

          default: user_actor

        - `email_address: string`

          format: email

        - `ip_address: string`

        - `user_agent: string`

        - `user_id: string`

      - `UnauthenticatedUserActor object`

        - `type: optional "unauthenticated_user_actor"`

          default: unauthenticated_user_actor

        - `ip_address: string`

        - `user_agent: string`

        - `unauthenticated_email_address: optional string or null`

          format: email

      - `AnthropicActor object`

        - `type: optional "anthropic_actor"`

          default: anthropic_actor

        - `email_address: optional string or null`

          format: email

      - `SystemActor object`

        Automated background processing performed by Anthropic systems, acting
        without a user or customer credential.

        - `type: optional "system_actor"`

          default: system_actor

        - `service: optional string or null`

          Name of the automated process that performed the action, when known.

      - `AgentActor object`

        An agent acting under its own identity rather than a user's.

        - `type: optional "agent_actor"`

          default: agent_actor

        - `agent_id: string`

          The agent's ID, such as "cagt_01HX...".

      - `AdminAPIKeyActor object`

        - `type: optional "admin_api_key_actor"`

          default: admin_api_key_actor

        - `admin_api_key_id: string`

        - `ip_address: string`

        - `user_agent: string`

      - `ServiceAccountActor object`

        - `type: optional "service_account_actor"`

          default: service_account_actor

        - `ip_address: string`

        - `service_account_id: string`

        - `user_agent: string`

      - `ScimDirectorySyncActor object`

        - `type: optional "scim_directory_sync_actor"`

          default: scim_directory_sync_actor

        - `directory_id: string`

        - `workos_event_id: string`

        - `idp_connection_type: optional string or null`

      - `FederatedIdentityActor object`

        A federated external workload authenticated via a verified OIDC token.

        Carries the verified issuer, subject, and audience claims from the
        presented JWT.

        - `type: optional "federated_identity_actor"`

          default: federated_identity_actor

        - `issuer: string`

        - `subject: string`

        - `audience: optional array of string`

        - `ip_address: optional string or null`

        - `user_agent: optional string or null`

      - `FederatedActor object`

        An external identity asserted by a trusted provider — a cloud-provider
        gateway or a customer-registered federation issuer — acting without an
        Anthropic-provisioned account or service account.

        - `type: optional "federated_actor"`

          default: federated_actor

        - `provider: Aws or Azure or Gcp or Oidc`

          - `Aws object`

            Asserting party: the AWS account the organization is bound to.

            - `type: optional "aws"`

              default: aws

            - `account_id: string`

            - `signed_principal: string`

              The AWS-signed ARN of the IAM principal that requested the token.

          - `Azure object`

            Asserting party: the Azure subscription the organization is bound to.

            - `type: optional "azure"`

              default: azure

            - `subscription_id: string`

          - `Gcp object`

            Asserting party: the GCP project the organization is bound to.

            - `type: optional "gcp"`

              default: gcp

            - `project_number: string`

          - `Oidc object`

            Asserting party: a customer-registered OIDC federation issuer.

            - `type: optional "oidc"`

              default: oidc

            - `issuer: optional string or null`

              The federation issuer's URL. Null when the presented credential failed verification.

        - `ip_address: optional string or null`

        - `subject: optional string or null`

          The provider's verified identifier for the caller; its form depends on the provider.

        - `user_agent: optional string or null`

      - `AttestedDeviceActor object`

        An attested mobile device authenticated via Apple App Attest.

        - `type: optional "attested_device_actor"`

          default: attested_device_actor

        - `external_client_id: string`

        - `kid_hash: string`

        - `ip_address: optional string or null`

        - `user_agent: optional string or null`

    - `id: optional string`

      Unique identifier for the activity e.g. 'activity_abcd1234'

    - `connection_id: optional string or null`

      Identifier of the SSO connection that was deactivated.

    - `created_at: optional string`

      When this activity occurred.

      format: date-time

    - `organization_id: optional string or null`

      Organization ID this activity is associated with

    - `organization_uuid: optional string or null`

      Organization UUID where the activity occurred. Null when the activity is not tied to an organization (for example, login and logout events or calls to the Compliance API).

  - `OrgSSOConnectionDeleted object`

    Organization SSO connection was deleted.

    - `type: optional "org_sso_connection_deleted"`

      default: org_sso_connection_deleted

    - `actor: APIActor or UserActor or UnauthenticatedUserActor or 9 more`

      - `APIActor object`

        - `type: optional "api_actor"`

          default: api_actor

        - `api_key_id: string`

        - `ip_address: string`

        - `user_agent: string`

      - `UserActor object`

        - `type: optional "user_actor"`

          default: user_actor

        - `email_address: string`

          format: email

        - `ip_address: string`

        - `user_agent: string`

        - `user_id: string`

      - `UnauthenticatedUserActor object`

        - `type: optional "unauthenticated_user_actor"`

          default: unauthenticated_user_actor

        - `ip_address: string`

        - `user_agent: string`

        - `unauthenticated_email_address: optional string or null`

          format: email

      - `AnthropicActor object`

        - `type: optional "anthropic_actor"`

          default: anthropic_actor

        - `email_address: optional string or null`

          format: email

      - `SystemActor object`

        Automated background processing performed by Anthropic systems, acting
        without a user or customer credential.

        - `type: optional "system_actor"`

          default: system_actor

        - `service: optional string or null`

          Name of the automated process that performed the action, when known.

      - `AgentActor object`

        An agent acting under its own identity rather than a user's.

        - `type: optional "agent_actor"`

          default: agent_actor

        - `agent_id: string`

          The agent's ID, such as "cagt_01HX...".

      - `AdminAPIKeyActor object`

        - `type: optional "admin_api_key_actor"`

          default: admin_api_key_actor

        - `admin_api_key_id: string`

        - `ip_address: string`

        - `user_agent: string`

      - `ServiceAccountActor object`

        - `type: optional "service_account_actor"`

          default: service_account_actor

        - `ip_address: string`

        - `service_account_id: string`

        - `user_agent: string`

      - `ScimDirectorySyncActor object`

        - `type: optional "scim_directory_sync_actor"`

          default: scim_directory_sync_actor

        - `directory_id: string`

        - `workos_event_id: string`

        - `idp_connection_type: optional string or null`

      - `FederatedIdentityActor object`

        A federated external workload authenticated via a verified OIDC token.

        Carries the verified issuer, subject, and audience claims from the
        presented JWT.

        - `type: optional "federated_identity_actor"`

          default: federated_identity_actor

        - `issuer: string`

        - `subject: string`

        - `audience: optional array of string`

        - `ip_address: optional string or null`

        - `user_agent: optional string or null`

      - `FederatedActor object`

        An external identity asserted by a trusted provider — a cloud-provider
        gateway or a customer-registered federation issuer — acting without an
        Anthropic-provisioned account or service account.

        - `type: optional "federated_actor"`

          default: federated_actor

        - `provider: Aws or Azure or Gcp or Oidc`

          - `Aws object`

            Asserting party: the AWS account the organization is bound to.

            - `type: optional "aws"`

              default: aws

            - `account_id: string`

            - `signed_principal: string`

              The AWS-signed ARN of the IAM principal that requested the token.

          - `Azure object`

            Asserting party: the Azure subscription the organization is bound to.

            - `type: optional "azure"`

              default: azure

            - `subscription_id: string`

          - `Gcp object`

            Asserting party: the GCP project the organization is bound to.

            - `type: optional "gcp"`

              default: gcp

            - `project_number: string`

          - `Oidc object`

            Asserting party: a customer-registered OIDC federation issuer.

            - `type: optional "oidc"`

              default: oidc

            - `issuer: optional string or null`

              The federation issuer's URL. Null when the presented credential failed verification.

        - `ip_address: optional string or null`

        - `subject: optional string or null`

          The provider's verified identifier for the caller; its form depends on the provider.

        - `user_agent: optional string or null`

      - `AttestedDeviceActor object`

        An attested mobile device authenticated via Apple App Attest.

        - `type: optional "attested_device_actor"`

          default: attested_device_actor

        - `external_client_id: string`

        - `kid_hash: string`

        - `ip_address: optional string or null`

        - `user_agent: optional string or null`

    - `id: optional string`

      Unique identifier for the activity e.g. 'activity_abcd1234'

    - `connection_id: optional string or null`

      Identifier of the SSO connection that was deleted.

    - `created_at: optional string`

      When this activity occurred.

      format: date-time

    - `organization_id: optional string or null`

      Organization ID this activity is associated with

    - `organization_uuid: optional string or null`

      Organization UUID where the activity occurred. Null when the activity is not tied to an organization (for example, login and logout events or calls to the Compliance API).

  - `OrgSSOGroupRoleMappingsUpdated object`

    Organization SSO group role mappings were updated.

    - `type: optional "org_sso_group_role_mappings_updated"`

      default: org_sso_group_role_mappings_updated

    - `actor: APIActor or UserActor or UnauthenticatedUserActor or 9 more`

      - `APIActor object`

        - `type: optional "api_actor"`

          default: api_actor

        - `api_key_id: string`

        - `ip_address: string`

        - `user_agent: string`

      - `UserActor object`

        - `type: optional "user_actor"`

          default: user_actor

        - `email_address: string`

          format: email

        - `ip_address: string`

        - `user_agent: string`

        - `user_id: string`

      - `UnauthenticatedUserActor object`

        - `type: optional "unauthenticated_user_actor"`

          default: unauthenticated_user_actor

        - `ip_address: string`

        - `user_agent: string`

        - `unauthenticated_email_address: optional string or null`

          format: email

      - `AnthropicActor object`

        - `type: optional "anthropic_actor"`

          default: anthropic_actor

        - `email_address: optional string or null`

          format: email

      - `SystemActor object`

        Automated background processing performed by Anthropic systems, acting
        without a user or customer credential.

        - `type: optional "system_actor"`

          default: system_actor

        - `service: optional string or null`

          Name of the automated process that performed the action, when known.

      - `AgentActor object`

        An agent acting under its own identity rather than a user's.

        - `type: optional "agent_actor"`

          default: agent_actor

        - `agent_id: string`

          The agent's ID, such as "cagt_01HX...".

      - `AdminAPIKeyActor object`

        - `type: optional "admin_api_key_actor"`

          default: admin_api_key_actor

        - `admin_api_key_id: string`

        - `ip_address: string`

        - `user_agent: string`

      - `ServiceAccountActor object`

        - `type: optional "service_account_actor"`

          default: service_account_actor

        - `ip_address: string`

        - `service_account_id: string`

        - `user_agent: string`

      - `ScimDirectorySyncActor object`

        - `type: optional "scim_directory_sync_actor"`

          default: scim_directory_sync_actor

        - `directory_id: string`

        - `workos_event_id: string`

        - `idp_connection_type: optional string or null`

      - `FederatedIdentityActor object`

        A federated external workload authenticated via a verified OIDC token.

        Carries the verified issuer, subject, and audience claims from the
        presented JWT.

        - `type: optional "federated_identity_actor"`

          default: federated_identity_actor

        - `issuer: string`

        - `subject: string`

        - `audience: optional array of string`

        - `ip_address: optional string or null`

        - `user_agent: optional string or null`

      - `FederatedActor object`

        An external identity asserted by a trusted provider — a cloud-provider
        gateway or a customer-registered federation issuer — acting without an
        Anthropic-provisioned account or service account.

        - `type: optional "federated_actor"`

          default: federated_actor

        - `provider: Aws or Azure or Gcp or Oidc`

          - `Aws object`

            Asserting party: the AWS account the organization is bound to.

            - `type: optional "aws"`

              default: aws

            - `account_id: string`

            - `signed_principal: string`

              The AWS-signed ARN of the IAM principal that requested the token.

          - `Azure object`

            Asserting party: the Azure subscription the organization is bound to.

            - `type: optional "azure"`

              default: azure

            - `subscription_id: string`

          - `Gcp object`

            Asserting party: the GCP project the organization is bound to.

            - `type: optional "gcp"`

              default: gcp

            - `project_number: string`

          - `Oidc object`

            Asserting party: a customer-registered OIDC federation issuer.

            - `type: optional "oidc"`

              default: oidc

            - `issuer: optional string or null`

              The federation issuer's URL. Null when the presented credential failed verification.

        - `ip_address: optional string or null`

        - `subject: optional string or null`

          The provider's verified identifier for the caller; its form depends on the provider.

        - `user_agent: optional string or null`

      - `AttestedDeviceActor object`

        An attested mobile device authenticated via Apple App Attest.

        - `type: optional "attested_device_actor"`

          default: attested_device_actor

        - `external_client_id: string`

        - `kid_hash: string`

        - `ip_address: optional string or null`

        - `user_agent: optional string or null`

    - `id: optional string`

      Unique identifier for the activity e.g. 'activity_abcd1234'

    - `created_at: optional string`

      When this activity occurred.

      format: date-time

    - `organization_id: optional string or null`

      Organization ID this activity is associated with

    - `organization_uuid: optional string or null`

      Organization UUID where the activity occurred. Null when the activity is not tied to an organization (for example, login and logout events or calls to the Compliance API).

  - `OrgSSOProvisioningModeChanged object`

    Organization SSO provisioning mode was changed.

    - `type: optional "org_sso_provisioning_mode_changed"`

      default: org_sso_provisioning_mode_changed

    - `actor: APIActor or UserActor or UnauthenticatedUserActor or 9 more`

      - `APIActor object`

        - `type: optional "api_actor"`

          default: api_actor

        - `api_key_id: string`

        - `ip_address: string`

        - `user_agent: string`

      - `UserActor object`

        - `type: optional "user_actor"`

          default: user_actor

        - `email_address: string`

          format: email

        - `ip_address: string`

        - `user_agent: string`

        - `user_id: string`

      - `UnauthenticatedUserActor object`

        - `type: optional "unauthenticated_user_actor"`

          default: unauthenticated_user_actor

        - `ip_address: string`

        - `user_agent: string`

        - `unauthenticated_email_address: optional string or null`

          format: email

      - `AnthropicActor object`

        - `type: optional "anthropic_actor"`

          default: anthropic_actor

        - `email_address: optional string or null`

          format: email

      - `SystemActor object`

        Automated background processing performed by Anthropic systems, acting
        without a user or customer credential.

        - `type: optional "system_actor"`

          default: system_actor

        - `service: optional string or null`

          Name of the automated process that performed the action, when known.

      - `AgentActor object`

        An agent acting under its own identity rather than a user's.

        - `type: optional "agent_actor"`

          default: agent_actor

        - `agent_id: string`

          The agent's ID, such as "cagt_01HX...".

      - `AdminAPIKeyActor object`

        - `type: optional "admin_api_key_actor"`

          default: admin_api_key_actor

        - `admin_api_key_id: string`

        - `ip_address: string`

        - `user_agent: string`

      - `ServiceAccountActor object`

        - `type: optional "service_account_actor"`

          default: service_account_actor

        - `ip_address: string`

        - `service_account_id: string`

        - `user_agent: string`

      - `ScimDirectorySyncActor object`

        - `type: optional "scim_directory_sync_actor"`

          default: scim_directory_sync_actor

        - `directory_id: string`

        - `workos_event_id: string`

        - `idp_connection_type: optional string or null`

      - `FederatedIdentityActor object`

        A federated external workload authenticated via a verified OIDC token.

        Carries the verified issuer, subject, and audience claims from the
        presented JWT.

        - `type: optional "federated_identity_actor"`

          default: federated_identity_actor

        - `issuer: string`

        - `subject: string`

        - `audience: optional array of string`

        - `ip_address: optional string or null`

        - `user_agent: optional string or null`

      - `FederatedActor object`

        An external identity asserted by a trusted provider — a cloud-provider
        gateway or a customer-registered federation issuer — acting without an
        Anthropic-provisioned account or service account.

        - `type: optional "federated_actor"`

          default: federated_actor

        - `provider: Aws or Azure or Gcp or Oidc`

          - `Aws object`

            Asserting party: the AWS account the organization is bound to.

            - `type: optional "aws"`

              default: aws

            - `account_id: string`

            - `signed_principal: string`

              The AWS-signed ARN of the IAM principal that requested the token.

          - `Azure object`

            Asserting party: the Azure subscription the organization is bound to.

            - `type: optional "azure"`

              default: azure

            - `subscription_id: string`

          - `Gcp object`

            Asserting party: the GCP project the organization is bound to.

            - `type: optional "gcp"`

              default: gcp

            - `project_number: string`

          - `Oidc object`

            Asserting party: a customer-registered OIDC federation issuer.

            - `type: optional "oidc"`

              default: oidc

            - `issuer: optional string or null`

              The federation issuer's URL. Null when the presented credential failed verification.

        - `ip_address: optional string or null`

        - `subject: optional string or null`

          The provider's verified identifier for the caller; its form depends on the provider.

        - `user_agent: optional string or null`

      - `AttestedDeviceActor object`

        An attested mobile device authenticated via Apple App Attest.

        - `type: optional "attested_device_actor"`

          default: attested_device_actor

        - `external_client_id: string`

        - `kid_hash: string`

        - `ip_address: optional string or null`

        - `user_agent: optional string or null`

    - `id: optional string`

      Unique identifier for the activity e.g. 'activity_abcd1234'

    - `created_at: optional string`

      When this activity occurred.

      format: date-time

    - `new_mode: optional string or null`

      The SSO provisioning mode after this change, e.g. "LOGIN_ONLY", "JIT_PERMISSIVE", "JIT_ADVANCED", "SCIM_PERMISSIVE", or "SCIM_ADVANCED".

    - `organization_id: optional string or null`

      Organization ID this activity is associated with

    - `organization_uuid: optional string or null`

      Organization UUID where the activity occurred. Null when the activity is not tied to an organization (for example, login and logout events or calls to the Compliance API).

    - `previous_mode: optional string or null`

      The SSO provisioning mode before this change, e.g. "LOGIN_ONLY", "JIT_PERMISSIVE", "JIT_ADVANCED", "SCIM_PERMISSIVE", or "SCIM_ADVANCED".

  - `OrgSSOScimWelcomeEmailToggled object`

    Organization SCIM-provisioned welcome email was toggled.

    - `type: optional "org_sso_scim_welcome_email_toggled"`

      default: org_sso_scim_welcome_email_toggled

    - `actor: APIActor or UserActor or UnauthenticatedUserActor or 9 more`

      - `APIActor object`

        - `type: optional "api_actor"`

          default: api_actor

        - `api_key_id: string`

        - `ip_address: string`

        - `user_agent: string`

      - `UserActor object`

        - `type: optional "user_actor"`

          default: user_actor

        - `email_address: string`

          format: email

        - `ip_address: string`

        - `user_agent: string`

        - `user_id: string`

      - `UnauthenticatedUserActor object`

        - `type: optional "unauthenticated_user_actor"`

          default: unauthenticated_user_actor

        - `ip_address: string`

        - `user_agent: string`

        - `unauthenticated_email_address: optional string or null`

          format: email

      - `AnthropicActor object`

        - `type: optional "anthropic_actor"`

          default: anthropic_actor

        - `email_address: optional string or null`

          format: email

      - `SystemActor object`

        Automated background processing performed by Anthropic systems, acting
        without a user or customer credential.

        - `type: optional "system_actor"`

          default: system_actor

        - `service: optional string or null`

          Name of the automated process that performed the action, when known.

      - `AgentActor object`

        An agent acting under its own identity rather than a user's.

        - `type: optional "agent_actor"`

          default: agent_actor

        - `agent_id: string`

          The agent's ID, such as "cagt_01HX...".

      - `AdminAPIKeyActor object`

        - `type: optional "admin_api_key_actor"`

          default: admin_api_key_actor

        - `admin_api_key_id: string`

        - `ip_address: string`

        - `user_agent: string`

      - `ServiceAccountActor object`

        - `type: optional "service_account_actor"`

          default: service_account_actor

        - `ip_address: string`

        - `service_account_id: string`

        - `user_agent: string`

      - `ScimDirectorySyncActor object`

        - `type: optional "scim_directory_sync_actor"`

          default: scim_directory_sync_actor

        - `directory_id: string`

        - `workos_event_id: string`

        - `idp_connection_type: optional string or null`

      - `FederatedIdentityActor object`

        A federated external workload authenticated via a verified OIDC token.

        Carries the verified issuer, subject, and audience claims from the
        presented JWT.

        - `type: optional "federated_identity_actor"`

          default: federated_identity_actor

        - `issuer: string`

        - `subject: string`

        - `audience: optional array of string`

        - `ip_address: optional string or null`

        - `user_agent: optional string or null`

      - `FederatedActor object`

        An external identity asserted by a trusted provider — a cloud-provider
        gateway or a customer-registered federation issuer — acting without an
        Anthropic-provisioned account or service account.

        - `type: optional "federated_actor"`

          default: federated_actor

        - `provider: Aws or Azure or Gcp or Oidc`

          - `Aws object`

            Asserting party: the AWS account the organization is bound to.

            - `type: optional "aws"`

              default: aws

            - `account_id: string`

            - `signed_principal: string`

              The AWS-signed ARN of the IAM principal that requested the token.

          - `Azure object`

            Asserting party: the Azure subscription the organization is bound to.

            - `type: optional "azure"`

              default: azure

            - `subscription_id: string`

          - `Gcp object`

            Asserting party: the GCP project the organization is bound to.

            - `type: optional "gcp"`

              default: gcp

            - `project_number: string`

          - `Oidc object`

            Asserting party: a customer-registered OIDC federation issuer.

            - `type: optional "oidc"`

              default: oidc

            - `issuer: optional string or null`

              The federation issuer's URL. Null when the presented credential failed verification.

        - `ip_address: optional string or null`

        - `subject: optional string or null`

          The provider's verified identifier for the caller; its form depends on the provider.

        - `user_agent: optional string or null`

      - `AttestedDeviceActor object`

        An attested mobile device authenticated via Apple App Attest.

        - `type: optional "attested_device_actor"`

          default: attested_device_actor

        - `external_client_id: string`

        - `kid_hash: string`

        - `ip_address: optional string or null`

        - `user_agent: optional string or null`

    - `enabled: boolean`

      Whether the SCIM welcome email is enabled after this change.

    - `id: optional string`

      Unique identifier for the activity e.g. 'activity_abcd1234'

    - `created_at: optional string`

      When this activity occurred.

      format: date-time

    - `organization_id: optional string or null`

      Organization ID this activity is associated with

    - `organization_uuid: optional string or null`

      Organization UUID where the activity occurred. Null when the activity is not tied to an organization (for example, login and logout events or calls to the Compliance API).

    - `previous_enabled: optional boolean or null`

      Whether the SCIM welcome email was enabled before this change.

  - `OrgSSOSeatTierAssignmentToggled object`

    Organization SSO seat tier assignment was toggled.

    - `type: optional "org_sso_seat_tier_assignment_toggled"`

      default: org_sso_seat_tier_assignment_toggled

    - `actor: APIActor or UserActor or UnauthenticatedUserActor or 9 more`

      - `APIActor object`

        - `type: optional "api_actor"`

          default: api_actor

        - `api_key_id: string`

        - `ip_address: string`

        - `user_agent: string`

      - `UserActor object`

        - `type: optional "user_actor"`

          default: user_actor

        - `email_address: string`

          format: email

        - `ip_address: string`

        - `user_agent: string`

        - `user_id: string`

      - `UnauthenticatedUserActor object`

        - `type: optional "unauthenticated_user_actor"`

          default: unauthenticated_user_actor

        - `ip_address: string`

        - `user_agent: string`

        - `unauthenticated_email_address: optional string or null`

          format: email

      - `AnthropicActor object`

        - `type: optional "anthropic_actor"`

          default: anthropic_actor

        - `email_address: optional string or null`

          format: email

      - `SystemActor object`

        Automated background processing performed by Anthropic systems, acting
        without a user or customer credential.

        - `type: optional "system_actor"`

          default: system_actor

        - `service: optional string or null`

          Name of the automated process that performed the action, when known.

      - `AgentActor object`

        An agent acting under its own identity rather than a user's.

        - `type: optional "agent_actor"`

          default: agent_actor

        - `agent_id: string`

          The agent's ID, such as "cagt_01HX...".

      - `AdminAPIKeyActor object`

        - `type: optional "admin_api_key_actor"`

          default: admin_api_key_actor

        - `admin_api_key_id: string`

        - `ip_address: string`

        - `user_agent: string`

      - `ServiceAccountActor object`

        - `type: optional "service_account_actor"`

          default: service_account_actor

        - `ip_address: string`

        - `service_account_id: string`

        - `user_agent: string`

      - `ScimDirectorySyncActor object`

        - `type: optional "scim_directory_sync_actor"`

          default: scim_directory_sync_actor

        - `directory_id: string`

        - `workos_event_id: string`

        - `idp_connection_type: optional string or null`

      - `FederatedIdentityActor object`

        A federated external workload authenticated via a verified OIDC token.

        Carries the verified issuer, subject, and audience claims from the
        presented JWT.

        - `type: optional "federated_identity_actor"`

          default: federated_identity_actor

        - `issuer: string`

        - `subject: string`

        - `audience: optional array of string`

        - `ip_address: optional string or null`

        - `user_agent: optional string or null`

      - `FederatedActor object`

        An external identity asserted by a trusted provider — a cloud-provider
        gateway or a customer-registered federation issuer — acting without an
        Anthropic-provisioned account or service account.

        - `type: optional "federated_actor"`

          default: federated_actor

        - `provider: Aws or Azure or Gcp or Oidc`

          - `Aws object`

            Asserting party: the AWS account the organization is bound to.

            - `type: optional "aws"`

              default: aws

            - `account_id: string`

            - `signed_principal: string`

              The AWS-signed ARN of the IAM principal that requested the token.

          - `Azure object`

            Asserting party: the Azure subscription the organization is bound to.

            - `type: optional "azure"`

              default: azure

            - `subscription_id: string`

          - `Gcp object`

            Asserting party: the GCP project the organization is bound to.

            - `type: optional "gcp"`

              default: gcp

            - `project_number: string`

          - `Oidc object`

            Asserting party: a customer-registered OIDC federation issuer.

            - `type: optional "oidc"`

              default: oidc

            - `issuer: optional string or null`

              The federation issuer's URL. Null when the presented credential failed verification.

        - `ip_address: optional string or null`

        - `subject: optional string or null`

          The provider's verified identifier for the caller; its form depends on the provider.

        - `user_agent: optional string or null`

      - `AttestedDeviceActor object`

        An attested mobile device authenticated via Apple App Attest.

        - `type: optional "attested_device_actor"`

          default: attested_device_actor

        - `external_client_id: string`

        - `kid_hash: string`

        - `ip_address: optional string or null`

        - `user_agent: optional string or null`

    - `enabled: boolean`

      Whether SSO seat tier assignment is enabled after this change.

    - `id: optional string`

      Unique identifier for the activity e.g. 'activity_abcd1234'

    - `created_at: optional string`

      When this activity occurred.

      format: date-time

    - `organization_id: optional string or null`

      Organization ID this activity is associated with

    - `organization_uuid: optional string or null`

      Organization UUID where the activity occurred. Null when the activity is not tied to an organization (for example, login and logout events or calls to the Compliance API).

    - `previous_enabled: optional boolean or null`

      Whether SSO seat tier assignment was enabled before this change.

  - `OrgSSOSeatTierMappingsUpdated object`

    Organization SSO seat tier mappings were updated.

    - `type: optional "org_sso_seat_tier_mappings_updated"`

      default: org_sso_seat_tier_mappings_updated

    - `actor: APIActor or UserActor or UnauthenticatedUserActor or 9 more`

      - `APIActor object`

        - `type: optional "api_actor"`

          default: api_actor

        - `api_key_id: string`

        - `ip_address: string`

        - `user_agent: string`

      - `UserActor object`

        - `type: optional "user_actor"`

          default: user_actor

        - `email_address: string`

          format: email

        - `ip_address: string`

        - `user_agent: string`

        - `user_id: string`

      - `UnauthenticatedUserActor object`

        - `type: optional "unauthenticated_user_actor"`

          default: unauthenticated_user_actor

        - `ip_address: string`

        - `user_agent: string`

        - `unauthenticated_email_address: optional string or null`

          format: email

      - `AnthropicActor object`

        - `type: optional "anthropic_actor"`

          default: anthropic_actor

        - `email_address: optional string or null`

          format: email

      - `SystemActor object`

        Automated background processing performed by Anthropic systems, acting
        without a user or customer credential.

        - `type: optional "system_actor"`

          default: system_actor

        - `service: optional string or null`

          Name of the automated process that performed the action, when known.

      - `AgentActor object`

        An agent acting under its own identity rather than a user's.

        - `type: optional "agent_actor"`

          default: agent_actor

        - `agent_id: string`

          The agent's ID, such as "cagt_01HX...".

      - `AdminAPIKeyActor object`

        - `type: optional "admin_api_key_actor"`

          default: admin_api_key_actor

        - `admin_api_key_id: string`

        - `ip_address: string`

        - `user_agent: string`

      - `ServiceAccountActor object`

        - `type: optional "service_account_actor"`

          default: service_account_actor

        - `ip_address: string`

        - `service_account_id: string`

        - `user_agent: string`

      - `ScimDirectorySyncActor object`

        - `type: optional "scim_directory_sync_actor"`

          default: scim_directory_sync_actor

        - `directory_id: string`

        - `workos_event_id: string`

        - `idp_connection_type: optional string or null`

      - `FederatedIdentityActor object`

        A federated external workload authenticated via a verified OIDC token.

        Carries the verified issuer, subject, and audience claims from the
        presented JWT.

        - `type: optional "federated_identity_actor"`

          default: federated_identity_actor

        - `issuer: string`

        - `subject: string`

        - `audience: optional array of string`

        - `ip_address: optional string or null`

        - `user_agent: optional string or null`

      - `FederatedActor object`

        An external identity asserted by a trusted provider — a cloud-provider
        gateway or a customer-registered federation issuer — acting without an
        Anthropic-provisioned account or service account.

        - `type: optional "federated_actor"`

          default: federated_actor

        - `provider: Aws or Azure or Gcp or Oidc`

          - `Aws object`

            Asserting party: the AWS account the organization is bound to.

            - `type: optional "aws"`

              default: aws

            - `account_id: string`

            - `signed_principal: string`

              The AWS-signed ARN of the IAM principal that requested the token.

          - `Azure object`

            Asserting party: the Azure subscription the organization is bound to.

            - `type: optional "azure"`

              default: azure

            - `subscription_id: string`

          - `Gcp object`

            Asserting party: the GCP project the organization is bound to.

            - `type: optional "gcp"`

              default: gcp

            - `project_number: string`

          - `Oidc object`

            Asserting party: a customer-registered OIDC federation issuer.

            - `type: optional "oidc"`

              default: oidc

            - `issuer: optional string or null`

              The federation issuer's URL. Null when the presented credential failed verification.

        - `ip_address: optional string or null`

        - `subject: optional string or null`

          The provider's verified identifier for the caller; its form depends on the provider.

        - `user_agent: optional string or null`

      - `AttestedDeviceActor object`

        An attested mobile device authenticated via Apple App Attest.

        - `type: optional "attested_device_actor"`

          default: attested_device_actor

        - `external_client_id: string`

        - `kid_hash: string`

        - `ip_address: optional string or null`

        - `user_agent: optional string or null`

    - `id: optional string`

      Unique identifier for the activity e.g. 'activity_abcd1234'

    - `created_at: optional string`

      When this activity occurred.

      format: date-time

    - `current_mappings: optional array of object or null`

      Identity provider group to seat tier mappings after this change.

      - `idp_group_name: string`

        Name of the identity provider group.

      - `seat_tier: optional string or null`

        Seat tier assigned to members of the identity provider group, or null if the mapping assigns no seat.

    - `organization_id: optional string or null`

      Organization ID this activity is associated with

    - `organization_uuid: optional string or null`

      Organization UUID where the activity occurred. Null when the activity is not tied to an organization (for example, login and logout events or calls to the Compliance API).

    - `previous_mappings: optional array of object or null`

      Identity provider group to seat tier mappings before this change.

      - `idp_group_name: string`

        Name of the identity provider group.

      - `seat_tier: optional string or null`

        Seat tier assigned to members of the identity provider group, or null if the mapping assigns no seat.

  - `OrgSSOToggled object`

    Organization SSO was toggled on or off.

    - `type: optional "org_sso_toggled"`

      default: org_sso_toggled

    - `actor: APIActor or UserActor or UnauthenticatedUserActor or 9 more`

      - `APIActor object`

        - `type: optional "api_actor"`

          default: api_actor

        - `api_key_id: string`

        - `ip_address: string`

        - `user_agent: string`

      - `UserActor object`

        - `type: optional "user_actor"`

          default: user_actor

        - `email_address: string`

          format: email

        - `ip_address: string`

        - `user_agent: string`

        - `user_id: string`

      - `UnauthenticatedUserActor object`

        - `type: optional "unauthenticated_user_actor"`

          default: unauthenticated_user_actor

        - `ip_address: string`

        - `user_agent: string`

        - `unauthenticated_email_address: optional string or null`

          format: email

      - `AnthropicActor object`

        - `type: optional "anthropic_actor"`

          default: anthropic_actor

        - `email_address: optional string or null`

          format: email

      - `SystemActor object`

        Automated background processing performed by Anthropic systems, acting
        without a user or customer credential.

        - `type: optional "system_actor"`

          default: system_actor

        - `service: optional string or null`

          Name of the automated process that performed the action, when known.

      - `AgentActor object`

        An agent acting under its own identity rather than a user's.

        - `type: optional "agent_actor"`

          default: agent_actor

        - `agent_id: string`

          The agent's ID, such as "cagt_01HX...".

      - `AdminAPIKeyActor object`

        - `type: optional "admin_api_key_actor"`

          default: admin_api_key_actor

        - `admin_api_key_id: string`

        - `ip_address: string`

        - `user_agent: string`

      - `ServiceAccountActor object`

        - `type: optional "service_account_actor"`

          default: service_account_actor

        - `ip_address: string`

        - `service_account_id: string`

        - `user_agent: string`

      - `ScimDirectorySyncActor object`

        - `type: optional "scim_directory_sync_actor"`

          default: scim_directory_sync_actor

        - `directory_id: string`

        - `workos_event_id: string`

        - `idp_connection_type: optional string or null`

      - `FederatedIdentityActor object`

        A federated external workload authenticated via a verified OIDC token.

        Carries the verified issuer, subject, and audience claims from the
        presented JWT.

        - `type: optional "federated_identity_actor"`

          default: federated_identity_actor

        - `issuer: string`

        - `subject: string`

        - `audience: optional array of string`

        - `ip_address: optional string or null`

        - `user_agent: optional string or null`

      - `FederatedActor object`

        An external identity asserted by a trusted provider — a cloud-provider
        gateway or a customer-registered federation issuer — acting without an
        Anthropic-provisioned account or service account.

        - `type: optional "federated_actor"`

          default: federated_actor

        - `provider: Aws or Azure or Gcp or Oidc`

          - `Aws object`

            Asserting party: the AWS account the organization is bound to.

            - `type: optional "aws"`

              default: aws

            - `account_id: string`

            - `signed_principal: string`

              The AWS-signed ARN of the IAM principal that requested the token.

          - `Azure object`

            Asserting party: the Azure subscription the organization is bound to.

            - `type: optional "azure"`

              default: azure

            - `subscription_id: string`

          - `Gcp object`

            Asserting party: the GCP project the organization is bound to.

            - `type: optional "gcp"`

              default: gcp

            - `project_number: string`

          - `Oidc object`

            Asserting party: a customer-registered OIDC federation issuer.

            - `type: optional "oidc"`

              default: oidc

            - `issuer: optional string or null`

              The federation issuer's URL. Null when the presented credential failed verification.

        - `ip_address: optional string or null`

        - `subject: optional string or null`

          The provider's verified identifier for the caller; its form depends on the provider.

        - `user_agent: optional string or null`

      - `AttestedDeviceActor object`

        An attested mobile device authenticated via Apple App Attest.

        - `type: optional "attested_device_actor"`

          default: attested_device_actor

        - `external_client_id: string`

        - `kid_hash: string`

        - `ip_address: optional string or null`

        - `user_agent: optional string or null`

    - `enabled: boolean`

      Whether SSO login is enforced after this change.

    - `id: optional string`

      Unique identifier for the activity e.g. 'activity_abcd1234'

    - `created_at: optional string`

      When this activity occurred.

      format: date-time

    - `organization_id: optional string or null`

      Organization ID this activity is associated with

    - `organization_uuid: optional string or null`

      Organization UUID where the activity occurred. Null when the activity is not tied to an organization (for example, login and logout events or calls to the Compliance API).

  - `OrgSecurityControlAttestationUpdated object`

    The organization's attestation for a security control was recorded, changed, renewed or cleared by an administrator, or was ended automatically.

    - `type: optional "org_security_control_attestation_updated"`

      default: org_security_control_attestation_updated

    - `action: "attested" or "changed" or "cleared" or 3 more`

      What happened to the attestation.

      - `"attested"`

        An administrator recorded an attestation for a control that had none.

      - `"changed"`

        An administrator replaced the attestation, either with another status or, when `status` and `previous_status` are equal, with the same status, as with `renewed`.

      - `"cleared"`

        An administrator removed the attestation.

      - `"lapsed"`

        The attestation was ended automatically, not by an administrator. This activity can be later than the change that ended the attestation, and a change that could end an attestation was not always followed by this activity.

      - `"renewed"`

        An administrator saved the attestation again with the same status. Such a save can also be recorded as `changed`.

      - `"unspecified"`

        Not used. No activity is recorded with this value.

    - `actor: APIActor or UserActor or UnauthenticatedUserActor or 9 more`

      - `APIActor object`

        - `type: optional "api_actor"`

          default: api_actor

        - `api_key_id: string`

        - `ip_address: string`

        - `user_agent: string`

      - `UserActor object`

        - `type: optional "user_actor"`

          default: user_actor

        - `email_address: string`

          format: email

        - `ip_address: string`

        - `user_agent: string`

        - `user_id: string`

      - `UnauthenticatedUserActor object`

        - `type: optional "unauthenticated_user_actor"`

          default: unauthenticated_user_actor

        - `ip_address: string`

        - `user_agent: string`

        - `unauthenticated_email_address: optional string or null`

          format: email

      - `AnthropicActor object`

        - `type: optional "anthropic_actor"`

          default: anthropic_actor

        - `email_address: optional string or null`

          format: email

      - `SystemActor object`

        Automated background processing performed by Anthropic systems, acting
        without a user or customer credential.

        - `type: optional "system_actor"`

          default: system_actor

        - `service: optional string or null`

          Name of the automated process that performed the action, when known.

      - `AgentActor object`

        An agent acting under its own identity rather than a user's.

        - `type: optional "agent_actor"`

          default: agent_actor

        - `agent_id: string`

          The agent's ID, such as "cagt_01HX...".

      - `AdminAPIKeyActor object`

        - `type: optional "admin_api_key_actor"`

          default: admin_api_key_actor

        - `admin_api_key_id: string`

        - `ip_address: string`

        - `user_agent: string`

      - `ServiceAccountActor object`

        - `type: optional "service_account_actor"`

          default: service_account_actor

        - `ip_address: string`

        - `service_account_id: string`

        - `user_agent: string`

      - `ScimDirectorySyncActor object`

        - `type: optional "scim_directory_sync_actor"`

          default: scim_directory_sync_actor

        - `directory_id: string`

        - `workos_event_id: string`

        - `idp_connection_type: optional string or null`

      - `FederatedIdentityActor object`

        A federated external workload authenticated via a verified OIDC token.

        Carries the verified issuer, subject, and audience claims from the
        presented JWT.

        - `type: optional "federated_identity_actor"`

          default: federated_identity_actor

        - `issuer: string`

        - `subject: string`

        - `audience: optional array of string`

        - `ip_address: optional string or null`

        - `user_agent: optional string or null`

      - `FederatedActor object`

        An external identity asserted by a trusted provider — a cloud-provider
        gateway or a customer-registered federation issuer — acting without an
        Anthropic-provisioned account or service account.

        - `type: optional "federated_actor"`

          default: federated_actor

        - `provider: Aws or Azure or Gcp or Oidc`

          - `Aws object`

            Asserting party: the AWS account the organization is bound to.

            - `type: optional "aws"`

              default: aws

            - `account_id: string`

            - `signed_principal: string`

              The AWS-signed ARN of the IAM principal that requested the token.

          - `Azure object`

            Asserting party: the Azure subscription the organization is bound to.

            - `type: optional "azure"`

              default: azure

            - `subscription_id: string`

          - `Gcp object`

            Asserting party: the GCP project the organization is bound to.

            - `type: optional "gcp"`

              default: gcp

            - `project_number: string`

          - `Oidc object`

            Asserting party: a customer-registered OIDC federation issuer.

            - `type: optional "oidc"`

              default: oidc

            - `issuer: optional string or null`

              The federation issuer's URL. Null when the presented credential failed verification.

        - `ip_address: optional string or null`

        - `subject: optional string or null`

          The provider's verified identifier for the caller; its form depends on the provider.

        - `user_agent: optional string or null`

      - `AttestedDeviceActor object`

        An attested mobile device authenticated via Apple App Attest.

        - `type: optional "attested_device_actor"`

          default: attested_device_actor

        - `external_client_id: string`

        - `kid_hash: string`

        - `ip_address: optional string or null`

        - `user_agent: optional string or null`

    - `control: string`

      The identifier of the security control the attestation applies to, for example "oauth_conditional_access".

    - `id: optional string`

      Unique identifier for the activity e.g. 'activity_abcd1234'

    - `created_at: optional string`

      When this activity occurred.

      format: date-time

    - `organization_id: optional string or null`

      Organization ID this activity is associated with

    - `organization_uuid: optional string or null`

      Organization UUID where the activity occurred. Null when the activity is not tied to an organization (for example, login and logout events or calls to the Compliance API).

    - `previous_status: optional "accepted_risk" or "completed" or "control_failed" or "unspecified" or null`

      The status before this change; absent when action is "attested".

      - `"accepted_risk"`

        An administrator attested that the organization accepts the risk of not meeting the control.

      - `"completed"`

        An administrator attested that the organization meets the control.

      - `"control_failed"`

        An administrator attested that the organization does not meet the control.

      - `"unspecified"`

        Not used. No activity is recorded with this value.

    - `review_date: optional string or null`

      The UTC day (ISO 8601 date) on which the attestation was due to stop taking effect; absent when it had no end date or was cleared.

    - `status: optional "accepted_risk" or "completed" or "control_failed" or "unspecified" or null`

      The attested status; absent when the attestation was cleared.

      - `"accepted_risk"`

        An administrator attested that the organization accepts the risk of not meeting the control.

      - `"completed"`

        An administrator attested that the organization meets the control.

      - `"control_failed"`

        An administrator attested that the organization does not meet the control.

      - `"unspecified"`

        Not used. No activity is recorded with this value.

  - `OrgSyncDeletingSynchronizedFilesStarted object`

    Organization started deleting synchronized files.

    - `type: optional "org_sync_deleting_synchronized_files_started"`

      default: org_sync_deleting_synchronized_files_started

    - `actor: APIActor or UserActor or UnauthenticatedUserActor or 9 more`

      - `APIActor object`

        - `type: optional "api_actor"`

          default: api_actor

        - `api_key_id: string`

        - `ip_address: string`

        - `user_agent: string`

      - `UserActor object`

        - `type: optional "user_actor"`

          default: user_actor

        - `email_address: string`

          format: email

        - `ip_address: string`

        - `user_agent: string`

        - `user_id: string`

      - `UnauthenticatedUserActor object`

        - `type: optional "unauthenticated_user_actor"`

          default: unauthenticated_user_actor

        - `ip_address: string`

        - `user_agent: string`

        - `unauthenticated_email_address: optional string or null`

          format: email

      - `AnthropicActor object`

        - `type: optional "anthropic_actor"`

          default: anthropic_actor

        - `email_address: optional string or null`

          format: email

      - `SystemActor object`

        Automated background processing performed by Anthropic systems, acting
        without a user or customer credential.

        - `type: optional "system_actor"`

          default: system_actor

        - `service: optional string or null`

          Name of the automated process that performed the action, when known.

      - `AgentActor object`

        An agent acting under its own identity rather than a user's.

        - `type: optional "agent_actor"`

          default: agent_actor

        - `agent_id: string`

          The agent's ID, such as "cagt_01HX...".

      - `AdminAPIKeyActor object`

        - `type: optional "admin_api_key_actor"`

          default: admin_api_key_actor

        - `admin_api_key_id: string`

        - `ip_address: string`

        - `user_agent: string`

      - `ServiceAccountActor object`

        - `type: optional "service_account_actor"`

          default: service_account_actor

        - `ip_address: string`

        - `service_account_id: string`

        - `user_agent: string`

      - `ScimDirectorySyncActor object`

        - `type: optional "scim_directory_sync_actor"`

          default: scim_directory_sync_actor

        - `directory_id: string`

        - `workos_event_id: string`

        - `idp_connection_type: optional string or null`

      - `FederatedIdentityActor object`

        A federated external workload authenticated via a verified OIDC token.

        Carries the verified issuer, subject, and audience claims from the
        presented JWT.

        - `type: optional "federated_identity_actor"`

          default: federated_identity_actor

        - `issuer: string`

        - `subject: string`

        - `audience: optional array of string`

        - `ip_address: optional string or null`

        - `user_agent: optional string or null`

      - `FederatedActor object`

        An external identity asserted by a trusted provider — a cloud-provider
        gateway or a customer-registered federation issuer — acting without an
        Anthropic-provisioned account or service account.

        - `type: optional "federated_actor"`

          default: federated_actor

        - `provider: Aws or Azure or Gcp or Oidc`

          - `Aws object`

            Asserting party: the AWS account the organization is bound to.

            - `type: optional "aws"`

              default: aws

            - `account_id: string`

            - `signed_principal: string`

              The AWS-signed ARN of the IAM principal that requested the token.

          - `Azure object`

            Asserting party: the Azure subscription the organization is bound to.

            - `type: optional "azure"`

              default: azure

            - `subscription_id: string`

          - `Gcp object`

            Asserting party: the GCP project the organization is bound to.

            - `type: optional "gcp"`

              default: gcp

            - `project_number: string`

          - `Oidc object`

            Asserting party: a customer-registered OIDC federation issuer.

            - `type: optional "oidc"`

              default: oidc

            - `issuer: optional string or null`

              The federation issuer's URL. Null when the presented credential failed verification.

        - `ip_address: optional string or null`

        - `subject: optional string or null`

          The provider's verified identifier for the caller; its form depends on the provider.

        - `user_agent: optional string or null`

      - `AttestedDeviceActor object`

        An attested mobile device authenticated via Apple App Attest.

        - `type: optional "attested_device_actor"`

          default: attested_device_actor

        - `external_client_id: string`

        - `kid_hash: string`

        - `ip_address: optional string or null`

        - `user_agent: optional string or null`

    - `id: optional string`

      Unique identifier for the activity e.g. 'activity_abcd1234'

    - `created_at: optional string`

      When this activity occurred.

      format: date-time

    - `organization_id: optional string or null`

      Organization ID this activity is associated with

    - `organization_uuid: optional string or null`

      Organization UUID where the activity occurred. Null when the activity is not tied to an organization (for example, login and logout events or calls to the Compliance API).

  - `OrgSyncSynchronizedFilesDeleted object`

    Organization synchronized files were deleted.

    - `type: optional "org_sync_synchronized_files_deleted"`

      default: org_sync_synchronized_files_deleted

    - `actor: APIActor or UserActor or UnauthenticatedUserActor or 9 more`

      - `APIActor object`

        - `type: optional "api_actor"`

          default: api_actor

        - `api_key_id: string`

        - `ip_address: string`

        - `user_agent: string`

      - `UserActor object`

        - `type: optional "user_actor"`

          default: user_actor

        - `email_address: string`

          format: email

        - `ip_address: string`

        - `user_agent: string`

        - `user_id: string`

      - `UnauthenticatedUserActor object`

        - `type: optional "unauthenticated_user_actor"`

          default: unauthenticated_user_actor

        - `ip_address: string`

        - `user_agent: string`

        - `unauthenticated_email_address: optional string or null`

          format: email

      - `AnthropicActor object`

        - `type: optional "anthropic_actor"`

          default: anthropic_actor

        - `email_address: optional string or null`

          format: email

      - `SystemActor object`

        Automated background processing performed by Anthropic systems, acting
        without a user or customer credential.

        - `type: optional "system_actor"`

          default: system_actor

        - `service: optional string or null`

          Name of the automated process that performed the action, when known.

      - `AgentActor object`

        An agent acting under its own identity rather than a user's.

        - `type: optional "agent_actor"`

          default: agent_actor

        - `agent_id: string`

          The agent's ID, such as "cagt_01HX...".

      - `AdminAPIKeyActor object`

        - `type: optional "admin_api_key_actor"`

          default: admin_api_key_actor

        - `admin_api_key_id: string`

        - `ip_address: string`

        - `user_agent: string`

      - `ServiceAccountActor object`

        - `type: optional "service_account_actor"`

          default: service_account_actor

        - `ip_address: string`

        - `service_account_id: string`

        - `user_agent: string`

      - `ScimDirectorySyncActor object`

        - `type: optional "scim_directory_sync_actor"`

          default: scim_directory_sync_actor

        - `directory_id: string`

        - `workos_event_id: string`

        - `idp_connection_type: optional string or null`

      - `FederatedIdentityActor object`

        A federated external workload authenticated via a verified OIDC token.

        Carries the verified issuer, subject, and audience claims from the
        presented JWT.

        - `type: optional "federated_identity_actor"`

          default: federated_identity_actor

        - `issuer: string`

        - `subject: string`

        - `audience: optional array of string`

        - `ip_address: optional string or null`

        - `user_agent: optional string or null`

      - `FederatedActor object`

        An external identity asserted by a trusted provider — a cloud-provider
        gateway or a customer-registered federation issuer — acting without an
        Anthropic-provisioned account or service account.

        - `type: optional "federated_actor"`

          default: federated_actor

        - `provider: Aws or Azure or Gcp or Oidc`

          - `Aws object`

            Asserting party: the AWS account the organization is bound to.

            - `type: optional "aws"`

              default: aws

            - `account_id: string`

            - `signed_principal: string`

              The AWS-signed ARN of the IAM principal that requested the token.

          - `Azure object`

            Asserting party: the Azure subscription the organization is bound to.

            - `type: optional "azure"`

              default: azure

            - `subscription_id: string`

          - `Gcp object`

            Asserting party: the GCP project the organization is bound to.

            - `type: optional "gcp"`

              default: gcp

            - `project_number: string`

          - `Oidc object`

            Asserting party: a customer-registered OIDC federation issuer.

            - `type: optional "oidc"`

              default: oidc

            - `issuer: optional string or null`

              The federation issuer's URL. Null when the presented credential failed verification.

        - `ip_address: optional string or null`

        - `subject: optional string or null`

          The provider's verified identifier for the caller; its form depends on the provider.

        - `user_agent: optional string or null`

      - `AttestedDeviceActor object`

        An attested mobile device authenticated via Apple App Attest.

        - `type: optional "attested_device_actor"`

          default: attested_device_actor

        - `external_client_id: string`

        - `kid_hash: string`

        - `ip_address: optional string or null`

        - `user_agent: optional string or null`

    - `id: optional string`

      Unique identifier for the activity e.g. 'activity_abcd1234'

    - `created_at: optional string`

      When this activity occurred.

      format: date-time

    - `organization_id: optional string or null`

      Organization ID this activity is associated with

    - `organization_uuid: optional string or null`

      Organization UUID where the activity occurred. Null when the activity is not tied to an organization (for example, login and logout events or calls to the Compliance API).

  - `OrgTaintAdded object`

    A compliance marker (taint) was added to an organization, for example the marker that records its HIPAA configuration.

    - `type: optional "org_taint_added"`

      default: org_taint_added

    - `actor: APIActor or UserActor or UnauthenticatedUserActor or 9 more`

      - `APIActor object`

        - `type: optional "api_actor"`

          default: api_actor

        - `api_key_id: string`

        - `ip_address: string`

        - `user_agent: string`

      - `UserActor object`

        - `type: optional "user_actor"`

          default: user_actor

        - `email_address: string`

          format: email

        - `ip_address: string`

        - `user_agent: string`

        - `user_id: string`

      - `UnauthenticatedUserActor object`

        - `type: optional "unauthenticated_user_actor"`

          default: unauthenticated_user_actor

        - `ip_address: string`

        - `user_agent: string`

        - `unauthenticated_email_address: optional string or null`

          format: email

      - `AnthropicActor object`

        - `type: optional "anthropic_actor"`

          default: anthropic_actor

        - `email_address: optional string or null`

          format: email

      - `SystemActor object`

        Automated background processing performed by Anthropic systems, acting
        without a user or customer credential.

        - `type: optional "system_actor"`

          default: system_actor

        - `service: optional string or null`

          Name of the automated process that performed the action, when known.

      - `AgentActor object`

        An agent acting under its own identity rather than a user's.

        - `type: optional "agent_actor"`

          default: agent_actor

        - `agent_id: string`

          The agent's ID, such as "cagt_01HX...".

      - `AdminAPIKeyActor object`

        - `type: optional "admin_api_key_actor"`

          default: admin_api_key_actor

        - `admin_api_key_id: string`

        - `ip_address: string`

        - `user_agent: string`

      - `ServiceAccountActor object`

        - `type: optional "service_account_actor"`

          default: service_account_actor

        - `ip_address: string`

        - `service_account_id: string`

        - `user_agent: string`

      - `ScimDirectorySyncActor object`

        - `type: optional "scim_directory_sync_actor"`

          default: scim_directory_sync_actor

        - `directory_id: string`

        - `workos_event_id: string`

        - `idp_connection_type: optional string or null`

      - `FederatedIdentityActor object`

        A federated external workload authenticated via a verified OIDC token.

        Carries the verified issuer, subject, and audience claims from the
        presented JWT.

        - `type: optional "federated_identity_actor"`

          default: federated_identity_actor

        - `issuer: string`

        - `subject: string`

        - `audience: optional array of string`

        - `ip_address: optional string or null`

        - `user_agent: optional string or null`

      - `FederatedActor object`

        An external identity asserted by a trusted provider — a cloud-provider
        gateway or a customer-registered federation issuer — acting without an
        Anthropic-provisioned account or service account.

        - `type: optional "federated_actor"`

          default: federated_actor

        - `provider: Aws or Azure or Gcp or Oidc`

          - `Aws object`

            Asserting party: the AWS account the organization is bound to.

            - `type: optional "aws"`

              default: aws

            - `account_id: string`

            - `signed_principal: string`

              The AWS-signed ARN of the IAM principal that requested the token.

          - `Azure object`

            Asserting party: the Azure subscription the organization is bound to.

            - `type: optional "azure"`

              default: azure

            - `subscription_id: string`

          - `Gcp object`

            Asserting party: the GCP project the organization is bound to.

            - `type: optional "gcp"`

              default: gcp

            - `project_number: string`

          - `Oidc object`

            Asserting party: a customer-registered OIDC federation issuer.

            - `type: optional "oidc"`

              default: oidc

            - `issuer: optional string or null`

              The federation issuer's URL. Null when the presented credential failed verification.

        - `ip_address: optional string or null`

        - `subject: optional string or null`

          The provider's verified identifier for the caller; its form depends on the provider.

        - `user_agent: optional string or null`

      - `AttestedDeviceActor object`

        An attested mobile device authenticated via Apple App Attest.

        - `type: optional "attested_device_actor"`

          default: attested_device_actor

        - `external_client_id: string`

        - `kid_hash: string`

        - `ip_address: optional string or null`

        - `user_agent: optional string or null`

    - `id: optional string`

      Unique identifier for the activity e.g. 'activity_abcd1234'

    - `created_at: optional string`

      When this activity occurred.

      format: date-time

    - `organization_id: optional string or null`

      Organization ID this activity is associated with

    - `organization_uuid: optional string or null`

      Organization UUID where the activity occurred. Null when the activity is not tied to an organization (for example, login and logout events or calls to the Compliance API).

    - `taint: optional string or null`

      The marker that was added, for example the HIPAA marker.

    - `workspace_id: optional string or null`

      Tagged ID of the workspace the marker was applied to. Unset when applied at organization scope.

  - `OrgTaintRemoved object`

    A compliance marker (taint) was removed from an organization.

    - `type: optional "org_taint_removed"`

      default: org_taint_removed

    - `actor: APIActor or UserActor or UnauthenticatedUserActor or 9 more`

      - `APIActor object`

        - `type: optional "api_actor"`

          default: api_actor

        - `api_key_id: string`

        - `ip_address: string`

        - `user_agent: string`

      - `UserActor object`

        - `type: optional "user_actor"`

          default: user_actor

        - `email_address: string`

          format: email

        - `ip_address: string`

        - `user_agent: string`

        - `user_id: string`

      - `UnauthenticatedUserActor object`

        - `type: optional "unauthenticated_user_actor"`

          default: unauthenticated_user_actor

        - `ip_address: string`

        - `user_agent: string`

        - `unauthenticated_email_address: optional string or null`

          format: email

      - `AnthropicActor object`

        - `type: optional "anthropic_actor"`

          default: anthropic_actor

        - `email_address: optional string or null`

          format: email

      - `SystemActor object`

        Automated background processing performed by Anthropic systems, acting
        without a user or customer credential.

        - `type: optional "system_actor"`

          default: system_actor

        - `service: optional string or null`

          Name of the automated process that performed the action, when known.

      - `AgentActor object`

        An agent acting under its own identity rather than a user's.

        - `type: optional "agent_actor"`

          default: agent_actor

        - `agent_id: string`

          The agent's ID, such as "cagt_01HX...".

      - `AdminAPIKeyActor object`

        - `type: optional "admin_api_key_actor"`

          default: admin_api_key_actor

        - `admin_api_key_id: string`

        - `ip_address: string`

        - `user_agent: string`

      - `ServiceAccountActor object`

        - `type: optional "service_account_actor"`

          default: service_account_actor

        - `ip_address: string`

        - `service_account_id: string`

        - `user_agent: string`

      - `ScimDirectorySyncActor object`

        - `type: optional "scim_directory_sync_actor"`

          default: scim_directory_sync_actor

        - `directory_id: string`

        - `workos_event_id: string`

        - `idp_connection_type: optional string or null`

      - `FederatedIdentityActor object`

        A federated external workload authenticated via a verified OIDC token.

        Carries the verified issuer, subject, and audience claims from the
        presented JWT.

        - `type: optional "federated_identity_actor"`

          default: federated_identity_actor

        - `issuer: string`

        - `subject: string`

        - `audience: optional array of string`

        - `ip_address: optional string or null`

        - `user_agent: optional string or null`

      - `FederatedActor object`

        An external identity asserted by a trusted provider — a cloud-provider
        gateway or a customer-registered federation issuer — acting without an
        Anthropic-provisioned account or service account.

        - `type: optional "federated_actor"`

          default: federated_actor

        - `provider: Aws or Azure or Gcp or Oidc`

          - `Aws object`

            Asserting party: the AWS account the organization is bound to.

            - `type: optional "aws"`

              default: aws

            - `account_id: string`

            - `signed_principal: string`

              The AWS-signed ARN of the IAM principal that requested the token.

          - `Azure object`

            Asserting party: the Azure subscription the organization is bound to.

            - `type: optional "azure"`

              default: azure

            - `subscription_id: string`

          - `Gcp object`

            Asserting party: the GCP project the organization is bound to.

            - `type: optional "gcp"`

              default: gcp

            - `project_number: string`

          - `Oidc object`

            Asserting party: a customer-registered OIDC federation issuer.

            - `type: optional "oidc"`

              default: oidc

            - `issuer: optional string or null`

              The federation issuer's URL. Null when the presented credential failed verification.

        - `ip_address: optional string or null`

        - `subject: optional string or null`

          The provider's verified identifier for the caller; its form depends on the provider.

        - `user_agent: optional string or null`

      - `AttestedDeviceActor object`

        An attested mobile device authenticated via Apple App Attest.

        - `type: optional "attested_device_actor"`

          default: attested_device_actor

        - `external_client_id: string`

        - `kid_hash: string`

        - `ip_address: optional string or null`

        - `user_agent: optional string or null`

    - `id: optional string`

      Unique identifier for the activity e.g. 'activity_abcd1234'

    - `created_at: optional string`

      When this activity occurred.

      format: date-time

    - `organization_id: optional string or null`

      Organization ID this activity is associated with

    - `organization_uuid: optional string or null`

      Organization UUID where the activity occurred. Null when the activity is not tied to an organization (for example, login and logout events or calls to the Compliance API).

    - `taint: optional string or null`

      The marker that was removed, for example the HIPAA marker.

  - `OrgUserDeleted object`

    User was removed from organization.

    - `type: optional "org_user_deleted"`

      default: org_user_deleted

    - `actor: APIActor or UserActor or UnauthenticatedUserActor or 9 more`

      - `APIActor object`

        - `type: optional "api_actor"`

          default: api_actor

        - `api_key_id: string`

        - `ip_address: string`

        - `user_agent: string`

      - `UserActor object`

        - `type: optional "user_actor"`

          default: user_actor

        - `email_address: string`

          format: email

        - `ip_address: string`

        - `user_agent: string`

        - `user_id: string`

      - `UnauthenticatedUserActor object`

        - `type: optional "unauthenticated_user_actor"`

          default: unauthenticated_user_actor

        - `ip_address: string`

        - `user_agent: string`

        - `unauthenticated_email_address: optional string or null`

          format: email

      - `AnthropicActor object`

        - `type: optional "anthropic_actor"`

          default: anthropic_actor

        - `email_address: optional string or null`

          format: email

      - `SystemActor object`

        Automated background processing performed by Anthropic systems, acting
        without a user or customer credential.

        - `type: optional "system_actor"`

          default: system_actor

        - `service: optional string or null`

          Name of the automated process that performed the action, when known.

      - `AgentActor object`

        An agent acting under its own identity rather than a user's.

        - `type: optional "agent_actor"`

          default: agent_actor

        - `agent_id: string`

          The agent's ID, such as "cagt_01HX...".

      - `AdminAPIKeyActor object`

        - `type: optional "admin_api_key_actor"`

          default: admin_api_key_actor

        - `admin_api_key_id: string`

        - `ip_address: string`

        - `user_agent: string`

      - `ServiceAccountActor object`

        - `type: optional "service_account_actor"`

          default: service_account_actor

        - `ip_address: string`

        - `service_account_id: string`

        - `user_agent: string`

      - `ScimDirectorySyncActor object`

        - `type: optional "scim_directory_sync_actor"`

          default: scim_directory_sync_actor

        - `directory_id: string`

        - `workos_event_id: string`

        - `idp_connection_type: optional string or null`

      - `FederatedIdentityActor object`

        A federated external workload authenticated via a verified OIDC token.

        Carries the verified issuer, subject, and audience claims from the
        presented JWT.

        - `type: optional "federated_identity_actor"`

          default: federated_identity_actor

        - `issuer: string`

        - `subject: string`

        - `audience: optional array of string`

        - `ip_address: optional string or null`

        - `user_agent: optional string or null`

      - `FederatedActor object`

        An external identity asserted by a trusted provider — a cloud-provider
        gateway or a customer-registered federation issuer — acting without an
        Anthropic-provisioned account or service account.

        - `type: optional "federated_actor"`

          default: federated_actor

        - `provider: Aws or Azure or Gcp or Oidc`

          - `Aws object`

            Asserting party: the AWS account the organization is bound to.

            - `type: optional "aws"`

              default: aws

            - `account_id: string`

            - `signed_principal: string`

              The AWS-signed ARN of the IAM principal that requested the token.

          - `Azure object`

            Asserting party: the Azure subscription the organization is bound to.

            - `type: optional "azure"`

              default: azure

            - `subscription_id: string`

          - `Gcp object`

            Asserting party: the GCP project the organization is bound to.

            - `type: optional "gcp"`

              default: gcp

            - `project_number: string`

          - `Oidc object`

            Asserting party: a customer-registered OIDC federation issuer.

            - `type: optional "oidc"`

              default: oidc

            - `issuer: optional string or null`

              The federation issuer's URL. Null when the presented credential failed verification.

        - `ip_address: optional string or null`

        - `subject: optional string or null`

          The provider's verified identifier for the caller; its form depends on the provider.

        - `user_agent: optional string or null`

      - `AttestedDeviceActor object`

        An attested mobile device authenticated via Apple App Attest.

        - `type: optional "attested_device_actor"`

          default: attested_device_actor

        - `external_client_id: string`

        - `kid_hash: string`

        - `ip_address: optional string or null`

        - `user_agent: optional string or null`

    - `id: optional string`

      Unique identifier for the activity e.g. 'activity_abcd1234'

    - `created_at: optional string`

      When this activity occurred.

      format: date-time

    - `deleted_user_email: optional string or null`

      Email address of the member who was removed, when known.

    - `deleted_user_id: optional string or null`

      Tagged ID of the member who was removed from the organization, e.g. "user_01HX...".

    - `organization_id: optional string or null`

      Organization ID this activity is associated with

    - `organization_uuid: optional string or null`

      Organization UUID where the activity occurred. Null when the activity is not tied to an organization (for example, login and logout events or calls to the Compliance API).

  - `OrgUserInviteAccepted object`

    Organization user invite was accepted.

    - `type: optional "org_user_invite_accepted"`

      default: org_user_invite_accepted

    - `actor: APIActor or UserActor or UnauthenticatedUserActor or 9 more`

      - `APIActor object`

        - `type: optional "api_actor"`

          default: api_actor

        - `api_key_id: string`

        - `ip_address: string`

        - `user_agent: string`

      - `UserActor object`

        - `type: optional "user_actor"`

          default: user_actor

        - `email_address: string`

          format: email

        - `ip_address: string`

        - `user_agent: string`

        - `user_id: string`

      - `UnauthenticatedUserActor object`

        - `type: optional "unauthenticated_user_actor"`

          default: unauthenticated_user_actor

        - `ip_address: string`

        - `user_agent: string`

        - `unauthenticated_email_address: optional string or null`

          format: email

      - `AnthropicActor object`

        - `type: optional "anthropic_actor"`

          default: anthropic_actor

        - `email_address: optional string or null`

          format: email

      - `SystemActor object`

        Automated background processing performed by Anthropic systems, acting
        without a user or customer credential.

        - `type: optional "system_actor"`

          default: system_actor

        - `service: optional string or null`

          Name of the automated process that performed the action, when known.

      - `AgentActor object`

        An agent acting under its own identity rather than a user's.

        - `type: optional "agent_actor"`

          default: agent_actor

        - `agent_id: string`

          The agent's ID, such as "cagt_01HX...".

      - `AdminAPIKeyActor object`

        - `type: optional "admin_api_key_actor"`

          default: admin_api_key_actor

        - `admin_api_key_id: string`

        - `ip_address: string`

        - `user_agent: string`

      - `ServiceAccountActor object`

        - `type: optional "service_account_actor"`

          default: service_account_actor

        - `ip_address: string`

        - `service_account_id: string`

        - `user_agent: string`

      - `ScimDirectorySyncActor object`

        - `type: optional "scim_directory_sync_actor"`

          default: scim_directory_sync_actor

        - `directory_id: string`

        - `workos_event_id: string`

        - `idp_connection_type: optional string or null`

      - `FederatedIdentityActor object`

        A federated external workload authenticated via a verified OIDC token.

        Carries the verified issuer, subject, and audience claims from the
        presented JWT.

        - `type: optional "federated_identity_actor"`

          default: federated_identity_actor

        - `issuer: string`

        - `subject: string`

        - `audience: optional array of string`

        - `ip_address: optional string or null`

        - `user_agent: optional string or null`

      - `FederatedActor object`

        An external identity asserted by a trusted provider — a cloud-provider
        gateway or a customer-registered federation issuer — acting without an
        Anthropic-provisioned account or service account.

        - `type: optional "federated_actor"`

          default: federated_actor

        - `provider: Aws or Azure or Gcp or Oidc`

          - `Aws object`

            Asserting party: the AWS account the organization is bound to.

            - `type: optional "aws"`

              default: aws

            - `account_id: string`

            - `signed_principal: string`

              The AWS-signed ARN of the IAM principal that requested the token.

          - `Azure object`

            Asserting party: the Azure subscription the organization is bound to.

            - `type: optional "azure"`

              default: azure

            - `subscription_id: string`

          - `Gcp object`

            Asserting party: the GCP project the organization is bound to.

            - `type: optional "gcp"`

              default: gcp

            - `project_number: string`

          - `Oidc object`

            Asserting party: a customer-registered OIDC federation issuer.

            - `type: optional "oidc"`

              default: oidc

            - `issuer: optional string or null`

              The federation issuer's URL. Null when the presented credential failed verification.

        - `ip_address: optional string or null`

        - `subject: optional string or null`

          The provider's verified identifier for the caller; its form depends on the provider.

        - `user_agent: optional string or null`

      - `AttestedDeviceActor object`

        An attested mobile device authenticated via Apple App Attest.

        - `type: optional "attested_device_actor"`

          default: attested_device_actor

        - `external_client_id: string`

        - `kid_hash: string`

        - `ip_address: optional string or null`

        - `user_agent: optional string or null`

    - `id: optional string`

      Unique identifier for the activity e.g. 'activity_abcd1234'

    - `created_at: optional string`

      When this activity occurred.

      format: date-time

    - `invite_id: optional string or null`

      Tagged ID of the invite that was accepted.

    - `organization_id: optional string or null`

      Organization ID this activity is associated with

    - `organization_uuid: optional string or null`

      Organization UUID where the activity occurred. Null when the activity is not tied to an organization (for example, login and logout events or calls to the Compliance API).

    - `rbac_group_ids: optional array of string or null`

      RBAC group IDs the user was added to on acceptance, as confirmed by the group service (absent on rows written before this was recorded, and when the invite carried no groups)

  - `OrgUserInviteDeleted object`

    Organization user invite was deleted.

    - `type: optional "org_user_invite_deleted"`

      default: org_user_invite_deleted

    - `actor: APIActor or UserActor or UnauthenticatedUserActor or 9 more`

      - `APIActor object`

        - `type: optional "api_actor"`

          default: api_actor

        - `api_key_id: string`

        - `ip_address: string`

        - `user_agent: string`

      - `UserActor object`

        - `type: optional "user_actor"`

          default: user_actor

        - `email_address: string`

          format: email

        - `ip_address: string`

        - `user_agent: string`

        - `user_id: string`

      - `UnauthenticatedUserActor object`

        - `type: optional "unauthenticated_user_actor"`

          default: unauthenticated_user_actor

        - `ip_address: string`

        - `user_agent: string`

        - `unauthenticated_email_address: optional string or null`

          format: email

      - `AnthropicActor object`

        - `type: optional "anthropic_actor"`

          default: anthropic_actor

        - `email_address: optional string or null`

          format: email

      - `SystemActor object`

        Automated background processing performed by Anthropic systems, acting
        without a user or customer credential.

        - `type: optional "system_actor"`

          default: system_actor

        - `service: optional string or null`

          Name of the automated process that performed the action, when known.

      - `AgentActor object`

        An agent acting under its own identity rather than a user's.

        - `type: optional "agent_actor"`

          default: agent_actor

        - `agent_id: string`

          The agent's ID, such as "cagt_01HX...".

      - `AdminAPIKeyActor object`

        - `type: optional "admin_api_key_actor"`

          default: admin_api_key_actor

        - `admin_api_key_id: string`

        - `ip_address: string`

        - `user_agent: string`

      - `ServiceAccountActor object`

        - `type: optional "service_account_actor"`

          default: service_account_actor

        - `ip_address: string`

        - `service_account_id: string`

        - `user_agent: string`

      - `ScimDirectorySyncActor object`

        - `type: optional "scim_directory_sync_actor"`

          default: scim_directory_sync_actor

        - `directory_id: string`

        - `workos_event_id: string`

        - `idp_connection_type: optional string or null`

      - `FederatedIdentityActor object`

        A federated external workload authenticated via a verified OIDC token.

        Carries the verified issuer, subject, and audience claims from the
        presented JWT.

        - `type: optional "federated_identity_actor"`

          default: federated_identity_actor

        - `issuer: string`

        - `subject: string`

        - `audience: optional array of string`

        - `ip_address: optional string or null`

        - `user_agent: optional string or null`

      - `FederatedActor object`

        An external identity asserted by a trusted provider — a cloud-provider
        gateway or a customer-registered federation issuer — acting without an
        Anthropic-provisioned account or service account.

        - `type: optional "federated_actor"`

          default: federated_actor

        - `provider: Aws or Azure or Gcp or Oidc`

          - `Aws object`

            Asserting party: the AWS account the organization is bound to.

            - `type: optional "aws"`

              default: aws

            - `account_id: string`

            - `signed_principal: string`

              The AWS-signed ARN of the IAM principal that requested the token.

          - `Azure object`

            Asserting party: the Azure subscription the organization is bound to.

            - `type: optional "azure"`

              default: azure

            - `subscription_id: string`

          - `Gcp object`

            Asserting party: the GCP project the organization is bound to.

            - `type: optional "gcp"`

              default: gcp

            - `project_number: string`

          - `Oidc object`

            Asserting party: a customer-registered OIDC federation issuer.

            - `type: optional "oidc"`

              default: oidc

            - `issuer: optional string or null`

              The federation issuer's URL. Null when the presented credential failed verification.

        - `ip_address: optional string or null`

        - `subject: optional string or null`

          The provider's verified identifier for the caller; its form depends on the provider.

        - `user_agent: optional string or null`

      - `AttestedDeviceActor object`

        An attested mobile device authenticated via Apple App Attest.

        - `type: optional "attested_device_actor"`

          default: attested_device_actor

        - `external_client_id: string`

        - `kid_hash: string`

        - `ip_address: optional string or null`

        - `user_agent: optional string or null`

    - `id: optional string`

      Unique identifier for the activity e.g. 'activity_abcd1234'

    - `created_at: optional string`

      When this activity occurred.

      format: date-time

    - `invite_id: optional string or null`

      Tagged ID of the invite that was deleted.

    - `organization_id: optional string or null`

      Organization ID this activity is associated with

    - `organization_uuid: optional string or null`

      Organization UUID where the activity occurred. Null when the activity is not tied to an organization (for example, login and logout events or calls to the Compliance API).

  - `OrgUserInviteReSent object`

    Organization user invite was re-sent.

    - `type: optional "org_user_invite_re_sent"`

      default: org_user_invite_re_sent

    - `actor: APIActor or UserActor or UnauthenticatedUserActor or 9 more`

      - `APIActor object`

        - `type: optional "api_actor"`

          default: api_actor

        - `api_key_id: string`

        - `ip_address: string`

        - `user_agent: string`

      - `UserActor object`

        - `type: optional "user_actor"`

          default: user_actor

        - `email_address: string`

          format: email

        - `ip_address: string`

        - `user_agent: string`

        - `user_id: string`

      - `UnauthenticatedUserActor object`

        - `type: optional "unauthenticated_user_actor"`

          default: unauthenticated_user_actor

        - `ip_address: string`

        - `user_agent: string`

        - `unauthenticated_email_address: optional string or null`

          format: email

      - `AnthropicActor object`

        - `type: optional "anthropic_actor"`

          default: anthropic_actor

        - `email_address: optional string or null`

          format: email

      - `SystemActor object`

        Automated background processing performed by Anthropic systems, acting
        without a user or customer credential.

        - `type: optional "system_actor"`

          default: system_actor

        - `service: optional string or null`

          Name of the automated process that performed the action, when known.

      - `AgentActor object`

        An agent acting under its own identity rather than a user's.

        - `type: optional "agent_actor"`

          default: agent_actor

        - `agent_id: string`

          The agent's ID, such as "cagt_01HX...".

      - `AdminAPIKeyActor object`

        - `type: optional "admin_api_key_actor"`

          default: admin_api_key_actor

        - `admin_api_key_id: string`

        - `ip_address: string`

        - `user_agent: string`

      - `ServiceAccountActor object`

        - `type: optional "service_account_actor"`

          default: service_account_actor

        - `ip_address: string`

        - `service_account_id: string`

        - `user_agent: string`

      - `ScimDirectorySyncActor object`

        - `type: optional "scim_directory_sync_actor"`

          default: scim_directory_sync_actor

        - `directory_id: string`

        - `workos_event_id: string`

        - `idp_connection_type: optional string or null`

      - `FederatedIdentityActor object`

        A federated external workload authenticated via a verified OIDC token.

        Carries the verified issuer, subject, and audience claims from the
        presented JWT.

        - `type: optional "federated_identity_actor"`

          default: federated_identity_actor

        - `issuer: string`

        - `subject: string`

        - `audience: optional array of string`

        - `ip_address: optional string or null`

        - `user_agent: optional string or null`

      - `FederatedActor object`

        An external identity asserted by a trusted provider — a cloud-provider
        gateway or a customer-registered federation issuer — acting without an
        Anthropic-provisioned account or service account.

        - `type: optional "federated_actor"`

          default: federated_actor

        - `provider: Aws or Azure or Gcp or Oidc`

          - `Aws object`

            Asserting party: the AWS account the organization is bound to.

            - `type: optional "aws"`

              default: aws

            - `account_id: string`

            - `signed_principal: string`

              The AWS-signed ARN of the IAM principal that requested the token.

          - `Azure object`

            Asserting party: the Azure subscription the organization is bound to.

            - `type: optional "azure"`

              default: azure

            - `subscription_id: string`

          - `Gcp object`

            Asserting party: the GCP project the organization is bound to.

            - `type: optional "gcp"`

              default: gcp

            - `project_number: string`

          - `Oidc object`

            Asserting party: a customer-registered OIDC federation issuer.

            - `type: optional "oidc"`

              default: oidc

            - `issuer: optional string or null`

              The federation issuer's URL. Null when the presented credential failed verification.

        - `ip_address: optional string or null`

        - `subject: optional string or null`

          The provider's verified identifier for the caller; its form depends on the provider.

        - `user_agent: optional string or null`

      - `AttestedDeviceActor object`

        An attested mobile device authenticated via Apple App Attest.

        - `type: optional "attested_device_actor"`

          default: attested_device_actor

        - `external_client_id: string`

        - `kid_hash: string`

        - `ip_address: optional string or null`

        - `user_agent: optional string or null`

    - `id: optional string`

      Unique identifier for the activity e.g. 'activity_abcd1234'

    - `created_at: optional string`

      When this activity occurred.

      format: date-time

    - `invited_email: optional string or null`

      Email address the invite was re-sent to.

    - `invited_role: optional string or null`

      Role the invited user will receive on joining

    - `invited_seat_tier: optional string or null`

      Seat tier the invited user will receive on joining

    - `organization_id: optional string or null`

      Organization ID this activity is associated with

    - `organization_uuid: optional string or null`

      Organization UUID where the activity occurred. Null when the activity is not tied to an organization (for example, login and logout events or calls to the Compliance API).

  - `OrgUserInviteRejected object`

    Organization user invite was rejected.

    - `type: optional "org_user_invite_rejected"`

      default: org_user_invite_rejected

    - `actor: APIActor or UserActor or UnauthenticatedUserActor or 9 more`

      - `APIActor object`

        - `type: optional "api_actor"`

          default: api_actor

        - `api_key_id: string`

        - `ip_address: string`

        - `user_agent: string`

      - `UserActor object`

        - `type: optional "user_actor"`

          default: user_actor

        - `email_address: string`

          format: email

        - `ip_address: string`

        - `user_agent: string`

        - `user_id: string`

      - `UnauthenticatedUserActor object`

        - `type: optional "unauthenticated_user_actor"`

          default: unauthenticated_user_actor

        - `ip_address: string`

        - `user_agent: string`

        - `unauthenticated_email_address: optional string or null`

          format: email

      - `AnthropicActor object`

        - `type: optional "anthropic_actor"`

          default: anthropic_actor

        - `email_address: optional string or null`

          format: email

      - `SystemActor object`

        Automated background processing performed by Anthropic systems, acting
        without a user or customer credential.

        - `type: optional "system_actor"`

          default: system_actor

        - `service: optional string or null`

          Name of the automated process that performed the action, when known.

      - `AgentActor object`

        An agent acting under its own identity rather than a user's.

        - `type: optional "agent_actor"`

          default: agent_actor

        - `agent_id: string`

          The agent's ID, such as "cagt_01HX...".

      - `AdminAPIKeyActor object`

        - `type: optional "admin_api_key_actor"`

          default: admin_api_key_actor

        - `admin_api_key_id: string`

        - `ip_address: string`

        - `user_agent: string`

      - `ServiceAccountActor object`

        - `type: optional "service_account_actor"`

          default: service_account_actor

        - `ip_address: string`

        - `service_account_id: string`

        - `user_agent: string`

      - `ScimDirectorySyncActor object`

        - `type: optional "scim_directory_sync_actor"`

          default: scim_directory_sync_actor

        - `directory_id: string`

        - `workos_event_id: string`

        - `idp_connection_type: optional string or null`

      - `FederatedIdentityActor object`

        A federated external workload authenticated via a verified OIDC token.

        Carries the verified issuer, subject, and audience claims from the
        presented JWT.

        - `type: optional "federated_identity_actor"`

          default: federated_identity_actor

        - `issuer: string`

        - `subject: string`

        - `audience: optional array of string`

        - `ip_address: optional string or null`

        - `user_agent: optional string or null`

      - `FederatedActor object`

        An external identity asserted by a trusted provider — a cloud-provider
        gateway or a customer-registered federation issuer — acting without an
        Anthropic-provisioned account or service account.

        - `type: optional "federated_actor"`

          default: federated_actor

        - `provider: Aws or Azure or Gcp or Oidc`

          - `Aws object`

            Asserting party: the AWS account the organization is bound to.

            - `type: optional "aws"`

              default: aws

            - `account_id: string`

            - `signed_principal: string`

              The AWS-signed ARN of the IAM principal that requested the token.

          - `Azure object`

            Asserting party: the Azure subscription the organization is bound to.

            - `type: optional "azure"`

              default: azure

            - `subscription_id: string`

          - `Gcp object`

            Asserting party: the GCP project the organization is bound to.

            - `type: optional "gcp"`

              default: gcp

            - `project_number: string`

          - `Oidc object`

            Asserting party: a customer-registered OIDC federation issuer.

            - `type: optional "oidc"`

              default: oidc

            - `issuer: optional string or null`

              The federation issuer's URL. Null when the presented credential failed verification.

        - `ip_address: optional string or null`

        - `subject: optional string or null`

          The provider's verified identifier for the caller; its form depends on the provider.

        - `user_agent: optional string or null`

      - `AttestedDeviceActor object`

        An attested mobile device authenticated via Apple App Attest.

        - `type: optional "attested_device_actor"`

          default: attested_device_actor

        - `external_client_id: string`

        - `kid_hash: string`

        - `ip_address: optional string or null`

        - `user_agent: optional string or null`

    - `id: optional string`

      Unique identifier for the activity e.g. 'activity_abcd1234'

    - `created_at: optional string`

      When this activity occurred.

      format: date-time

    - `invite_id: optional string or null`

      Tagged ID of the invite that was rejected.

    - `organization_id: optional string or null`

      Organization ID this activity is associated with

    - `organization_uuid: optional string or null`

      Organization UUID where the activity occurred. Null when the activity is not tied to an organization (for example, login and logout events or calls to the Compliance API).

  - `OrgUserInviteSent object`

    Organization user invite was sent.

    - `type: optional "org_user_invite_sent"`

      default: org_user_invite_sent

    - `actor: APIActor or UserActor or UnauthenticatedUserActor or 9 more`

      - `APIActor object`

        - `type: optional "api_actor"`

          default: api_actor

        - `api_key_id: string`

        - `ip_address: string`

        - `user_agent: string`

      - `UserActor object`

        - `type: optional "user_actor"`

          default: user_actor

        - `email_address: string`

          format: email

        - `ip_address: string`

        - `user_agent: string`

        - `user_id: string`

      - `UnauthenticatedUserActor object`

        - `type: optional "unauthenticated_user_actor"`

          default: unauthenticated_user_actor

        - `ip_address: string`

        - `user_agent: string`

        - `unauthenticated_email_address: optional string or null`

          format: email

      - `AnthropicActor object`

        - `type: optional "anthropic_actor"`

          default: anthropic_actor

        - `email_address: optional string or null`

          format: email

      - `SystemActor object`

        Automated background processing performed by Anthropic systems, acting
        without a user or customer credential.

        - `type: optional "system_actor"`

          default: system_actor

        - `service: optional string or null`

          Name of the automated process that performed the action, when known.

      - `AgentActor object`

        An agent acting under its own identity rather than a user's.

        - `type: optional "agent_actor"`

          default: agent_actor

        - `agent_id: string`

          The agent's ID, such as "cagt_01HX...".

      - `AdminAPIKeyActor object`

        - `type: optional "admin_api_key_actor"`

          default: admin_api_key_actor

        - `admin_api_key_id: string`

        - `ip_address: string`

        - `user_agent: string`

      - `ServiceAccountActor object`

        - `type: optional "service_account_actor"`

          default: service_account_actor

        - `ip_address: string`

        - `service_account_id: string`

        - `user_agent: string`

      - `ScimDirectorySyncActor object`

        - `type: optional "scim_directory_sync_actor"`

          default: scim_directory_sync_actor

        - `directory_id: string`

        - `workos_event_id: string`

        - `idp_connection_type: optional string or null`

      - `FederatedIdentityActor object`

        A federated external workload authenticated via a verified OIDC token.

        Carries the verified issuer, subject, and audience claims from the
        presented JWT.

        - `type: optional "federated_identity_actor"`

          default: federated_identity_actor

        - `issuer: string`

        - `subject: string`

        - `audience: optional array of string`

        - `ip_address: optional string or null`

        - `user_agent: optional string or null`

      - `FederatedActor object`

        An external identity asserted by a trusted provider — a cloud-provider
        gateway or a customer-registered federation issuer — acting without an
        Anthropic-provisioned account or service account.

        - `type: optional "federated_actor"`

          default: federated_actor

        - `provider: Aws or Azure or Gcp or Oidc`

          - `Aws object`

            Asserting party: the AWS account the organization is bound to.

            - `type: optional "aws"`

              default: aws

            - `account_id: string`

            - `signed_principal: string`

              The AWS-signed ARN of the IAM principal that requested the token.

          - `Azure object`

            Asserting party: the Azure subscription the organization is bound to.

            - `type: optional "azure"`

              default: azure

            - `subscription_id: string`

          - `Gcp object`

            Asserting party: the GCP project the organization is bound to.

            - `type: optional "gcp"`

              default: gcp

            - `project_number: string`

          - `Oidc object`

            Asserting party: a customer-registered OIDC federation issuer.

            - `type: optional "oidc"`

              default: oidc

            - `issuer: optional string or null`

              The federation issuer's URL. Null when the presented credential failed verification.

        - `ip_address: optional string or null`

        - `subject: optional string or null`

          The provider's verified identifier for the caller; its form depends on the provider.

        - `user_agent: optional string or null`

      - `AttestedDeviceActor object`

        An attested mobile device authenticated via Apple App Attest.

        - `type: optional "attested_device_actor"`

          default: attested_device_actor

        - `external_client_id: string`

        - `kid_hash: string`

        - `ip_address: optional string or null`

        - `user_agent: optional string or null`

    - `id: optional string`

      Unique identifier for the activity e.g. 'activity_abcd1234'

    - `created_at: optional string`

      When this activity occurred.

      format: date-time

    - `invited_email: optional string or null`

      Email address the invite was sent to.

    - `invited_rbac_group_ids: optional array of string or null`

      RBAC group IDs the invited user will be added to on joining

    - `invited_role: optional string or null`

      Role the invited user will receive on joining.

    - `invited_seat_tier: optional string or null`

      Seat tier the invited user will receive on joining

    - `organization_id: optional string or null`

      Organization ID this activity is associated with

    - `organization_uuid: optional string or null`

      Organization UUID where the activity occurred. Null when the activity is not tied to an organization (for example, login and logout events or calls to the Compliance API).

  - `OrgUserLeft object`

    User removed themselves from organization.

    - `type: optional "org_user_left"`

      default: org_user_left

    - `actor: APIActor or UserActor or UnauthenticatedUserActor or 9 more`

      - `APIActor object`

        - `type: optional "api_actor"`

          default: api_actor

        - `api_key_id: string`

        - `ip_address: string`

        - `user_agent: string`

      - `UserActor object`

        - `type: optional "user_actor"`

          default: user_actor

        - `email_address: string`

          format: email

        - `ip_address: string`

        - `user_agent: string`

        - `user_id: string`

      - `UnauthenticatedUserActor object`

        - `type: optional "unauthenticated_user_actor"`

          default: unauthenticated_user_actor

        - `ip_address: string`

        - `user_agent: string`

        - `unauthenticated_email_address: optional string or null`

          format: email

      - `AnthropicActor object`

        - `type: optional "anthropic_actor"`

          default: anthropic_actor

        - `email_address: optional string or null`

          format: email

      - `SystemActor object`

        Automated background processing performed by Anthropic systems, acting
        without a user or customer credential.

        - `type: optional "system_actor"`

          default: system_actor

        - `service: optional string or null`

          Name of the automated process that performed the action, when known.

      - `AgentActor object`

        An agent acting under its own identity rather than a user's.

        - `type: optional "agent_actor"`

          default: agent_actor

        - `agent_id: string`

          The agent's ID, such as "cagt_01HX...".

      - `AdminAPIKeyActor object`

        - `type: optional "admin_api_key_actor"`

          default: admin_api_key_actor

        - `admin_api_key_id: string`

        - `ip_address: string`

        - `user_agent: string`

      - `ServiceAccountActor object`

        - `type: optional "service_account_actor"`

          default: service_account_actor

        - `ip_address: string`

        - `service_account_id: string`

        - `user_agent: string`

      - `ScimDirectorySyncActor object`

        - `type: optional "scim_directory_sync_actor"`

          default: scim_directory_sync_actor

        - `directory_id: string`

        - `workos_event_id: string`

        - `idp_connection_type: optional string or null`

      - `FederatedIdentityActor object`

        A federated external workload authenticated via a verified OIDC token.

        Carries the verified issuer, subject, and audience claims from the
        presented JWT.

        - `type: optional "federated_identity_actor"`

          default: federated_identity_actor

        - `issuer: string`

        - `subject: string`

        - `audience: optional array of string`

        - `ip_address: optional string or null`

        - `user_agent: optional string or null`

      - `FederatedActor object`

        An external identity asserted by a trusted provider — a cloud-provider
        gateway or a customer-registered federation issuer — acting without an
        Anthropic-provisioned account or service account.

        - `type: optional "federated_actor"`

          default: federated_actor

        - `provider: Aws or Azure or Gcp or Oidc`

          - `Aws object`

            Asserting party: the AWS account the organization is bound to.

            - `type: optional "aws"`

              default: aws

            - `account_id: string`

            - `signed_principal: string`

              The AWS-signed ARN of the IAM principal that requested the token.

          - `Azure object`

            Asserting party: the Azure subscription the organization is bound to.

            - `type: optional "azure"`

              default: azure

            - `subscription_id: string`

          - `Gcp object`

            Asserting party: the GCP project the organization is bound to.

            - `type: optional "gcp"`

              default: gcp

            - `project_number: string`

          - `Oidc object`

            Asserting party: a customer-registered OIDC federation issuer.

            - `type: optional "oidc"`

              default: oidc

            - `issuer: optional string or null`

              The federation issuer's URL. Null when the presented credential failed verification.

        - `ip_address: optional string or null`

        - `subject: optional string or null`

          The provider's verified identifier for the caller; its form depends on the provider.

        - `user_agent: optional string or null`

      - `AttestedDeviceActor object`

        An attested mobile device authenticated via Apple App Attest.

        - `type: optional "attested_device_actor"`

          default: attested_device_actor

        - `external_client_id: string`

        - `kid_hash: string`

        - `ip_address: optional string or null`

        - `user_agent: optional string or null`

    - `id: optional string`

      Unique identifier for the activity e.g. 'activity_abcd1234'

    - `created_at: optional string`

      When this activity occurred.

      format: date-time

    - `organization_id: optional string or null`

      Organization ID this activity is associated with

    - `organization_uuid: optional string or null`

      Organization UUID where the activity occurred. Null when the activity is not tied to an organization (for example, login and logout events or calls to the Compliance API).

    - `previous_role: optional string or null`

      The role the member held in the organization before leaving, e.g. "user" or "admin".

  - `OrgUserSharesRetained object`

    A member left or was removed from the organization while projects, skills, plugins, or chats they had shared were still shared, and those shares were kept.

    - `type: optional "org_user_shares_retained"`

      default: org_user_shares_retained

    - `actor: APIActor or UserActor or UnauthenticatedUserActor or 9 more`

      - `APIActor object`

        - `type: optional "api_actor"`

          default: api_actor

        - `api_key_id: string`

        - `ip_address: string`

        - `user_agent: string`

      - `UserActor object`

        - `type: optional "user_actor"`

          default: user_actor

        - `email_address: string`

          format: email

        - `ip_address: string`

        - `user_agent: string`

        - `user_id: string`

      - `UnauthenticatedUserActor object`

        - `type: optional "unauthenticated_user_actor"`

          default: unauthenticated_user_actor

        - `ip_address: string`

        - `user_agent: string`

        - `unauthenticated_email_address: optional string or null`

          format: email

      - `AnthropicActor object`

        - `type: optional "anthropic_actor"`

          default: anthropic_actor

        - `email_address: optional string or null`

          format: email

      - `SystemActor object`

        Automated background processing performed by Anthropic systems, acting
        without a user or customer credential.

        - `type: optional "system_actor"`

          default: system_actor

        - `service: optional string or null`

          Name of the automated process that performed the action, when known.

      - `AgentActor object`

        An agent acting under its own identity rather than a user's.

        - `type: optional "agent_actor"`

          default: agent_actor

        - `agent_id: string`

          The agent's ID, such as "cagt_01HX...".

      - `AdminAPIKeyActor object`

        - `type: optional "admin_api_key_actor"`

          default: admin_api_key_actor

        - `admin_api_key_id: string`

        - `ip_address: string`

        - `user_agent: string`

      - `ServiceAccountActor object`

        - `type: optional "service_account_actor"`

          default: service_account_actor

        - `ip_address: string`

        - `service_account_id: string`

        - `user_agent: string`

      - `ScimDirectorySyncActor object`

        - `type: optional "scim_directory_sync_actor"`

          default: scim_directory_sync_actor

        - `directory_id: string`

        - `workos_event_id: string`

        - `idp_connection_type: optional string or null`

      - `FederatedIdentityActor object`

        A federated external workload authenticated via a verified OIDC token.

        Carries the verified issuer, subject, and audience claims from the
        presented JWT.

        - `type: optional "federated_identity_actor"`

          default: federated_identity_actor

        - `issuer: string`

        - `subject: string`

        - `audience: optional array of string`

        - `ip_address: optional string or null`

        - `user_agent: optional string or null`

      - `FederatedActor object`

        An external identity asserted by a trusted provider — a cloud-provider
        gateway or a customer-registered federation issuer — acting without an
        Anthropic-provisioned account or service account.

        - `type: optional "federated_actor"`

          default: federated_actor

        - `provider: Aws or Azure or Gcp or Oidc`

          - `Aws object`

            Asserting party: the AWS account the organization is bound to.

            - `type: optional "aws"`

              default: aws

            - `account_id: string`

            - `signed_principal: string`

              The AWS-signed ARN of the IAM principal that requested the token.

          - `Azure object`

            Asserting party: the Azure subscription the organization is bound to.

            - `type: optional "azure"`

              default: azure

            - `subscription_id: string`

          - `Gcp object`

            Asserting party: the GCP project the organization is bound to.

            - `type: optional "gcp"`

              default: gcp

            - `project_number: string`

          - `Oidc object`

            Asserting party: a customer-registered OIDC federation issuer.

            - `type: optional "oidc"`

              default: oidc

            - `issuer: optional string or null`

              The federation issuer's URL. Null when the presented credential failed verification.

        - `ip_address: optional string or null`

        - `subject: optional string or null`

          The provider's verified identifier for the caller; its form depends on the provider.

        - `user_agent: optional string or null`

      - `AttestedDeviceActor object`

        An attested mobile device authenticated via Apple App Attest.

        - `type: optional "attested_device_actor"`

          default: attested_device_actor

        - `external_client_id: string`

        - `kid_hash: string`

        - `ip_address: optional string or null`

        - `user_agent: optional string or null`

    - `resource_count: number`

      Number of distinct resources the member had shared that are still shared, counted up to a fixed limit, so a lower bound when `truncated` is true; it can exceed the number of IDs listed below.

    - `share_count: number`

      Number of shares kept across those resources (one per audience a resource is shared with), counted up to the same limit, so a lower bound when `truncated` is true.

    - `truncated: boolean`

      True when the ID lists do not include every still-shared resource or the counts stopped at their limit.

    - `user_id: string`

      Tagged ID of the member who left or was removed.

    - `id: optional string`

      Unique identifier for the activity e.g. 'activity_abcd1234'

    - `claude_chat_ids: optional array of string`

      Tagged IDs of chats among those resources.

    - `claude_project_ids: optional array of string`

      Tagged IDs of projects among those resources; the four ID lists hold at most the first 50 resources between them.

    - `created_at: optional string`

      When this activity occurred.

      format: date-time

    - `organization_id: optional string or null`

      Organization ID this activity is associated with

    - `organization_uuid: optional string or null`

      Organization UUID where the activity occurred. Null when the activity is not tied to an organization (for example, login and logout events or calls to the Compliance API).

    - `plugin_ids: optional array of string`

      Tagged IDs of plugins among those resources.

    - `skill_ids: optional array of string`

      Tagged IDs of skills among those resources.

  - `OrgUserTrustedDevicesRevoked object`

    An organization admin revoked a member's trusted devices and signed the member out of all active sessions.

    - `type: optional "org_user_trusted_devices_revoked"`

      default: org_user_trusted_devices_revoked

    - `actor: APIActor or UserActor or UnauthenticatedUserActor or 9 more`

      - `APIActor object`

        - `type: optional "api_actor"`

          default: api_actor

        - `api_key_id: string`

        - `ip_address: string`

        - `user_agent: string`

      - `UserActor object`

        - `type: optional "user_actor"`

          default: user_actor

        - `email_address: string`

          format: email

        - `ip_address: string`

        - `user_agent: string`

        - `user_id: string`

      - `UnauthenticatedUserActor object`

        - `type: optional "unauthenticated_user_actor"`

          default: unauthenticated_user_actor

        - `ip_address: string`

        - `user_agent: string`

        - `unauthenticated_email_address: optional string or null`

          format: email

      - `AnthropicActor object`

        - `type: optional "anthropic_actor"`

          default: anthropic_actor

        - `email_address: optional string or null`

          format: email

      - `SystemActor object`

        Automated background processing performed by Anthropic systems, acting
        without a user or customer credential.

        - `type: optional "system_actor"`

          default: system_actor

        - `service: optional string or null`

          Name of the automated process that performed the action, when known.

      - `AgentActor object`

        An agent acting under its own identity rather than a user's.

        - `type: optional "agent_actor"`

          default: agent_actor

        - `agent_id: string`

          The agent's ID, such as "cagt_01HX...".

      - `AdminAPIKeyActor object`

        - `type: optional "admin_api_key_actor"`

          default: admin_api_key_actor

        - `admin_api_key_id: string`

        - `ip_address: string`

        - `user_agent: string`

      - `ServiceAccountActor object`

        - `type: optional "service_account_actor"`

          default: service_account_actor

        - `ip_address: string`

        - `service_account_id: string`

        - `user_agent: string`

      - `ScimDirectorySyncActor object`

        - `type: optional "scim_directory_sync_actor"`

          default: scim_directory_sync_actor

        - `directory_id: string`

        - `workos_event_id: string`

        - `idp_connection_type: optional string or null`

      - `FederatedIdentityActor object`

        A federated external workload authenticated via a verified OIDC token.

        Carries the verified issuer, subject, and audience claims from the
        presented JWT.

        - `type: optional "federated_identity_actor"`

          default: federated_identity_actor

        - `issuer: string`

        - `subject: string`

        - `audience: optional array of string`

        - `ip_address: optional string or null`

        - `user_agent: optional string or null`

      - `FederatedActor object`

        An external identity asserted by a trusted provider — a cloud-provider
        gateway or a customer-registered federation issuer — acting without an
        Anthropic-provisioned account or service account.

        - `type: optional "federated_actor"`

          default: federated_actor

        - `provider: Aws or Azure or Gcp or Oidc`

          - `Aws object`

            Asserting party: the AWS account the organization is bound to.

            - `type: optional "aws"`

              default: aws

            - `account_id: string`

            - `signed_principal: string`

              The AWS-signed ARN of the IAM principal that requested the token.

          - `Azure object`

            Asserting party: the Azure subscription the organization is bound to.

            - `type: optional "azure"`

              default: azure

            - `subscription_id: string`

          - `Gcp object`

            Asserting party: the GCP project the organization is bound to.

            - `type: optional "gcp"`

              default: gcp

            - `project_number: string`

          - `Oidc object`

            Asserting party: a customer-registered OIDC federation issuer.

            - `type: optional "oidc"`

              default: oidc

            - `issuer: optional string or null`

              The federation issuer's URL. Null when the presented credential failed verification.

        - `ip_address: optional string or null`

        - `subject: optional string or null`

          The provider's verified identifier for the caller; its form depends on the provider.

        - `user_agent: optional string or null`

      - `AttestedDeviceActor object`

        An attested mobile device authenticated via Apple App Attest.

        - `type: optional "attested_device_actor"`

          default: attested_device_actor

        - `external_client_id: string`

        - `kid_hash: string`

        - `ip_address: optional string or null`

        - `user_agent: optional string or null`

    - `completed: boolean`

      Whether the operation completed fully. False records an attempt that revoked the counted credentials but failed before finishing.

    - `devices_revoked_count: number`

      Number of trusted devices revoked

    - `sessions_revoked_count: number`

      Number of active sessions the member was signed out of

    - `user_id: string`

      Tagged ID of the member whose trusted devices were revoked

    - `id: optional string`

      Unique identifier for the activity e.g. 'activity_abcd1234'

    - `created_at: optional string`

      When this activity occurred.

      format: date-time

    - `organization_id: optional string or null`

      Organization ID this activity is associated with

    - `organization_uuid: optional string or null`

      Organization UUID where the activity occurred. Null when the activity is not tied to an organization (for example, login and logout events or calls to the Compliance API).

  - `OrgUserViewed object`

    An organization user was viewed.

    - `type: optional "org_user_viewed"`

      default: org_user_viewed

    - `actor: APIActor or UserActor or UnauthenticatedUserActor or 9 more`

      - `APIActor object`

        - `type: optional "api_actor"`

          default: api_actor

        - `api_key_id: string`

        - `ip_address: string`

        - `user_agent: string`

      - `UserActor object`

        - `type: optional "user_actor"`

          default: user_actor

        - `email_address: string`

          format: email

        - `ip_address: string`

        - `user_agent: string`

        - `user_id: string`

      - `UnauthenticatedUserActor object`

        - `type: optional "unauthenticated_user_actor"`

          default: unauthenticated_user_actor

        - `ip_address: string`

        - `user_agent: string`

        - `unauthenticated_email_address: optional string or null`

          format: email

      - `AnthropicActor object`

        - `type: optional "anthropic_actor"`

          default: anthropic_actor

        - `email_address: optional string or null`

          format: email

      - `SystemActor object`

        Automated background processing performed by Anthropic systems, acting
        without a user or customer credential.

        - `type: optional "system_actor"`

          default: system_actor

        - `service: optional string or null`

          Name of the automated process that performed the action, when known.

      - `AgentActor object`

        An agent acting under its own identity rather than a user's.

        - `type: optional "agent_actor"`

          default: agent_actor

        - `agent_id: string`

          The agent's ID, such as "cagt_01HX...".

      - `AdminAPIKeyActor object`

        - `type: optional "admin_api_key_actor"`

          default: admin_api_key_actor

        - `admin_api_key_id: string`

        - `ip_address: string`

        - `user_agent: string`

      - `ServiceAccountActor object`

        - `type: optional "service_account_actor"`

          default: service_account_actor

        - `ip_address: string`

        - `service_account_id: string`

        - `user_agent: string`

      - `ScimDirectorySyncActor object`

        - `type: optional "scim_directory_sync_actor"`

          default: scim_directory_sync_actor

        - `directory_id: string`

        - `workos_event_id: string`

        - `idp_connection_type: optional string or null`

      - `FederatedIdentityActor object`

        A federated external workload authenticated via a verified OIDC token.

        Carries the verified issuer, subject, and audience claims from the
        presented JWT.

        - `type: optional "federated_identity_actor"`

          default: federated_identity_actor

        - `issuer: string`

        - `subject: string`

        - `audience: optional array of string`

        - `ip_address: optional string or null`

        - `user_agent: optional string or null`

      - `FederatedActor object`

        An external identity asserted by a trusted provider — a cloud-provider
        gateway or a customer-registered federation issuer — acting without an
        Anthropic-provisioned account or service account.

        - `type: optional "federated_actor"`

          default: federated_actor

        - `provider: Aws or Azure or Gcp or Oidc`

          - `Aws object`

            Asserting party: the AWS account the organization is bound to.

            - `type: optional "aws"`

              default: aws

            - `account_id: string`

            - `signed_principal: string`

              The AWS-signed ARN of the IAM principal that requested the token.

          - `Azure object`

            Asserting party: the Azure subscription the organization is bound to.

            - `type: optional "azure"`

              default: azure

            - `subscription_id: string`

          - `Gcp object`

            Asserting party: the GCP project the organization is bound to.

            - `type: optional "gcp"`

              default: gcp

            - `project_number: string`

          - `Oidc object`

            Asserting party: a customer-registered OIDC federation issuer.

            - `type: optional "oidc"`

              default: oidc

            - `issuer: optional string or null`

              The federation issuer's URL. Null when the presented credential failed verification.

        - `ip_address: optional string or null`

        - `subject: optional string or null`

          The provider's verified identifier for the caller; its form depends on the provider.

        - `user_agent: optional string or null`

      - `AttestedDeviceActor object`

        An attested mobile device authenticated via Apple App Attest.

        - `type: optional "attested_device_actor"`

          default: attested_device_actor

        - `external_client_id: string`

        - `kid_hash: string`

        - `ip_address: optional string or null`

        - `user_agent: optional string or null`

    - `user_id: string`

      Tagged ID of the viewed user

    - `id: optional string`

      Unique identifier for the activity e.g. 'activity_abcd1234'

    - `created_at: optional string`

      When this activity occurred.

      format: date-time

    - `organization_id: optional string or null`

      Organization ID this activity is associated with

    - `organization_uuid: optional string or null`

      Organization UUID where the activity occurred. Null when the activity is not tied to an organization (for example, login and logout events or calls to the Compliance API).

  - `OrgUsersListed object`

    Organization users were listed.

    - `type: optional "org_users_listed"`

      default: org_users_listed

    - `actor: APIActor or UserActor or UnauthenticatedUserActor or 9 more`

      - `APIActor object`

        - `type: optional "api_actor"`

          default: api_actor

        - `api_key_id: string`

        - `ip_address: string`

        - `user_agent: string`

      - `UserActor object`

        - `type: optional "user_actor"`

          default: user_actor

        - `email_address: string`

          format: email

        - `ip_address: string`

        - `user_agent: string`

        - `user_id: string`

      - `UnauthenticatedUserActor object`

        - `type: optional "unauthenticated_user_actor"`

          default: unauthenticated_user_actor

        - `ip_address: string`

        - `user_agent: string`

        - `unauthenticated_email_address: optional string or null`

          format: email

      - `AnthropicActor object`

        - `type: optional "anthropic_actor"`

          default: anthropic_actor

        - `email_address: optional string or null`

          format: email

      - `SystemActor object`

        Automated background processing performed by Anthropic systems, acting
        without a user or customer credential.

        - `type: optional "system_actor"`

          default: system_actor

        - `service: optional string or null`

          Name of the automated process that performed the action, when known.

      - `AgentActor object`

        An agent acting under its own identity rather than a user's.

        - `type: optional "agent_actor"`

          default: agent_actor

        - `agent_id: string`

          The agent's ID, such as "cagt_01HX...".

      - `AdminAPIKeyActor object`

        - `type: optional "admin_api_key_actor"`

          default: admin_api_key_actor

        - `admin_api_key_id: string`

        - `ip_address: string`

        - `user_agent: string`

      - `ServiceAccountActor object`

        - `type: optional "service_account_actor"`

          default: service_account_actor

        - `ip_address: string`

        - `service_account_id: string`

        - `user_agent: string`

      - `ScimDirectorySyncActor object`

        - `type: optional "scim_directory_sync_actor"`

          default: scim_directory_sync_actor

        - `directory_id: string`

        - `workos_event_id: string`

        - `idp_connection_type: optional string or null`

      - `FederatedIdentityActor object`

        A federated external workload authenticated via a verified OIDC token.

        Carries the verified issuer, subject, and audience claims from the
        presented JWT.

        - `type: optional "federated_identity_actor"`

          default: federated_identity_actor

        - `issuer: string`

        - `subject: string`

        - `audience: optional array of string`

        - `ip_address: optional string or null`

        - `user_agent: optional string or null`

      - `FederatedActor object`

        An external identity asserted by a trusted provider — a cloud-provider
        gateway or a customer-registered federation issuer — acting without an
        Anthropic-provisioned account or service account.

        - `type: optional "federated_actor"`

          default: federated_actor

        - `provider: Aws or Azure or Gcp or Oidc`

          - `Aws object`

            Asserting party: the AWS account the organization is bound to.

            - `type: optional "aws"`

              default: aws

            - `account_id: string`

            - `signed_principal: string`

              The AWS-signed ARN of the IAM principal that requested the token.

          - `Azure object`

            Asserting party: the Azure subscription the organization is bound to.

            - `type: optional "azure"`

              default: azure

            - `subscription_id: string`

          - `Gcp object`

            Asserting party: the GCP project the organization is bound to.

            - `type: optional "gcp"`

              default: gcp

            - `project_number: string`

          - `Oidc object`

            Asserting party: a customer-registered OIDC federation issuer.

            - `type: optional "oidc"`

              default: oidc

            - `issuer: optional string or null`

              The federation issuer's URL. Null when the presented credential failed verification.

        - `ip_address: optional string or null`

        - `subject: optional string or null`

          The provider's verified identifier for the caller; its form depends on the provider.

        - `user_agent: optional string or null`

      - `AttestedDeviceActor object`

        An attested mobile device authenticated via Apple App Attest.

        - `type: optional "attested_device_actor"`

          default: attested_device_actor

        - `external_client_id: string`

        - `kid_hash: string`

        - `ip_address: optional string or null`

        - `user_agent: optional string or null`

    - `id: optional string`

      Unique identifier for the activity e.g. 'activity_abcd1234'

    - `created_at: optional string`

      When this activity occurred.

      format: date-time

    - `organization_id: optional string or null`

      Organization ID this activity is associated with

    - `organization_uuid: optional string or null`

      Organization UUID where the activity occurred. Null when the activity is not tied to an organization (for example, login and logout events or calls to the Compliance API).

  - `OrgWarningAppealSubmitted object`

    A member sent Anthropic a request to review a usage policy warning.

    - `type: optional "org_warning_appeal_submitted"`

      default: org_warning_appeal_submitted

    - `actor: APIActor or UserActor or UnauthenticatedUserActor or 9 more`

      - `APIActor object`

        - `type: optional "api_actor"`

          default: api_actor

        - `api_key_id: string`

        - `ip_address: string`

        - `user_agent: string`

      - `UserActor object`

        - `type: optional "user_actor"`

          default: user_actor

        - `email_address: string`

          format: email

        - `ip_address: string`

        - `user_agent: string`

        - `user_id: string`

      - `UnauthenticatedUserActor object`

        - `type: optional "unauthenticated_user_actor"`

          default: unauthenticated_user_actor

        - `ip_address: string`

        - `user_agent: string`

        - `unauthenticated_email_address: optional string or null`

          format: email

      - `AnthropicActor object`

        - `type: optional "anthropic_actor"`

          default: anthropic_actor

        - `email_address: optional string or null`

          format: email

      - `SystemActor object`

        Automated background processing performed by Anthropic systems, acting
        without a user or customer credential.

        - `type: optional "system_actor"`

          default: system_actor

        - `service: optional string or null`

          Name of the automated process that performed the action, when known.

      - `AgentActor object`

        An agent acting under its own identity rather than a user's.

        - `type: optional "agent_actor"`

          default: agent_actor

        - `agent_id: string`

          The agent's ID, such as "cagt_01HX...".

      - `AdminAPIKeyActor object`

        - `type: optional "admin_api_key_actor"`

          default: admin_api_key_actor

        - `admin_api_key_id: string`

        - `ip_address: string`

        - `user_agent: string`

      - `ServiceAccountActor object`

        - `type: optional "service_account_actor"`

          default: service_account_actor

        - `ip_address: string`

        - `service_account_id: string`

        - `user_agent: string`

      - `ScimDirectorySyncActor object`

        - `type: optional "scim_directory_sync_actor"`

          default: scim_directory_sync_actor

        - `directory_id: string`

        - `workos_event_id: string`

        - `idp_connection_type: optional string or null`

      - `FederatedIdentityActor object`

        A federated external workload authenticated via a verified OIDC token.

        Carries the verified issuer, subject, and audience claims from the
        presented JWT.

        - `type: optional "federated_identity_actor"`

          default: federated_identity_actor

        - `issuer: string`

        - `subject: string`

        - `audience: optional array of string`

        - `ip_address: optional string or null`

        - `user_agent: optional string or null`

      - `FederatedActor object`

        An external identity asserted by a trusted provider — a cloud-provider
        gateway or a customer-registered federation issuer — acting without an
        Anthropic-provisioned account or service account.

        - `type: optional "federated_actor"`

          default: federated_actor

        - `provider: Aws or Azure or Gcp or Oidc`

          - `Aws object`

            Asserting party: the AWS account the organization is bound to.

            - `type: optional "aws"`

              default: aws

            - `account_id: string`

            - `signed_principal: string`

              The AWS-signed ARN of the IAM principal that requested the token.

          - `Azure object`

            Asserting party: the Azure subscription the organization is bound to.

            - `type: optional "azure"`

              default: azure

            - `subscription_id: string`

          - `Gcp object`

            Asserting party: the GCP project the organization is bound to.

            - `type: optional "gcp"`

              default: gcp

            - `project_number: string`

          - `Oidc object`

            Asserting party: a customer-registered OIDC federation issuer.

            - `type: optional "oidc"`

              default: oidc

            - `issuer: optional string or null`

              The federation issuer's URL. Null when the presented credential failed verification.

        - `ip_address: optional string or null`

        - `subject: optional string or null`

          The provider's verified identifier for the caller; its form depends on the provider.

        - `user_agent: optional string or null`

      - `AttestedDeviceActor object`

        An attested mobile device authenticated via Apple App Attest.

        - `type: optional "attested_device_actor"`

          default: attested_device_actor

        - `external_client_id: string`

        - `kid_hash: string`

        - `ip_address: optional string or null`

        - `user_agent: optional string or null`

    - `warning_appeal_id: string`

      Tagged ID of the request, e.g. "wapl_01HX...".

    - `id: optional string`

      Unique identifier for the activity e.g. 'activity_abcd1234'

    - `created_at: optional string`

      When this activity occurred.

      format: date-time

    - `organization_id: optional string or null`

      Organization ID this activity is associated with

    - `organization_uuid: optional string or null`

      Organization UUID where the activity occurred. Null when the activity is not tied to an organization (for example, login and logout events or calls to the Compliance API).

  - `OrgWorkAcrossAppsDisabled object`

    The organization's "Let Claude work across apps" setting was turned off.

    - `type: optional "org_work_across_apps_disabled"`

      default: org_work_across_apps_disabled

    - `actor: APIActor or UserActor or UnauthenticatedUserActor or 9 more`

      - `APIActor object`

        - `type: optional "api_actor"`

          default: api_actor

        - `api_key_id: string`

        - `ip_address: string`

        - `user_agent: string`

      - `UserActor object`

        - `type: optional "user_actor"`

          default: user_actor

        - `email_address: string`

          format: email

        - `ip_address: string`

        - `user_agent: string`

        - `user_id: string`

      - `UnauthenticatedUserActor object`

        - `type: optional "unauthenticated_user_actor"`

          default: unauthenticated_user_actor

        - `ip_address: string`

        - `user_agent: string`

        - `unauthenticated_email_address: optional string or null`

          format: email

      - `AnthropicActor object`

        - `type: optional "anthropic_actor"`

          default: anthropic_actor

        - `email_address: optional string or null`

          format: email

      - `SystemActor object`

        Automated background processing performed by Anthropic systems, acting
        without a user or customer credential.

        - `type: optional "system_actor"`

          default: system_actor

        - `service: optional string or null`

          Name of the automated process that performed the action, when known.

      - `AgentActor object`

        An agent acting under its own identity rather than a user's.

        - `type: optional "agent_actor"`

          default: agent_actor

        - `agent_id: string`

          The agent's ID, such as "cagt_01HX...".

      - `AdminAPIKeyActor object`

        - `type: optional "admin_api_key_actor"`

          default: admin_api_key_actor

        - `admin_api_key_id: string`

        - `ip_address: string`

        - `user_agent: string`

      - `ServiceAccountActor object`

        - `type: optional "service_account_actor"`

          default: service_account_actor

        - `ip_address: string`

        - `service_account_id: string`

        - `user_agent: string`

      - `ScimDirectorySyncActor object`

        - `type: optional "scim_directory_sync_actor"`

          default: scim_directory_sync_actor

        - `directory_id: string`

        - `workos_event_id: string`

        - `idp_connection_type: optional string or null`

      - `FederatedIdentityActor object`

        A federated external workload authenticated via a verified OIDC token.

        Carries the verified issuer, subject, and audience claims from the
        presented JWT.

        - `type: optional "federated_identity_actor"`

          default: federated_identity_actor

        - `issuer: string`

        - `subject: string`

        - `audience: optional array of string`

        - `ip_address: optional string or null`

        - `user_agent: optional string or null`

      - `FederatedActor object`

        An external identity asserted by a trusted provider — a cloud-provider
        gateway or a customer-registered federation issuer — acting without an
        Anthropic-provisioned account or service account.

        - `type: optional "federated_actor"`

          default: federated_actor

        - `provider: Aws or Azure or Gcp or Oidc`

          - `Aws object`

            Asserting party: the AWS account the organization is bound to.

            - `type: optional "aws"`

              default: aws

            - `account_id: string`

            - `signed_principal: string`

              The AWS-signed ARN of the IAM principal that requested the token.

          - `Azure object`

            Asserting party: the Azure subscription the organization is bound to.

            - `type: optional "azure"`

              default: azure

            - `subscription_id: string`

          - `Gcp object`

            Asserting party: the GCP project the organization is bound to.

            - `type: optional "gcp"`

              default: gcp

            - `project_number: string`

          - `Oidc object`

            Asserting party: a customer-registered OIDC federation issuer.

            - `type: optional "oidc"`

              default: oidc

            - `issuer: optional string or null`

              The federation issuer's URL. Null when the presented credential failed verification.

        - `ip_address: optional string or null`

        - `subject: optional string or null`

          The provider's verified identifier for the caller; its form depends on the provider.

        - `user_agent: optional string or null`

      - `AttestedDeviceActor object`

        An attested mobile device authenticated via Apple App Attest.

        - `type: optional "attested_device_actor"`

          default: attested_device_actor

        - `external_client_id: string`

        - `kid_hash: string`

        - `ip_address: optional string or null`

        - `user_agent: optional string or null`

    - `id: optional string`

      Unique identifier for the activity e.g. 'activity_abcd1234'

    - `created_at: optional string`

      When this activity occurred.

      format: date-time

    - `current_value: optional boolean or null`

      Setting value immediately after this change

    - `organization_id: optional string or null`

      Organization ID this activity is associated with

    - `organization_uuid: optional string or null`

      Organization UUID where the activity occurred. Null when the activity is not tied to an organization (for example, login and logout events or calls to the Compliance API).

    - `previous_value: optional boolean or null`

      Setting value immediately before this change

  - `OrgWorkAcrossAppsEnabled object`

    The organization's "Let Claude work across apps" setting was turned on.

    - `type: optional "org_work_across_apps_enabled"`

      default: org_work_across_apps_enabled

    - `actor: APIActor or UserActor or UnauthenticatedUserActor or 9 more`

      - `APIActor object`

        - `type: optional "api_actor"`

          default: api_actor

        - `api_key_id: string`

        - `ip_address: string`

        - `user_agent: string`

      - `UserActor object`

        - `type: optional "user_actor"`

          default: user_actor

        - `email_address: string`

          format: email

        - `ip_address: string`

        - `user_agent: string`

        - `user_id: string`

      - `UnauthenticatedUserActor object`

        - `type: optional "unauthenticated_user_actor"`

          default: unauthenticated_user_actor

        - `ip_address: string`

        - `user_agent: string`

        - `unauthenticated_email_address: optional string or null`

          format: email

      - `AnthropicActor object`

        - `type: optional "anthropic_actor"`

          default: anthropic_actor

        - `email_address: optional string or null`

          format: email

      - `SystemActor object`

        Automated background processing performed by Anthropic systems, acting
        without a user or customer credential.

        - `type: optional "system_actor"`

          default: system_actor

        - `service: optional string or null`

          Name of the automated process that performed the action, when known.

      - `AgentActor object`

        An agent acting under its own identity rather than a user's.

        - `type: optional "agent_actor"`

          default: agent_actor

        - `agent_id: string`

          The agent's ID, such as "cagt_01HX...".

      - `AdminAPIKeyActor object`

        - `type: optional "admin_api_key_actor"`

          default: admin_api_key_actor

        - `admin_api_key_id: string`

        - `ip_address: string`

        - `user_agent: string`

      - `ServiceAccountActor object`

        - `type: optional "service_account_actor"`

          default: service_account_actor

        - `ip_address: string`

        - `service_account_id: string`

        - `user_agent: string`

      - `ScimDirectorySyncActor object`

        - `type: optional "scim_directory_sync_actor"`

          default: scim_directory_sync_actor

        - `directory_id: string`

        - `workos_event_id: string`

        - `idp_connection_type: optional string or null`

      - `FederatedIdentityActor object`

        A federated external workload authenticated via a verified OIDC token.

        Carries the verified issuer, subject, and audience claims from the
        presented JWT.

        - `type: optional "federated_identity_actor"`

          default: federated_identity_actor

        - `issuer: string`

        - `subject: string`

        - `audience: optional array of string`

        - `ip_address: optional string or null`

        - `user_agent: optional string or null`

      - `FederatedActor object`

        An external identity asserted by a trusted provider — a cloud-provider
        gateway or a customer-registered federation issuer — acting without an
        Anthropic-provisioned account or service account.

        - `type: optional "federated_actor"`

          default: federated_actor

        - `provider: Aws or Azure or Gcp or Oidc`

          - `Aws object`

            Asserting party: the AWS account the organization is bound to.

            - `type: optional "aws"`

              default: aws

            - `account_id: string`

            - `signed_principal: string`

              The AWS-signed ARN of the IAM principal that requested the token.

          - `Azure object`

            Asserting party: the Azure subscription the organization is bound to.

            - `type: optional "azure"`

              default: azure

            - `subscription_id: string`

          - `Gcp object`

            Asserting party: the GCP project the organization is bound to.

            - `type: optional "gcp"`

              default: gcp

            - `project_number: string`

          - `Oidc object`

            Asserting party: a customer-registered OIDC federation issuer.

            - `type: optional "oidc"`

              default: oidc

            - `issuer: optional string or null`

              The federation issuer's URL. Null when the presented credential failed verification.

        - `ip_address: optional string or null`

        - `subject: optional string or null`

          The provider's verified identifier for the caller; its form depends on the provider.

        - `user_agent: optional string or null`

      - `AttestedDeviceActor object`

        An attested mobile device authenticated via Apple App Attest.

        - `type: optional "attested_device_actor"`

          default: attested_device_actor

        - `external_client_id: string`

        - `kid_hash: string`

        - `ip_address: optional string or null`

        - `user_agent: optional string or null`

    - `id: optional string`

      Unique identifier for the activity e.g. 'activity_abcd1234'

    - `created_at: optional string`

      When this activity occurred.

      format: date-time

    - `current_value: optional boolean or null`

      Setting value immediately after this change

    - `organization_id: optional string or null`

      Organization ID this activity is associated with

    - `organization_uuid: optional string or null`

      Organization UUID where the activity occurred. Null when the activity is not tied to an organization (for example, login and logout events or calls to the Compliance API).

    - `previous_value: optional boolean or null`

      Setting value immediately before this change

  - `OrgWorkspacePolicyUpdated object`

    An organization updated its Workspace Policy. Each member is included only when the organization is enabled for it.

    - `type: optional "org_workspace_policy_updated"`

      default: org_workspace_policy_updated

    - `actor: APIActor or UserActor or UnauthenticatedUserActor or 9 more`

      - `APIActor object`

        - `type: optional "api_actor"`

          default: api_actor

        - `api_key_id: string`

        - `ip_address: string`

        - `user_agent: string`

      - `UserActor object`

        - `type: optional "user_actor"`

          default: user_actor

        - `email_address: string`

          format: email

        - `ip_address: string`

        - `user_agent: string`

        - `user_id: string`

      - `UnauthenticatedUserActor object`

        - `type: optional "unauthenticated_user_actor"`

          default: unauthenticated_user_actor

        - `ip_address: string`

        - `user_agent: string`

        - `unauthenticated_email_address: optional string or null`

          format: email

      - `AnthropicActor object`

        - `type: optional "anthropic_actor"`

          default: anthropic_actor

        - `email_address: optional string or null`

          format: email

      - `SystemActor object`

        Automated background processing performed by Anthropic systems, acting
        without a user or customer credential.

        - `type: optional "system_actor"`

          default: system_actor

        - `service: optional string or null`

          Name of the automated process that performed the action, when known.

      - `AgentActor object`

        An agent acting under its own identity rather than a user's.

        - `type: optional "agent_actor"`

          default: agent_actor

        - `agent_id: string`

          The agent's ID, such as "cagt_01HX...".

      - `AdminAPIKeyActor object`

        - `type: optional "admin_api_key_actor"`

          default: admin_api_key_actor

        - `admin_api_key_id: string`

        - `ip_address: string`

        - `user_agent: string`

      - `ServiceAccountActor object`

        - `type: optional "service_account_actor"`

          default: service_account_actor

        - `ip_address: string`

        - `service_account_id: string`

        - `user_agent: string`

      - `ScimDirectorySyncActor object`

        - `type: optional "scim_directory_sync_actor"`

          default: scim_directory_sync_actor

        - `directory_id: string`

        - `workos_event_id: string`

        - `idp_connection_type: optional string or null`

      - `FederatedIdentityActor object`

        A federated external workload authenticated via a verified OIDC token.

        Carries the verified issuer, subject, and audience claims from the
        presented JWT.

        - `type: optional "federated_identity_actor"`

          default: federated_identity_actor

        - `issuer: string`

        - `subject: string`

        - `audience: optional array of string`

        - `ip_address: optional string or null`

        - `user_agent: optional string or null`

      - `FederatedActor object`

        An external identity asserted by a trusted provider — a cloud-provider
        gateway or a customer-registered federation issuer — acting without an
        Anthropic-provisioned account or service account.

        - `type: optional "federated_actor"`

          default: federated_actor

        - `provider: Aws or Azure or Gcp or Oidc`

          - `Aws object`

            Asserting party: the AWS account the organization is bound to.

            - `type: optional "aws"`

              default: aws

            - `account_id: string`

            - `signed_principal: string`

              The AWS-signed ARN of the IAM principal that requested the token.

          - `Azure object`

            Asserting party: the Azure subscription the organization is bound to.

            - `type: optional "azure"`

              default: azure

            - `subscription_id: string`

          - `Gcp object`

            Asserting party: the GCP project the organization is bound to.

            - `type: optional "gcp"`

              default: gcp

            - `project_number: string`

          - `Oidc object`

            Asserting party: a customer-registered OIDC federation issuer.

            - `type: optional "oidc"`

              default: oidc

            - `issuer: optional string or null`

              The federation issuer's URL. Null when the presented credential failed verification.

        - `ip_address: optional string or null`

        - `subject: optional string or null`

          The provider's verified identifier for the caller; its form depends on the provider.

        - `user_agent: optional string or null`

      - `AttestedDeviceActor object`

        An attested mobile device authenticated via Apple App Attest.

        - `type: optional "attested_device_actor"`

          default: attested_device_actor

        - `external_client_id: string`

        - `kid_hash: string`

        - `ip_address: optional string or null`

        - `user_agent: optional string or null`

    - `id: optional string`

      Unique identifier for the activity e.g. 'activity_abcd1234'

    - `created_at: optional string`

      When this activity occurred.

      format: date-time

    - `external_key: optional Optional or RequiredAny or RequiredSpecific or null`

      Whether a Workspace that retains inference data must have a customer-managed key, and which keys it may use, after the update

      - `Optional object`

        A Workspace does not have to have a customer-managed key.

        - `type: optional "optional"`

          default: optional

      - `RequiredAny object`

        A Workspace that retains inference data must have a customer-managed key; any key is allowed.

        - `type: optional "required_any"`

          default: required_any

      - `RequiredSpecific object`

        A Workspace that retains inference data must use a listed customer-managed key, or one bound to its user profile.

        - `type: optional "required_specific"`

          default: required_specific

        - `external_key_ids: optional array of string`

          Tagged IDs of the keys not bound to a user profile that a Workspace may use, in order

    - `human_review: optional Optional or RequiredEnabled or RequiredDisabled or null`

      Whether a Workspace that retains inference data must have human review on or off, after the update

      - `Optional object`

        A Workspace may have human review on or off.

        - `type: optional "optional"`

          default: optional

        - `default: "disabled" or "enabled" or "unspecified"`

          The policy's default human review setting, which neither restricts nor changes any Workspace

          - `"disabled"`

          - `"enabled"`

          - `"unspecified"`

      - `RequiredEnabled object`

        A Workspace that retains inference data must have human review on.

        - `type: optional "required_enabled"`

          default: required_enabled

      - `RequiredDisabled object`

        A Workspace that retains inference data must have human review off.

        - `type: optional "required_disabled"`

          default: required_disabled

    - `organization_id: optional string or null`

      Organization ID this activity is associated with

    - `organization_uuid: optional string or null`

      Organization UUID where the activity occurred. Null when the activity is not tied to an organization (for example, login and logout events or calls to the Compliance API).

    - `safeguards_storage: optional Optional or RequiredAny or RequiredSpecific or null`

      Whether a Workspace that retains inference data must keep its safeguards data in External Storage, and which storage it may use, after the update

      - `Optional object`

        A Workspace does not have to use External Storage for this purpose.

        - `type: optional "optional"`

          default: optional

      - `RequiredAny object`

        A Workspace that retains inference data must use External Storage for this purpose; any storage is allowed.

        - `type: optional "required_any"`

          default: required_any

      - `RequiredSpecific object`

        A Workspace that retains inference data must use listed External Storage for this purpose, or storage bound to its user profile.

        - `type: optional "required_specific"`

          default: required_specific

        - `external_storage_ids: optional array of string`

          Tagged IDs of the External Storage not bound to a user profile that a Workspace may use for this purpose, in order

    - `transcripts_storage: optional Optional or RequiredAny or RequiredSpecific or null`

      Whether a Workspace that retains inference data must keep copies of its transcripts and cases in External Storage, and which storage it may use, after the update

      - `Optional object`

        A Workspace does not have to use External Storage for this purpose.

        - `type: optional "optional"`

          default: optional

      - `RequiredAny object`

        A Workspace that retains inference data must use External Storage for this purpose; any storage is allowed.

        - `type: optional "required_any"`

          default: required_any

      - `RequiredSpecific object`

        A Workspace that retains inference data must use listed External Storage for this purpose, or storage bound to its user profile.

        - `type: optional "required_specific"`

          default: required_specific

        - `external_storage_ids: optional array of string`

          Tagged IDs of the External Storage not bound to a user profile that a Workspace may use for this purpose, in order

  - `OrganizationAddressUpdated object`

    The organization's billing or shipping address was updated.

    - `type: optional "organization_address_updated"`

      default: organization_address_updated

    - `actor: APIActor or UserActor or UnauthenticatedUserActor or 9 more`

      - `APIActor object`

        - `type: optional "api_actor"`

          default: api_actor

        - `api_key_id: string`

        - `ip_address: string`

        - `user_agent: string`

      - `UserActor object`

        - `type: optional "user_actor"`

          default: user_actor

        - `email_address: string`

          format: email

        - `ip_address: string`

        - `user_agent: string`

        - `user_id: string`

      - `UnauthenticatedUserActor object`

        - `type: optional "unauthenticated_user_actor"`

          default: unauthenticated_user_actor

        - `ip_address: string`

        - `user_agent: string`

        - `unauthenticated_email_address: optional string or null`

          format: email

      - `AnthropicActor object`

        - `type: optional "anthropic_actor"`

          default: anthropic_actor

        - `email_address: optional string or null`

          format: email

      - `SystemActor object`

        Automated background processing performed by Anthropic systems, acting
        without a user or customer credential.

        - `type: optional "system_actor"`

          default: system_actor

        - `service: optional string or null`

          Name of the automated process that performed the action, when known.

      - `AgentActor object`

        An agent acting under its own identity rather than a user's.

        - `type: optional "agent_actor"`

          default: agent_actor

        - `agent_id: string`

          The agent's ID, such as "cagt_01HX...".

      - `AdminAPIKeyActor object`

        - `type: optional "admin_api_key_actor"`

          default: admin_api_key_actor

        - `admin_api_key_id: string`

        - `ip_address: string`

        - `user_agent: string`

      - `ServiceAccountActor object`

        - `type: optional "service_account_actor"`

          default: service_account_actor

        - `ip_address: string`

        - `service_account_id: string`

        - `user_agent: string`

      - `ScimDirectorySyncActor object`

        - `type: optional "scim_directory_sync_actor"`

          default: scim_directory_sync_actor

        - `directory_id: string`

        - `workos_event_id: string`

        - `idp_connection_type: optional string or null`

      - `FederatedIdentityActor object`

        A federated external workload authenticated via a verified OIDC token.

        Carries the verified issuer, subject, and audience claims from the
        presented JWT.

        - `type: optional "federated_identity_actor"`

          default: federated_identity_actor

        - `issuer: string`

        - `subject: string`

        - `audience: optional array of string`

        - `ip_address: optional string or null`

        - `user_agent: optional string or null`

      - `FederatedActor object`

        An external identity asserted by a trusted provider — a cloud-provider
        gateway or a customer-registered federation issuer — acting without an
        Anthropic-provisioned account or service account.

        - `type: optional "federated_actor"`

          default: federated_actor

        - `provider: Aws or Azure or Gcp or Oidc`

          - `Aws object`

            Asserting party: the AWS account the organization is bound to.

            - `type: optional "aws"`

              default: aws

            - `account_id: string`

            - `signed_principal: string`

              The AWS-signed ARN of the IAM principal that requested the token.

          - `Azure object`

            Asserting party: the Azure subscription the organization is bound to.

            - `type: optional "azure"`

              default: azure

            - `subscription_id: string`

          - `Gcp object`

            Asserting party: the GCP project the organization is bound to.

            - `type: optional "gcp"`

              default: gcp

            - `project_number: string`

          - `Oidc object`

            Asserting party: a customer-registered OIDC federation issuer.

            - `type: optional "oidc"`

              default: oidc

            - `issuer: optional string or null`

              The federation issuer's URL. Null when the presented credential failed verification.

        - `ip_address: optional string or null`

        - `subject: optional string or null`

          The provider's verified identifier for the caller; its form depends on the provider.

        - `user_agent: optional string or null`

      - `AttestedDeviceActor object`

        An attested mobile device authenticated via Apple App Attest.

        - `type: optional "attested_device_actor"`

          default: attested_device_actor

        - `external_client_id: string`

        - `kid_hash: string`

        - `ip_address: optional string or null`

        - `user_agent: optional string or null`

    - `id: optional string`

      Unique identifier for the activity e.g. 'activity_abcd1234'

    - `billing_address_updated: optional boolean or null`

      Whether the billing address was updated.

    - `billing_name_updated: optional boolean or null`

      Whether the billing name was updated.

    - `created_at: optional string`

      When this activity occurred.

      format: date-time

    - `organization_id: optional string or null`

      Organization ID this activity is associated with

    - `organization_uuid: optional string or null`

      Organization UUID where the activity occurred. Null when the activity is not tied to an organization (for example, login and logout events or calls to the Compliance API).

    - `shipping_address_updated: optional boolean or null`

      Whether the shipping address was updated.

    - `shipping_name_updated: optional boolean or null`

      Whether the shipping name was updated.

  - `OrganizationIconDeleted object`

    Organization's custom icon deleted.

    - `type: optional "organization_icon_deleted"`

      default: organization_icon_deleted

    - `actor: APIActor or UserActor or UnauthenticatedUserActor or 9 more`

      - `APIActor object`

        - `type: optional "api_actor"`

          default: api_actor

        - `api_key_id: string`

        - `ip_address: string`

        - `user_agent: string`

      - `UserActor object`

        - `type: optional "user_actor"`

          default: user_actor

        - `email_address: string`

          format: email

        - `ip_address: string`

        - `user_agent: string`

        - `user_id: string`

      - `UnauthenticatedUserActor object`

        - `type: optional "unauthenticated_user_actor"`

          default: unauthenticated_user_actor

        - `ip_address: string`

        - `user_agent: string`

        - `unauthenticated_email_address: optional string or null`

          format: email

      - `AnthropicActor object`

        - `type: optional "anthropic_actor"`

          default: anthropic_actor

        - `email_address: optional string or null`

          format: email

      - `SystemActor object`

        Automated background processing performed by Anthropic systems, acting
        without a user or customer credential.

        - `type: optional "system_actor"`

          default: system_actor

        - `service: optional string or null`

          Name of the automated process that performed the action, when known.

      - `AgentActor object`

        An agent acting under its own identity rather than a user's.

        - `type: optional "agent_actor"`

          default: agent_actor

        - `agent_id: string`

          The agent's ID, such as "cagt_01HX...".

      - `AdminAPIKeyActor object`

        - `type: optional "admin_api_key_actor"`

          default: admin_api_key_actor

        - `admin_api_key_id: string`

        - `ip_address: string`

        - `user_agent: string`

      - `ServiceAccountActor object`

        - `type: optional "service_account_actor"`

          default: service_account_actor

        - `ip_address: string`

        - `service_account_id: string`

        - `user_agent: string`

      - `ScimDirectorySyncActor object`

        - `type: optional "scim_directory_sync_actor"`

          default: scim_directory_sync_actor

        - `directory_id: string`

        - `workos_event_id: string`

        - `idp_connection_type: optional string or null`

      - `FederatedIdentityActor object`

        A federated external workload authenticated via a verified OIDC token.

        Carries the verified issuer, subject, and audience claims from the
        presented JWT.

        - `type: optional "federated_identity_actor"`

          default: federated_identity_actor

        - `issuer: string`

        - `subject: string`

        - `audience: optional array of string`

        - `ip_address: optional string or null`

        - `user_agent: optional string or null`

      - `FederatedActor object`

        An external identity asserted by a trusted provider — a cloud-provider
        gateway or a customer-registered federation issuer — acting without an
        Anthropic-provisioned account or service account.

        - `type: optional "federated_actor"`

          default: federated_actor

        - `provider: Aws or Azure or Gcp or Oidc`

          - `Aws object`

            Asserting party: the AWS account the organization is bound to.

            - `type: optional "aws"`

              default: aws

            - `account_id: string`

            - `signed_principal: string`

              The AWS-signed ARN of the IAM principal that requested the token.

          - `Azure object`

            Asserting party: the Azure subscription the organization is bound to.

            - `type: optional "azure"`

              default: azure

            - `subscription_id: string`

          - `Gcp object`

            Asserting party: the GCP project the organization is bound to.

            - `type: optional "gcp"`

              default: gcp

            - `project_number: string`

          - `Oidc object`

            Asserting party: a customer-registered OIDC federation issuer.

            - `type: optional "oidc"`

              default: oidc

            - `issuer: optional string or null`

              The federation issuer's URL. Null when the presented credential failed verification.

        - `ip_address: optional string or null`

        - `subject: optional string or null`

          The provider's verified identifier for the caller; its form depends on the provider.

        - `user_agent: optional string or null`

      - `AttestedDeviceActor object`

        An attested mobile device authenticated via Apple App Attest.

        - `type: optional "attested_device_actor"`

          default: attested_device_actor

        - `external_client_id: string`

        - `kid_hash: string`

        - `ip_address: optional string or null`

        - `user_agent: optional string or null`

    - `id: optional string`

      Unique identifier for the activity e.g. 'activity_abcd1234'

    - `created_at: optional string`

      When this activity occurred.

      format: date-time

    - `organization_id: optional string or null`

      Organization ID this activity is associated with

    - `organization_uuid: optional string or null`

      Organization UUID where the activity occurred. Null when the activity is not tied to an organization (for example, login and logout events or calls to the Compliance API).

  - `OrganizationIconUpdated object`

    Organization's custom icon uploaded or replaced.

    - `type: optional "organization_icon_updated"`

      default: organization_icon_updated

    - `actor: APIActor or UserActor or UnauthenticatedUserActor or 9 more`

      - `APIActor object`

        - `type: optional "api_actor"`

          default: api_actor

        - `api_key_id: string`

        - `ip_address: string`

        - `user_agent: string`

      - `UserActor object`

        - `type: optional "user_actor"`

          default: user_actor

        - `email_address: string`

          format: email

        - `ip_address: string`

        - `user_agent: string`

        - `user_id: string`

      - `UnauthenticatedUserActor object`

        - `type: optional "unauthenticated_user_actor"`

          default: unauthenticated_user_actor

        - `ip_address: string`

        - `user_agent: string`

        - `unauthenticated_email_address: optional string or null`

          format: email

      - `AnthropicActor object`

        - `type: optional "anthropic_actor"`

          default: anthropic_actor

        - `email_address: optional string or null`

          format: email

      - `SystemActor object`

        Automated background processing performed by Anthropic systems, acting
        without a user or customer credential.

        - `type: optional "system_actor"`

          default: system_actor

        - `service: optional string or null`

          Name of the automated process that performed the action, when known.

      - `AgentActor object`

        An agent acting under its own identity rather than a user's.

        - `type: optional "agent_actor"`

          default: agent_actor

        - `agent_id: string`

          The agent's ID, such as "cagt_01HX...".

      - `AdminAPIKeyActor object`

        - `type: optional "admin_api_key_actor"`

          default: admin_api_key_actor

        - `admin_api_key_id: string`

        - `ip_address: string`

        - `user_agent: string`

      - `ServiceAccountActor object`

        - `type: optional "service_account_actor"`

          default: service_account_actor

        - `ip_address: string`

        - `service_account_id: string`

        - `user_agent: string`

      - `ScimDirectorySyncActor object`

        - `type: optional "scim_directory_sync_actor"`

          default: scim_directory_sync_actor

        - `directory_id: string`

        - `workos_event_id: string`

        - `idp_connection_type: optional string or null`

      - `FederatedIdentityActor object`

        A federated external workload authenticated via a verified OIDC token.

        Carries the verified issuer, subject, and audience claims from the
        presented JWT.

        - `type: optional "federated_identity_actor"`

          default: federated_identity_actor

        - `issuer: string`

        - `subject: string`

        - `audience: optional array of string`

        - `ip_address: optional string or null`

        - `user_agent: optional string or null`

      - `FederatedActor object`

        An external identity asserted by a trusted provider — a cloud-provider
        gateway or a customer-registered federation issuer — acting without an
        Anthropic-provisioned account or service account.

        - `type: optional "federated_actor"`

          default: federated_actor

        - `provider: Aws or Azure or Gcp or Oidc`

          - `Aws object`

            Asserting party: the AWS account the organization is bound to.

            - `type: optional "aws"`

              default: aws

            - `account_id: string`

            - `signed_principal: string`

              The AWS-signed ARN of the IAM principal that requested the token.

          - `Azure object`

            Asserting party: the Azure subscription the organization is bound to.

            - `type: optional "azure"`

              default: azure

            - `subscription_id: string`

          - `Gcp object`

            Asserting party: the GCP project the organization is bound to.

            - `type: optional "gcp"`

              default: gcp

            - `project_number: string`

          - `Oidc object`

            Asserting party: a customer-registered OIDC federation issuer.

            - `type: optional "oidc"`

              default: oidc

            - `issuer: optional string or null`

              The federation issuer's URL. Null when the presented credential failed verification.

        - `ip_address: optional string or null`

        - `subject: optional string or null`

          The provider's verified identifier for the caller; its form depends on the provider.

        - `user_agent: optional string or null`

      - `AttestedDeviceActor object`

        An attested mobile device authenticated via Apple App Attest.

        - `type: optional "attested_device_actor"`

          default: attested_device_actor

        - `external_client_id: string`

        - `kid_hash: string`

        - `ip_address: optional string or null`

        - `user_agent: optional string or null`

    - `id: optional string`

      Unique identifier for the activity e.g. 'activity_abcd1234'

    - `created_at: optional string`

      When this activity occurred.

      format: date-time

    - `organization_id: optional string or null`

      Organization ID this activity is associated with

    - `organization_uuid: optional string or null`

      Organization UUID where the activity occurred. Null when the activity is not tied to an organization (for example, login and logout events or calls to the Compliance API).

  - `ClaudeOrganizationSettingsUpdated object`

    Organization settings were updated.

    - `type: optional "claude_organization_settings_updated"`

      default: claude_organization_settings_updated

    - `actor: APIActor or UserActor or UnauthenticatedUserActor or 9 more`

      - `APIActor object`

        - `type: optional "api_actor"`

          default: api_actor

        - `api_key_id: string`

        - `ip_address: string`

        - `user_agent: string`

      - `UserActor object`

        - `type: optional "user_actor"`

          default: user_actor

        - `email_address: string`

          format: email

        - `ip_address: string`

        - `user_agent: string`

        - `user_id: string`

      - `UnauthenticatedUserActor object`

        - `type: optional "unauthenticated_user_actor"`

          default: unauthenticated_user_actor

        - `ip_address: string`

        - `user_agent: string`

        - `unauthenticated_email_address: optional string or null`

          format: email

      - `AnthropicActor object`

        - `type: optional "anthropic_actor"`

          default: anthropic_actor

        - `email_address: optional string or null`

          format: email

      - `SystemActor object`

        Automated background processing performed by Anthropic systems, acting
        without a user or customer credential.

        - `type: optional "system_actor"`

          default: system_actor

        - `service: optional string or null`

          Name of the automated process that performed the action, when known.

      - `AgentActor object`

        An agent acting under its own identity rather than a user's.

        - `type: optional "agent_actor"`

          default: agent_actor

        - `agent_id: string`

          The agent's ID, such as "cagt_01HX...".

      - `AdminAPIKeyActor object`

        - `type: optional "admin_api_key_actor"`

          default: admin_api_key_actor

        - `admin_api_key_id: string`

        - `ip_address: string`

        - `user_agent: string`

      - `ServiceAccountActor object`

        - `type: optional "service_account_actor"`

          default: service_account_actor

        - `ip_address: string`

        - `service_account_id: string`

        - `user_agent: string`

      - `ScimDirectorySyncActor object`

        - `type: optional "scim_directory_sync_actor"`

          default: scim_directory_sync_actor

        - `directory_id: string`

        - `workos_event_id: string`

        - `idp_connection_type: optional string or null`

      - `FederatedIdentityActor object`

        A federated external workload authenticated via a verified OIDC token.

        Carries the verified issuer, subject, and audience claims from the
        presented JWT.

        - `type: optional "federated_identity_actor"`

          default: federated_identity_actor

        - `issuer: string`

        - `subject: string`

        - `audience: optional array of string`

        - `ip_address: optional string or null`

        - `user_agent: optional string or null`

      - `FederatedActor object`

        An external identity asserted by a trusted provider — a cloud-provider
        gateway or a customer-registered federation issuer — acting without an
        Anthropic-provisioned account or service account.

        - `type: optional "federated_actor"`

          default: federated_actor

        - `provider: Aws or Azure or Gcp or Oidc`

          - `Aws object`

            Asserting party: the AWS account the organization is bound to.

            - `type: optional "aws"`

              default: aws

            - `account_id: string`

            - `signed_principal: string`

              The AWS-signed ARN of the IAM principal that requested the token.

          - `Azure object`

            Asserting party: the Azure subscription the organization is bound to.

            - `type: optional "azure"`

              default: azure

            - `subscription_id: string`

          - `Gcp object`

            Asserting party: the GCP project the organization is bound to.

            - `type: optional "gcp"`

              default: gcp

            - `project_number: string`

          - `Oidc object`

            Asserting party: a customer-registered OIDC federation issuer.

            - `type: optional "oidc"`

              default: oidc

            - `issuer: optional string or null`

              The federation issuer's URL. Null when the presented credential failed verification.

        - `ip_address: optional string or null`

        - `subject: optional string or null`

          The provider's verified identifier for the caller; its form depends on the provider.

        - `user_agent: optional string or null`

      - `AttestedDeviceActor object`

        An attested mobile device authenticated via Apple App Attest.

        - `type: optional "attested_device_actor"`

          default: attested_device_actor

        - `external_client_id: string`

        - `kid_hash: string`

        - `ip_address: optional string or null`

        - `user_agent: optional string or null`

    - `updates: array of Name or Capabilities or RedactContent or 187 more`

      - `Name object`

        The organization name setting was changed.

        - `type: optional "name"`

          default: name

        - `current_value: optional string or null`

          Setting value immediately after this change

        - `previous_value: optional string or null`

          Setting value immediately before this change

      - `Capabilities object`

        The organization capabilities setting was changed.

        - `type: optional "capabilities"`

          default: capabilities

        - `current_value: optional array of string or null`

          Setting value immediately after this change

        - `previous_value: optional array of string or null`

          Setting value immediately before this change

      - `RedactContent object`

        The organization content-redaction setting was changed.

        - `type: optional "redact_content"`

          default: redact_content

        - `current_value: optional boolean or null`

          Setting value immediately after this change

        - `previous_value: optional boolean or null`

          Setting value immediately before this change

      - `PublicProjectsEnabled object`

        The public projects setting was changed for the organization.

        - `type: optional "public_projects_enabled"`

          default: public_projects_enabled

        - `current_value: optional boolean or null`

          Setting value immediately after this change

        - `previous_value: optional boolean or null`

          Setting value immediately before this change

      - `WebSearchEnabled object`

        The web search setting was changed.

        - `type: optional "web_search_enabled"`

          default: web_search_enabled

        - `current_value: optional boolean or null`

          Setting value immediately after this change

        - `previous_value: optional boolean or null`

          Setting value immediately before this change

      - `GeolocationEnabled object`

        The geolocation setting was changed.

        - `type: optional "geolocation_enabled"`

          default: geolocation_enabled

        - `current_value: optional boolean or null`

          Setting value immediately after this change

        - `previous_value: optional boolean or null`

          Setting value immediately before this change

      - `EnabledSaffron object`

        The memory setting was changed for the organization.

        - `type: optional "enabled_saffron"`

          default: enabled_saffron

        - `current_value: optional boolean or null`

          Setting value immediately after this change

        - `previous_value: optional boolean or null`

          Setting value immediately before this change

      - `DataRetentionPeriods object`

        The data retention periods setting was changed for the organization.

        - `type: optional "data_retention_periods"`

          default: data_retention_periods

        - `current_value: optional array of object or null`

          Setting value immediately after this change

          - `data_type: "all" or "artifact_private" or "artifact_shared" or 2 more`

            - `"all"`

            - `"artifact_private"`

            - `"artifact_shared"`

            - `"chat"`

            - `"project"`

          - `duration: number`

            minimum: -2147483648, maximum: 2147483647

          - `timescale: "day" or "indefinite" or "month"`

            - `"day"`

            - `"indefinite"`

            - `"month"`

        - `previous_value: optional array of object or null`

          Setting value immediately before this change

          - `data_type: "all" or "artifact_private" or "artifact_shared" or 2 more`

            - `"all"`

            - `"artifact_private"`

            - `"artifact_shared"`

            - `"chat"`

            - `"project"`

          - `duration: number`

            minimum: -2147483648, maximum: 2147483647

          - `timescale: "day" or "indefinite" or "month"`

            - `"day"`

            - `"indefinite"`

            - `"month"`

      - `MembersLimit object`

        The members limit setting was changed for the organization.

        - `type: optional "members_limit"`

          default: members_limit

        - `current_value: optional number or null`

          Setting value immediately after this change

        - `previous_value: optional number or null`

          Setting value immediately before this change

      - `ClaudeAPIInArtifactsEnabled object`

        The Claude API in Artifacts setting was changed.

        - `type: optional "claude_api_in_artifacts_enabled"`

          default: claude_api_in_artifacts_enabled

        - `current_value: optional boolean or null`

          Setting value immediately after this change

        - `previous_value: optional boolean or null`

          Setting value immediately before this change

      - `SupportContactMode object`

        The support contact routing mode setting was changed for the organization.

        - `type: optional "support_contact_mode"`

          default: support_contact_mode

        - `current_value: optional "ai_support_only" or "human_support_restricted" or "unspecified" or null`

          Setting value immediately after this change

          - `"ai_support_only"`

          - `"human_support_restricted"`

          - `"unspecified"`

        - `previous_value: optional "ai_support_only" or "human_support_restricted" or "unspecified" or null`

          Setting value immediately before this change

          - `"ai_support_only"`

          - `"human_support_restricted"`

          - `"unspecified"`

      - `SupportContactAlwaysIncludeAdminsOwners object`

        The support contact always-include-admins-owners setting was changed for the organization.

        - `type: optional "support_contact_always_include_admins_owners"`

          default: support_contact_always_include_admins_owners

        - `current_value: optional boolean or null`

          Setting value immediately after this change

        - `previous_value: optional boolean or null`

          Setting value immediately before this change

      - `SupportContactDesignatedGroups object`

        The support contact designated groups setting was changed for the organization.

        - `type: optional "support_contact_designated_groups"`

          default: support_contact_designated_groups

        - `current_value: optional array of string or null`

          Setting value immediately after this change

        - `previous_value: optional array of string or null`

          Setting value immediately before this change

      - `SubscriptionItemQuotas object`

        The organization's subscription seat quotas were changed.

        - `type: optional "subscription_item_quotas"`

          default: subscription_item_quotas

        - `current_value: optional map[number] or null`

          Seat-type to quantity mapping immediately after this change. A null quantity means the item is unlimited/unmetered.

        - `previous_value: optional map[number] or null`

          Seat-type to quantity mapping immediately before this change. A null quantity means the item was unlimited/unmetered.

      - `MembersBulkSeatTierAssignment object`

        All organization members were assigned the specified seat tier.

        - `type: optional "members_bulk_seat_tier_assignment"`

          default: members_bulk_seat_tier_assignment

        - `current_value: optional string or null`

          The seat tier every member was assigned to

        - `member_count: optional number or null`

          Number of members whose seat tier was changed

        - `previous_value: optional string or null`

          Not populated; members may have held differing seat tiers before the bulk assignment

      - `ClaudeCodeWebEnabled object`

        The Claude Code cloud sessions setting was changed for the organization.

        - `type: optional "claude_code_web_enabled"`

          default: claude_code_web_enabled

        - `current_value: optional boolean or null`

          Setting value immediately after this change

        - `previous_value: optional boolean or null`

          Setting value immediately before this change

      - `ClaudeCodeDesktopBypassPermissionsEnabled object`

        The Claude Code Desktop bypass-permissions mode setting was changed for the organization.

        - `type: optional "claude_code_desktop_bypass_permissions_enabled"`

          default: claude_code_desktop_bypass_permissions_enabled

        - `current_value: optional boolean or null`

          Setting value immediately after this change

        - `previous_value: optional boolean or null`

          Setting value immediately before this change

      - `ClaudeCodeDesktopAutoPermissionsEnabled object`

        The Claude Code Desktop auto-permissions mode setting was changed for the organization.

        - `type: optional "claude_code_desktop_auto_permissions_enabled"`

          default: claude_code_desktop_auto_permissions_enabled

        - `current_value: optional boolean or null`

          Setting value immediately after this change

        - `previous_value: optional boolean or null`

          Setting value immediately before this change

      - `SkillsEnabled object`

        The Claude.ai skills setting was changed for the organization.

        - `type: optional "skills_enabled"`

          default: skills_enabled

        - `current_value: optional boolean or null`

          Setting value immediately after this change

        - `previous_value: optional boolean or null`

          Setting value immediately before this change

      - `WorkbenchCompletionFeedbackEnabled object`

        The Workbench completion feedback setting was changed for the organization.

        - `type: optional "workbench_completion_feedback_enabled"`

          default: workbench_completion_feedback_enabled

        - `current_value: optional boolean or null`

          Setting value immediately after this change

        - `previous_value: optional boolean or null`

          Setting value immediately before this change

      - `ClaudeAICompletionFeedbackEnabled object`

        The Claude.ai completion feedback setting was changed for the organization.

        - `type: optional "claude_ai_completion_feedback_enabled"`

          default: claude_ai_completion_feedback_enabled

        - `current_value: optional boolean or null`

          Setting value immediately after this change

        - `previous_value: optional boolean or null`

          Setting value immediately before this change

      - `ClaudeAIIntegrationSharingEnabled object`

        The Claude.ai integration sharing setting was changed for the organization.

        - `type: optional "claude_ai_integration_sharing_enabled"`

          default: claude_ai_integration_sharing_enabled

        - `current_value: optional boolean or null`

          Setting value immediately after this change

        - `previous_value: optional boolean or null`

          Setting value immediately before this change

      - `ClaudeAIChatSharingEnabled object`

        The Claude.ai chat sharing setting was changed for the organization.

        - `type: optional "claude_ai_chat_sharing_enabled"`

          default: claude_ai_chat_sharing_enabled

        - `current_value: optional boolean or null`

          Setting value immediately after this change

        - `previous_value: optional boolean or null`

          Setting value immediately before this change

      - `ClaudeAIChatExternalSharingEnabled object`

        The Claude.ai external chat sharing setting (inviting addresses outside the organization) was changed for the organization.

        - `type: optional "claude_ai_chat_external_sharing_enabled"`

          default: claude_ai_chat_external_sharing_enabled

        - `current_value: optional boolean or null`

          Setting value immediately after this change

        - `previous_value: optional boolean or null`

          Setting value immediately before this change

      - `ClaudeAICcrSharingEnabled object`

        The Claude.ai remote Claude Code session sharing setting was changed for the organization.

        - `type: optional "claude_ai_ccr_sharing_enabled"`

          default: claude_ai_ccr_sharing_enabled

        - `current_value: optional boolean or null`

          Setting value immediately after this change

        - `previous_value: optional boolean or null`

          Setting value immediately before this change

      - `ClaudeAICcrSupportSharingEnabled object`

        The Anthropic support access setting for Claude Code sessions was changed for the organization.

        - `type: optional "claude_ai_ccr_support_sharing_enabled"`

          default: claude_ai_ccr_support_sharing_enabled

        - `current_value: optional boolean or null`

          Setting value immediately after this change

        - `previous_value: optional boolean or null`

          Setting value immediately before this change

      - `BatchesDownloadUiVisibility object`

        The batches download UI visibility setting was changed for the organization.

        - `type: optional "batches_download_ui_visibility"`

          default: batches_download_ui_visibility

        - `current_value: optional "all" or "none" or "selected" or "unspecified" or null`

          Setting value immediately after this change

          - `"all"`

          - `"none"`

          - `"selected"`

          - `"unspecified"`

        - `previous_value: optional "all" or "none" or "selected" or "unspecified" or null`

          Setting value immediately before this change

          - `"all"`

          - `"none"`

          - `"selected"`

          - `"unspecified"`

      - `AllowedInviteDomains object`

        The allowed invite domains setting was changed for the organization.

        - `type: optional "allowed_invite_domains"`

          default: allowed_invite_domains

        - `current_value: optional array of string or null`

          Setting value immediately after this change

        - `previous_value: optional array of string or null`

          Setting value immediately before this change

      - `WebSearchAPISettings object`

        The web search API setting was changed for the organization.

        - `type: optional "web_search_api_settings"`

          default: web_search_api_settings

        - `current_value: optional object or null`

          Setting value immediately after this change

          - `domain_filters: object or null`

            Allowed/blocked domain filters shared by web_search and web_fetch tools.

            - `allowed_domains: optional array of string or null`

            - `blocked_domains: optional array of string or null`

          - `is_enabled: boolean`

        - `previous_value: optional object or null`

          Setting value immediately before this change

          - `domain_filters: object or null`

            Allowed/blocked domain filters shared by web_search and web_fetch tools.

            - `allowed_domains: optional array of string or null`

            - `blocked_domains: optional array of string or null`

          - `is_enabled: boolean`

      - `WebFetchAPISettings object`

        The web fetch API setting was changed for the organization.

        - `type: optional "web_fetch_api_settings"`

          default: web_fetch_api_settings

        - `current_value: optional object or null`

          Setting value immediately after this change

          - `domain_filters: object or null`

            Allowed/blocked domain filters shared by web_search and web_fetch tools.

            - `allowed_domains: optional array of string or null`

            - `blocked_domains: optional array of string or null`

          - `is_enabled: boolean`

        - `previous_value: optional object or null`

          Setting value immediately before this change

          - `domain_filters: object or null`

            Allowed/blocked domain filters shared by web_search and web_fetch tools.

            - `allowed_domains: optional array of string or null`

            - `blocked_domains: optional array of string or null`

          - `is_enabled: boolean`

      - `DefaultWorkspaceSettings object`

        The default workspace setting was changed for the organization.

        - `type: optional "default_workspace_settings"`

          default: default_workspace_settings

        - `current_value: optional object or null`

          Setting value immediately after this change

          - `enable_api_keys: optional boolean`

            default: true

        - `previous_value: optional object or null`

          Setting value immediately before this change

          - `enable_api_keys: optional boolean`

            default: true

      - `BatchesDownloadUiEnabledWorkspaceIDs object`

        The batches download UI enabled workspace IDs setting was changed for the organization.

        - `type: optional "batches_download_ui_enabled_workspace_ids"`

          default: batches_download_ui_enabled_workspace_ids

        - `current_value: optional array of string or null`

          Setting value immediately after this change

        - `previous_value: optional array of string or null`

          Setting value immediately before this change

      - `ClaudeCodeManagedSettings object`

        The organization's Claude Code managed settings were changed.

        The settings' contents are not returned: `previous_value` and
        `current_value` are always null. When present, `settings_uuid`,
        `previous_version` and `current_version` identify the settings and
        their version numbers before and after the change.

        - `type: optional "claude_code_managed_settings"`

          default: claude_code_managed_settings

        - `current_value: optional map[unknown] or null`

        - `current_version: optional number or null`

        - `previous_value: optional map[unknown] or null`

        - `previous_version: optional number or null`

        - `settings_uuid: optional string or null`

      - `AccountSessionDurationSeconds object`

        Tracks changes to the enterprise account session duration setting (in seconds).

        - `type: optional "account_session_duration_seconds"`

          default: account_session_duration_seconds

        - `current_value: optional number or null`

          Setting value immediately after this change

        - `previous_value: optional number or null`

          Setting value immediately before this change

      - `VcsConnections object`

        Tracks changes to VCS (GitHub, etc.) organization connections.

        - `type: optional "vcs_connections"`

          default: vcs_connections

        - `current_value: optional array of object or null`

          Setting value immediately after this change

          - `type: "github"`

            Supported Version Control System providers.

          - `org_name: string`

          - `metadata: optional map[string] or null`

          - `org_id: optional string or null`

        - `previous_value: optional array of object or null`

          Setting value immediately before this change

          - `type: "github"`

            Supported Version Control System providers.

          - `org_name: string`

          - `metadata: optional map[string] or null`

          - `org_id: optional string or null`

      - `DisabledAdminRequestTypes object`

        Tracks changes to which admin request types are disabled.

        - `type: optional "disabled_admin_request_types"`

          default: disabled_admin_request_types

        - `current_value: optional array of string or null`

          Setting value immediately after this change

        - `previous_value: optional array of string or null`

          Setting value immediately before this change

      - `MemberUsageDashboardVisible object`

        The member usage dashboard visibility setting was changed for the organization.

        - `type: optional "member_usage_dashboard_visible"`

          default: member_usage_dashboard_visible

        - `current_value: optional boolean or null`

          Setting value immediately after this change

        - `previous_value: optional boolean or null`

          Setting value immediately before this change

      - `SmartReportsEnabled object`

        The setting that turns on Smart Reports (reports on how the organization uses Claude) was changed for the organization.

        - `type: optional "smart_reports_enabled"`

          default: smart_reports_enabled

        - `current_value: optional boolean or null`

          Setting value immediately after this change

        - `previous_value: optional boolean or null`

          Setting value immediately before this change. Null means the setting had not been set for the organization, so the plan default applied.

      - `MemberUsageRingEnabled object`

        The setting that shows members a usage ring in the message box was changed for the organization.

        - `type: optional "member_usage_ring_enabled"`

          default: member_usage_ring_enabled

        - `current_value: optional boolean or null`

          Setting value immediately after this change

        - `previous_value: optional boolean or null`

          Setting value immediately before this change. Null means the setting had not been set for the organization, which reads as off.

      - `BrowserCaptchaAttemptsEnabled object`

        The setting that lets members have Claude try to get through websites' CAPTCHAs and other human checks in its browsers was changed for the organization.

        - `type: optional "browser_captcha_attempts_enabled"`

          default: browser_captcha_attempts_enabled

        - `current_value: optional boolean or null`

          Setting value immediately after this change

        - `previous_value: optional boolean or null`

          Setting value immediately before this change. Null means the setting had not been set for the organization, so the default applied.

      - `BrowserSignInCodeLookupEnabled object`

        The setting that lets members have Claude find one-time sign-in codes and offer them for approval in its browsers was changed for the organization.

        - `type: optional "browser_sign_in_code_lookup_enabled"`

          default: browser_sign_in_code_lookup_enabled

        - `current_value: optional boolean or null`

          Setting value immediately after this change

        - `previous_value: optional boolean or null`

          Setting value immediately before this change. Null means the setting had not been set for the organization, so the default applied.

      - `CodeExecutionNetworkEgressEnabled object`

        The code execution network access setting was changed for the organization.

        - `type: optional "code_execution_network_egress_enabled"`

          default: code_execution_network_egress_enabled

        - `current_value: optional boolean or null`

          Setting value immediately after this change

        - `previous_value: optional boolean or null`

          Setting value immediately before this change

      - `CodeExecutionDomainAllowlistChanged object`

        The code execution domain allowlist setting was changed for the organization.

        - `type: optional "code_execution_domain_allowlist_changed"`

          default: code_execution_domain_allowlist_changed

        - `current_value: optional array of string or null`

          Setting value immediately after this change

        - `previous_value: optional array of string or null`

          Setting value immediately before this change

      - `CodeExecutionDomainAllowlistTemplateChanged object`

        The code execution domain allowlist template setting was changed for the organization.

        - `type: optional "code_execution_domain_allowlist_template_changed"`

          default: code_execution_domain_allowlist_template_changed

        - `current_value: optional "custom" or "full_egress" or "package_managers" or "unspecified" or null`

          Setting value immediately after this change

          - `"custom"`

          - `"full_egress"`

          - `"package_managers"`

          - `"unspecified"`

        - `previous_value: optional "custom" or "full_egress" or "package_managers" or "unspecified" or null`

          Setting value immediately before this change

          - `"custom"`

          - `"full_egress"`

          - `"package_managers"`

          - `"unspecified"`

      - `ChatEnabled object`

        The chat setting was changed for the organization.

        - `type: optional "chat_enabled"`

          default: chat_enabled

        - `current_value: optional boolean or null`

          Setting value immediately after this change

        - `previous_value: optional boolean or null`

          Setting value immediately before this change

      - `ClaudeCodeQuickWebSetupEnabled object`

        The Claude Code quick web setup setting was changed for the organization.

        - `type: optional "claude_code_quick_web_setup_enabled"`

          default: claude_code_quick_web_setup_enabled

        - `current_value: optional boolean or null`

          Setting value immediately after this change

        - `previous_value: optional boolean or null`

          Setting value immediately before this change

      - `ClaudeCodeTeamMemoryMode object`

        The Claude Code team memory mode setting was changed for the organization.

        - `type: optional "claude_code_team_memory_mode"`

          default: claude_code_team_memory_mode

        - `current_value: optional "all_org_members" or "github_repo" or "off" or 2 more or null`

          Setting value immediately after this change

          - `"all_org_members"`

          - `"github_repo"`

          - `"off"`

          - `"specific_groups"`

          - `"unspecified"`

        - `previous_value: optional "all_org_members" or "github_repo" or "off" or 2 more or null`

          Setting value immediately before this change

          - `"all_org_members"`

          - `"github_repo"`

          - `"off"`

          - `"specific_groups"`

          - `"unspecified"`

      - `BrowserExtensionSettings object`

        The browser extension setting was changed for the organization.

        - `type: optional "browser_extension_settings"`

          default: browser_extension_settings

        - `current_value: optional map[unknown] or null`

          Setting value immediately after this change

        - `previous_value: optional map[unknown] or null`

          Setting value immediately before this change

      - `IsDesktopExtensionAllowlistEnabled object`

        The desktop extension allowlist setting was changed for the organization.

        - `type: optional "is_desktop_extension_allowlist_enabled"`

          default: is_desktop_extension_allowlist_enabled

        - `current_value: optional boolean or null`

          Setting value immediately after this change

        - `previous_value: optional boolean or null`

          Setting value immediately before this change

      - `AllowMemberDataExport object`

        The per-member self-serve data export setting was changed for the organization.

        - `type: optional "allow_member_data_export"`

          default: allow_member_data_export

        - `current_value: optional boolean or null`

          Setting value immediately after this change

        - `previous_value: optional boolean or null`

          Setting value immediately before this change

      - `ClaudeAIDesignEnabled object`

        The Claude Design setting was changed for the organization.

        - `type: optional "claude_ai_design_enabled"`

          default: claude_ai_design_enabled

        - `current_value: optional boolean or null`

          Setting value immediately after this change

        - `previous_value: optional boolean or null`

          Setting value immediately before this change

      - `ClaudeScienceEnabled object`

        The setting that turns the standalone Claude Science desktop app on or off for the organization was changed.

        - `type: optional "claude_science_enabled"`

          default: claude_science_enabled

        - `current_value: optional boolean or null`

          Setting value immediately after this change

        - `previous_value: optional boolean or null`

          Setting value immediately before this change

      - `ClaudeScienceMemoryEnabled object`

        The memory setting for the standalone Claude Science desktop app was changed for the organization.

        - `type: optional "claude_science_memory_enabled"`

          default: claude_science_memory_enabled

        - `current_value: optional boolean or null`

          Setting value immediately after this change

        - `previous_value: optional boolean or null`

          Setting value immediately before this change

      - `ClaudeScienceCustomConnectorsEnabled object`

        The custom connectors setting for the standalone Claude Science desktop app was changed for the organization.

        - `type: optional "claude_science_custom_connectors_enabled"`

          default: claude_science_custom_connectors_enabled

        - `current_value: optional boolean or null`

          Setting value immediately after this change

        - `previous_value: optional boolean or null`

          Setting value immediately before this change

      - `ClaudeScienceCustomSkillsEnabled object`

        The custom skills setting for the standalone Claude Science desktop app was changed for the organization.

        - `type: optional "claude_science_custom_skills_enabled"`

          default: claude_science_custom_skills_enabled

        - `current_value: optional boolean or null`

          Setting value immediately after this change

        - `previous_value: optional boolean or null`

          Setting value immediately before this change

      - `ClaudeScienceManagedNetworkAllowlistEnabled object`

        The setting that puts the network allowlist for the standalone Claude Science desktop app under the organization's management, instead of each member managing their own, was changed for the organization.

        - `type: optional "claude_science_managed_network_allowlist_enabled"`

          default: claude_science_managed_network_allowlist_enabled

        - `current_value: optional boolean or null`

          Setting value immediately after this change

        - `previous_value: optional boolean or null`

          Setting value immediately before this change

      - `ClaudeScienceSSHHostsEnabled object`

        The Claude Science SSH hosts setting was changed for the organization.

        - `type: optional "claude_science_ssh_hosts_enabled"`

          default: claude_science_ssh_hosts_enabled

        - `current_value: optional boolean or null`

          Setting value immediately after this change

        - `previous_value: optional boolean or null`

          Setting value immediately before this change

      - `ClaudeScienceModalEnabled object`

        The setting that lets members connect Modal cloud compute in the standalone Claude Science desktop app was changed for the organization.

        - `type: optional "claude_science_modal_enabled"`

          default: claude_science_modal_enabled

        - `current_value: optional boolean or null`

          Setting value immediately after this change

        - `previous_value: optional boolean or null`

          Setting value immediately before this change

      - `ClaudeScienceScientificModelEndpointsEnabled object`

        The scientific model endpoints setting for the standalone Claude Science desktop app was changed for the organization.

        - `type: optional "claude_science_scientific_model_endpoints_enabled"`

          default: claude_science_scientific_model_endpoints_enabled

        - `current_value: optional boolean or null`

          Setting value immediately after this change

        - `previous_value: optional boolean or null`

          Setting value immediately before this change

      - `ClaudeScienceNetworkAllowlistChanged object`

        The hostnames on the organization's network allowlist for the standalone Claude Science desktop app were changed. The allowlist applies to members while the organization manages it.

        - `type: optional "claude_science_network_allowlist_changed"`

          default: claude_science_network_allowlist_changed

        - `current_value: optional array of string or null`

          Setting value immediately after this change: the organization's complete saved allowlist (built-in and custom domains alike) as lowercase hostnames, each optionally prefixed with '*.'. Null means no list is saved (this change reset it), so Claude Science's built-in allowlist applies; an empty list means a list with no domains on it is saved.

        - `previous_value: optional array of string or null`

          Setting value immediately before this change: the organization's complete saved allowlist (built-in and custom domains alike) as lowercase hostnames, each optionally prefixed with '*.'. Null means no list was saved at that point (never saved, or since reset), so Claude Science's built-in allowlist applied; an empty list means a list with no domains on it had been saved.

      - `ClaudeScienceModalWorkspaceAllowlistChanged object`

        The Modal cloud compute workspace allowlist setting for the standalone Claude Science desktop app was changed for the organization.

        - `type: optional "claude_science_modal_workspace_allowlist_changed"`

          default: claude_science_modal_workspace_allowlist_changed

        - `current_value: optional array of string or null`

          Setting value immediately after this change: the Modal workspace names members can connect to. Null or an empty list means any workspace is allowed.

        - `previous_value: optional array of string or null`

          Setting value immediately before this change: the Modal workspace names members could connect to. Null or an empty list means any workspace was allowed.

      - `ClaudeSciencePackageMirrorCondaChannelChanged object`

        The Claude Science package mirror setting for the conda channel was changed for the organization.

        - `type: optional "claude_science_package_mirror_conda_channel_changed"`

          default: claude_science_package_mirror_conda_channel_changed

        - `current_value: optional string or null`

          Setting value immediately after this change: the HTTPS URL of the organization's conda channel mirror, as saved (scheme, host, any non-default port, and path; the setting does not accept a username or password, a query string or a fragment in the URL). Null means none is set.

        - `previous_value: optional string or null`

          Setting value immediately before this change: the HTTPS URL of the organization's conda channel mirror, as saved (scheme, host, any non-default port, and path; the setting does not accept a username or password, a query string or a fragment in the URL). Null means none was set.

      - `ClaudeSciencePackageMirrorPipIndexChanged object`

        The Claude Science package mirror setting for the Python package index was changed for the organization.

        - `type: optional "claude_science_package_mirror_pip_index_changed"`

          default: claude_science_package_mirror_pip_index_changed

        - `current_value: optional string or null`

          Setting value immediately after this change: the HTTPS URL of the organization's Python (pip) package index mirror, as saved (scheme, host, any non-default port, and path; the setting does not accept a username or password, a query string or a fragment in the URL). Null means none is set.

        - `previous_value: optional string or null`

          Setting value immediately before this change: the HTTPS URL of the organization's Python (pip) package index mirror, as saved (scheme, host, any non-default port, and path; the setting does not accept a username or password, a query string or a fragment in the URL). Null means none was set.

      - `ClaudeAISkillPluginsScanningEnabled object`

        The skill and plugin security scanning setting was changed for the organization.

        - `type: optional "claude_ai_skill_plugins_scanning_enabled"`

          default: claude_ai_skill_plugins_scanning_enabled

        - `current_value: optional boolean or null`

          Setting value immediately after this change

        - `previous_value: optional boolean or null`

          Setting value immediately before this change

      - `ArtifactPublishingEnabled object`

        The Artifact publishing setting was changed for the organization.

        - `type: optional "artifact_publishing_enabled"`

          default: artifact_publishing_enabled

        - `current_value: optional boolean or null`

          Setting value immediately after this change

        - `previous_value: optional boolean or null`

          Setting value immediately before this change

      - `ArtifactExternalSharingEnabled object`

        The Artifact external sharing setting was changed for the organization.

        - `type: optional "artifact_external_sharing_enabled"`

          default: artifact_external_sharing_enabled

        - `current_value: optional boolean or null`

          Setting value immediately after this change

        - `previous_value: optional boolean or null`

          Setting value immediately before this change

      - `ArtifactPresenceEnabled object`

        The Artifact presence setting was changed for the organization.

        - `type: optional "artifact_presence_enabled"`

          default: artifact_presence_enabled

        - `current_value: optional boolean or null`

          Setting value immediately after this change

        - `previous_value: optional boolean or null`

          Setting value immediately before this change

      - `ClaudeAISkillSharingEnabled object`

        The Claude.ai skill sharing setting was changed for the organization.

        - `type: optional "claude_ai_skill_sharing_enabled"`

          default: claude_ai_skill_sharing_enabled

        - `current_value: optional boolean or null`

          Setting value immediately after this change

        - `previous_value: optional boolean or null`

          Setting value immediately before this change

      - `ClaudeAISkillSharingOrgEnabled object`

        The Claude.ai organization-wide skill sharing setting was changed for the organization.

        - `type: optional "claude_ai_skill_sharing_org_enabled"`

          default: claude_ai_skill_sharing_org_enabled

        - `current_value: optional boolean or null`

          Setting value immediately after this change

        - `previous_value: optional boolean or null`

          Setting value immediately before this change

      - `ClaudeAISkillSharingGroupEnabled object`

        The Claude.ai group-based skill sharing setting was changed for the organization.

        - `type: optional "claude_ai_skill_sharing_group_enabled"`

          default: claude_ai_skill_sharing_group_enabled

        - `current_value: optional boolean or null`

          Setting value immediately after this change

        - `previous_value: optional boolean or null`

          Setting value immediately before this change

      - `ClaudeAISkillPublishPolicy object`

        The Claude.ai organization skill publish policy was changed for the organization.

        - `type: optional "claude_ai_skill_publish_policy"`

          default: claude_ai_skill_publish_policy

        - `current_value: optional "off" or "open" or "review" or "unspecified" or null`

          Setting value immediately after this change

          - `"off"`

          - `"open"`

          - `"review"`

          - `"unspecified"`

        - `previous_value: optional "off" or "open" or "review" or "unspecified" or null`

          Setting value immediately before this change

          - `"off"`

          - `"open"`

          - `"review"`

          - `"unspecified"`

      - `ClaudeCodeRemoteControlEnabled object`

        The Claude Code remote control setting was changed for the organization.

        - `type: optional "claude_code_remote_control_enabled"`

          default: claude_code_remote_control_enabled

        - `current_value: optional boolean or null`

          Setting value immediately after this change

        - `previous_value: optional boolean or null`

          Setting value immediately before this change

      - `ClaudeCodeRemoteControlDefaultEnabled object`

        The Claude Code remote control auto-enable default was changed for the organization.

        - `type: optional "claude_code_remote_control_default_enabled"`

          default: claude_code_remote_control_default_enabled

        - `current_value: optional boolean or null`

          Setting value immediately after this change

        - `previous_value: optional boolean or null`

          Setting value immediately before this change

      - `ClaudeCodeRoutinesEnabled object`

        The Claude Code routines setting was changed for the organization.

        - `type: optional "claude_code_routines_enabled"`

          default: claude_code_routines_enabled

        - `current_value: optional boolean or null`

          Setting value immediately after this change

        - `previous_value: optional boolean or null`

          Setting value immediately before this change

      - `ClaudeCodeWorkflowsEnabled object`

        The Claude Code Workflows setting was changed for the organization.

        - `type: optional "claude_code_workflows_enabled"`

          default: claude_code_workflows_enabled

        - `current_value: optional boolean or null`

          Setting value immediately after this change

        - `previous_value: optional boolean or null`

          Setting value immediately before this change

      - `FrontierServicesDataUseEnabled object`

        The frontier services data use setting was changed for the organization.

        - `type: optional "frontier_services_data_use_enabled"`

          default: frontier_services_data_use_enabled

        - `current_value: optional boolean or null`

          Setting value immediately after this change

        - `previous_value: optional boolean or null`

          Setting value immediately before this change

      - `LtiCourseProjectsEnabled object`

        The LTI course projects setting was changed for the organization.

        - `type: optional "lti_course_projects_enabled"`

          default: lti_course_projects_enabled

        - `current_value: optional boolean or null`

          Setting value immediately after this change

        - `previous_value: optional boolean or null`

          Setting value immediately before this change

      - `ClaudeAISkillCreationEnabled object`

        The Claude.ai skill creation setting was changed for the organization.

        - `type: optional "claude_ai_skill_creation_enabled"`

          default: claude_ai_skill_creation_enabled

        - `current_value: optional boolean or null`

          Setting value immediately after this change

        - `previous_value: optional boolean or null`

          Setting value immediately before this change

      - `ClaudeCodeGitHubAnalyticsEnabled object`

        The Claude Code GitHub analytics setting was changed for the organization.

        - `type: optional "claude_code_github_analytics_enabled"`

          default: claude_code_github_analytics_enabled

        - `current_value: optional boolean or null`

          Setting value immediately after this change

        - `previous_value: optional boolean or null`

          Setting value immediately before this change

      - `ClaudeCodeHideManagedEnvironments object`

        The Claude Code hide managed environments setting was changed for the organization.

        - `type: optional "claude_code_hide_managed_environments"`

          default: claude_code_hide_managed_environments

        - `current_value: optional boolean or null`

          Setting value immediately after this change

        - `previous_value: optional boolean or null`

          Setting value immediately before this change

      - `ClaudeCodeAllowSessionPoolMoves object`

        The Claude Code allow session pool moves setting was changed for the organization.

        - `type: optional "claude_code_allow_session_pool_moves"`

          default: claude_code_allow_session_pool_moves

        - `current_value: optional boolean or null`

          Setting value immediately after this change

        - `previous_value: optional boolean or null`

          Setting value immediately before this change

      - `ClaudeCodeDisableAnthropicCompute object`

        The Claude Code disable Anthropic compute setting was changed for the organization.

        - `type: optional "claude_code_disable_anthropic_compute"`

          default: claude_code_disable_anthropic_compute

        - `current_value: optional boolean or null`

          Setting value immediately after this change

        - `previous_value: optional boolean or null`

          Setting value immediately before this change

      - `ClaudeCodeMetricsLoggingEnabled object`

        The Claude Code metrics logging setting was changed for the organization.

        - `type: optional "claude_code_metrics_logging_enabled"`

          default: claude_code_metrics_logging_enabled

        - `current_value: optional boolean or null`

          Setting value immediately after this change

        - `previous_value: optional boolean or null`

          Setting value immediately before this change

      - `ClaudeCodeFastModeEnabled object`

        The Claude Code fast mode setting was changed for the organization.

        - `type: optional "claude_code_fast_mode_enabled"`

          default: claude_code_fast_mode_enabled

        - `current_value: optional boolean or null`

          Setting value immediately after this change

        - `previous_value: optional boolean or null`

          Setting value immediately before this change

      - `ClaudeCodeTrustedDevicesRequired object`

        The Claude Code trusted devices setting was changed for the organization.

        - `type: optional "claude_code_trusted_devices_required"`

          default: claude_code_trusted_devices_required

        - `current_value: optional boolean or null`

          Setting value immediately after this change

        - `previous_value: optional boolean or null`

          Setting value immediately before this change

      - `CoworkTrustedDevicesRequired object`

        The Cowork trusted devices enforcement setting was changed for the organization.

        - `type: optional "cowork_trusted_devices_required"`

          default: cowork_trusted_devices_required

        - `current_value: optional boolean or null`

          Setting value immediately after this change

        - `previous_value: optional boolean or null`

          Setting value immediately before this change

      - `InlineVisualizationsEnabled object`

        The inline visualizations setting was changed for the organization.

        - `type: optional "inline_visualizations_enabled"`

          default: inline_visualizations_enabled

        - `current_value: optional boolean or null`

          Setting value immediately after this change

        - `previous_value: optional boolean or null`

          Setting value immediately before this change

      - `OrganizationBannerSettings object`

        The organization banner setting was changed.

        - `type: optional "organization_banner_settings"`

          default: organization_banner_settings

        - `current_value: optional map[unknown] or null`

          Setting value immediately after this change

        - `previous_value: optional map[unknown] or null`

          Setting value immediately before this change

      - `ClaudeInSlackSettings object`

        The Claude in Slack setting was changed for the organization.

        - `type: optional "claude_in_slack_settings"`

          default: claude_in_slack_settings

        - `current_value: optional map[unknown] or null`

          Setting value immediately after this change

        - `previous_value: optional map[unknown] or null`

          Setting value immediately before this change

      - `ClaudeCodeDefaultWorkerEnvironmentID object`

        The Claude Code default worker environment setting was changed for the organization.

        - `type: optional "claude_code_default_worker_environment_id"`

          default: claude_code_default_worker_environment_id

        - `current_value: optional string or null`

          Setting value immediately after this change

        - `previous_value: optional string or null`

          Setting value immediately before this change

      - `ClaudeCodeDefaultWorkerPoolID object`

        The Claude Code default worker pool setting was changed for the organization.

        - `type: optional "claude_code_default_worker_pool_id"`

          default: claude_code_default_worker_pool_id

        - `current_value: optional string or null`

          Setting value immediately after this change

        - `previous_value: optional string or null`

          Setting value immediately before this change

      - `ManagedAgentsEnabled object`

        The managed agents setting was changed for the organization.

        - `type: optional "managed_agents_enabled"`

          default: managed_agents_enabled

        - `current_value: optional boolean or null`

          Setting value immediately after this change

        - `previous_value: optional boolean or null`

          Setting value immediately before this change

      - `ClaudeScienceFeaturedConnectorsDefaultChanged object`

        The organization-wide default for featured connectors in the standalone Claude Science desktop app was changed for the organization.

        - `type: optional "claude_science_featured_connectors_default_changed"`

          default: claude_science_featured_connectors_default_changed

        - `current_value: optional boolean or null`

          Setting value immediately after this change: whether featured connectors not set individually are on for members. Null means no organization-wide default is set (this change removed it), so the plan default applies.

        - `previous_value: optional boolean or null`

          Setting value immediately before this change: whether featured connectors not set individually were on for members. Null means no organization-wide default was set, so the plan default applied.

      - `ClaudeScienceFeaturedConnectorsEnabledListChanged object`

        The list of featured connectors individually turned on for members in the standalone Claude Science desktop app was changed for the organization.

        - `type: optional "claude_science_featured_connectors_enabled_list_changed"`

          default: claude_science_featured_connectors_enabled_list_changed

        - `current_value: optional array of string or null`

          Setting value immediately after this change: the ids of the featured connectors individually turned on. Null or an empty list means none.

        - `previous_value: optional array of string or null`

          Setting value immediately before this change: the ids of the featured connectors individually turned on. Null or an empty list means none.

      - `ClaudeScienceFeaturedConnectorsDisabledListChanged object`

        The list of featured connectors individually turned off for members in the standalone Claude Science desktop app was changed for the organization.

        - `type: optional "claude_science_featured_connectors_disabled_list_changed"`

          default: claude_science_featured_connectors_disabled_list_changed

        - `current_value: optional array of string or null`

          Setting value immediately after this change: the ids of the featured connectors individually turned off. Null or an empty list means none.

        - `previous_value: optional array of string or null`

          Setting value immediately before this change: the ids of the featured connectors individually turned off. Null or an empty list means none.

      - `ClaudeScienceFeaturedSkillsDefaultChanged object`

        The organization-wide default for featured skills in the standalone Claude Science desktop app was changed for the organization.

        - `type: optional "claude_science_featured_skills_default_changed"`

          default: claude_science_featured_skills_default_changed

        - `current_value: optional boolean or null`

          Setting value immediately after this change: whether featured skills not set individually are on for members. Null means no organization-wide default is set (this change removed it), so the plan default applies.

        - `previous_value: optional boolean or null`

          Setting value immediately before this change: whether featured skills not set individually were on for members. Null means no organization-wide default was set, so the plan default applied.

      - `ClaudeScienceFeaturedSkillsEnabledListChanged object`

        The list of featured skills individually turned on for members in the standalone Claude Science desktop app was changed for the organization.

        - `type: optional "claude_science_featured_skills_enabled_list_changed"`

          default: claude_science_featured_skills_enabled_list_changed

        - `current_value: optional array of string or null`

          Setting value immediately after this change: the ids of the featured skills individually turned on. Null or an empty list means none.

        - `previous_value: optional array of string or null`

          Setting value immediately before this change: the ids of the featured skills individually turned on. Null or an empty list means none.

      - `ClaudeScienceFeaturedSkillsDisabledListChanged object`

        The list of featured skills individually turned off for members in the standalone Claude Science desktop app was changed for the organization.

        - `type: optional "claude_science_featured_skills_disabled_list_changed"`

          default: claude_science_featured_skills_disabled_list_changed

        - `current_value: optional array of string or null`

          Setting value immediately after this change: the ids of the featured skills individually turned off. Null or an empty list means none.

        - `previous_value: optional array of string or null`

          Setting value immediately before this change: the ids of the featured skills individually turned off. Null or an empty list means none.

      - `FilesAPIEnabled object`

        The Files API was turned on or off for the organization.

        - `type: optional "files_api_enabled"`

          default: files_api_enabled

        - `current_value: optional boolean or null`

          Setting value immediately after this change

        - `previous_value: optional boolean or null`

          Setting value immediately before this change

      - `SkillsAPIEnabled object`

        The Skills API was turned on or off for the organization.

        - `type: optional "skills_api_enabled"`

          default: skills_api_enabled

        - `current_value: optional boolean or null`

          Setting value immediately after this change

        - `previous_value: optional boolean or null`

          Setting value immediately before this change

      - `PasswordManagerIntegrationEnabled object`

        The password manager integration setting was changed for the organization.

        - `type: optional "password_manager_integration_enabled"`

          default: password_manager_integration_enabled

        - `current_value: optional boolean or null`

          Setting value immediately after this change

        - `previous_value: optional boolean or null`

          Setting value immediately before this change

      - `APIKeyCreationEnabled object`

        The setting that allows members to create new API keys was changed for the organization.

        - `type: optional "api_key_creation_enabled"`

          default: api_key_creation_enabled

        - `current_value: optional boolean or null`

          Setting value immediately after this change

        - `previous_value: optional boolean or null`

          Setting value immediately before this change

      - `KeylessSignInEnabled object`

        The setting that allows members to use the API without an API key, by signing in to an app, was changed for the organization.

        - `type: optional "keyless_sign_in_enabled"`

          default: keyless_sign_in_enabled

        - `current_value: optional boolean or null`

          Setting value immediately after this change

        - `previous_value: optional boolean or null`

          Setting value immediately before this change. Null means the setting had not been set for the organization, so it was on.

      - `ClaudeAcademyInferenceEnabled object`

        The setting that lets members use Claude in Claude Academy was changed for the organization.

        - `type: optional "claude_academy_inference_enabled"`

          default: claude_academy_inference_enabled

        - `current_value: optional boolean or null`

          Setting value immediately after this change

        - `previous_value: optional boolean or null`

          Setting value immediately before this change

      - `ClaudeScienceLocalWorkImportEnabled object`

        The Claude Science setting that lets members access projects, sessions, and artifacts previously saved on their computer under other sign-ins, and add them to their account in the organization, was changed for the organization.

        - `type: optional "claude_science_local_work_import_enabled"`

          default: claude_science_local_work_import_enabled

        - `current_value: optional boolean or null`

          Setting value immediately after this change

        - `previous_value: optional boolean or null`

          Setting value immediately before this change

      - `ClaudeAIProjectSharingEnabled object`

        The Claude.ai project sharing setting (whether members can share projects with new recipients: people, groups, or the whole organization) was changed for the organization.

        - `type: optional "claude_ai_project_sharing_enabled"`

          default: claude_ai_project_sharing_enabled

        - `current_value: optional boolean or null`

          Setting value immediately after this change

        - `previous_value: optional boolean or null`

          Setting value immediately before this change

      - `EmailUpdatesFromAnthropicEnabled object`

        The "Email updates from Anthropic" setting was changed for the organization.

        - `type: optional "email_updates_from_anthropic_enabled"`

          default: email_updates_from_anthropic_enabled

        - `current_value: optional boolean or null`

          Setting value immediately after this change

        - `previous_value: optional boolean or null`

          Setting value immediately before this change. Null means the setting had not been set for the organization, so the default (on) applied.

      - `ClaudeSecurityOverlappingProjectsEnabled object`

        The Claude Security "Overlapping projects" setting (whether more than one project may cover the same code) was changed for the organization.

        - `type: optional "claude_security_overlapping_projects_enabled"`

          default: claude_security_overlapping_projects_enabled

        - `current_value: optional boolean or null`

          Setting value immediately after this change. Null means the setting is not set for the organization, so the default (off) applies.

        - `previous_value: optional boolean or null`

          Setting value immediately before this change. Null means the setting had not been set for the organization, so the default (off) applied.

      - `ArtifactTypeSlidesEnabled object`

        The setting that lets members create Slides, one of Anthropic's built-in Artifact types, was changed for the organization.

        - `type: optional "artifact_type_slides_enabled"`

          default: artifact_type_slides_enabled

        - `current_value: optional boolean or null`

          Setting value immediately after this change

        - `previous_value: optional boolean or null`

          Setting value immediately before this change. Null means the setting had not been set for the organization, so the plan default applied.

      - `ArtifactTypeDesignEnabled object`

        The setting that lets members create Design, one of Anthropic's built-in Artifact types and separate from the Claude Design setting, was changed for the organization.

        - `type: optional "artifact_type_design_enabled"`

          default: artifact_type_design_enabled

        - `current_value: optional boolean or null`

          Setting value immediately after this change

        - `previous_value: optional boolean or null`

          Setting value immediately before this change. Null means the setting had not been set for the organization, so the plan default applied.

      - `ArtifactTypeDesignSystemsEnabled object`

        The setting that lets members create Design systems, one of Anthropic's built-in Artifact types, was changed for the organization.

        - `type: optional "artifact_type_design_systems_enabled"`

          default: artifact_type_design_systems_enabled

        - `current_value: optional boolean or null`

          Setting value immediately after this change

        - `previous_value: optional boolean or null`

          Setting value immediately before this change. Null means the setting had not been set for the organization, so the plan default applied.

      - `ArtifactTypeDocsEnabled object`

        The setting that lets members create Claude Docs, one of Anthropic's built-in Artifact types, was changed for the organization.

        - `type: optional "artifact_type_docs_enabled"`

          default: artifact_type_docs_enabled

        - `current_value: optional boolean or null`

          Setting value immediately after this change

        - `previous_value: optional boolean or null`

          Setting value immediately before this change. Null means the setting had not been set for the organization, so the plan default applied.

      - `ClaudeSecurityCreateProjectsEnabled object`

        The Claude Security "Create projects" setting (whether members may create Claude Security projects) was changed for the organization.

        - `type: optional "claude_security_create_projects_enabled"`

          default: claude_security_create_projects_enabled

        - `current_value: optional boolean or null`

          Setting value immediately after this change. Null means the setting is not set, so its default applies.

        - `previous_value: optional boolean or null`

          Setting value immediately before this change. Null means the setting was not set, so its default applied.

      - `ClaudeSecurityViewAllProjectsEnabled object`

        The Claude Security "View all projects" setting (whether members may open every project in their workspace, including archived projects and projects not shared with them) was changed for the organization.

        - `type: optional "claude_security_view_all_projects_enabled"`

          default: claude_security_view_all_projects_enabled

        - `current_value: optional boolean or null`

          Setting value immediately after this change. Null means the setting is not set, so its default applies.

        - `previous_value: optional boolean or null`

          Setting value immediately before this change. Null means the setting was not set, so its default applied.

      - `ClaudeSecurityTriageAllProjectsEnabled object`

        The Claude Security "Triage all projects" setting (whether members who have "View all projects" may also triage findings in every project in their workspace, except archived projects) was changed for the organization.

        - `type: optional "claude_security_triage_all_projects_enabled"`

          default: claude_security_triage_all_projects_enabled

        - `current_value: optional boolean or null`

          Setting value immediately after this change. Null means the setting is not set, so its default applies.

        - `previous_value: optional boolean or null`

          Setting value immediately before this change. Null means the setting was not set, so its default applied.

      - `ArtifactTypeMotionEnabled object`

        The setting that lets members create Motion, one of Anthropic's built-in Artifact types, was changed for the organization.

        - `type: optional "artifact_type_motion_enabled"`

          default: artifact_type_motion_enabled

        - `current_value: optional boolean or null`

          Setting value immediately after this change

        - `previous_value: optional boolean or null`

          Setting value immediately before this change. Null means the setting had not been set for the organization, so the plan default applied.

      - `ClaudeAIChatOrgSharingEnabled object`

        The Claude.ai setting that lets members share a chat with everyone in the organization was changed for the organization.

        - `type: optional "claude_ai_chat_org_sharing_enabled"`

          default: claude_ai_chat_org_sharing_enabled

        - `current_value: optional boolean or null`

          Setting value immediately after this change

        - `previous_value: optional boolean or null`

          Setting value immediately before this change. Null means the setting had not been set for the organization, so the default (on) applied.

      - `ArtifactTypeDashboardsEnabled object`

        The setting that lets members create Dashboards, one of Anthropic's built-in Artifact types, was changed for the organization.

        - `type: optional "artifact_type_dashboards_enabled"`

          default: artifact_type_dashboards_enabled

        - `current_value: optional boolean or null`

          Setting value immediately after this change

        - `previous_value: optional boolean or null`

          Setting value immediately before this change. Null means the setting had not been set for the organization, so the plan default applied.

      - `BuiltInBrowserDataImportEnabled object`

        The setting that lets members import cookies and site data from other browsers into the Claude desktop app's built-in browser was changed for the organization.

        - `type: optional "built_in_browser_data_import_enabled"`

          default: built_in_browser_data_import_enabled

        - `current_value: optional boolean or null`

          Setting value immediately after this change

        - `previous_value: optional boolean or null`

          Setting value immediately before this change. Null means the setting was not set, so its default applied.

      - `ArtifactParentOrganizationInvitesEnabled object`

        The setting that allows email invitations to an artifact for people in other organizations under the same parent organization was changed for the organization.

        - `type: optional "artifact_parent_organization_invites_enabled"`

          default: artifact_parent_organization_invites_enabled

        - `current_value: optional boolean or null`

          Setting value immediately after this change

        - `previous_value: optional boolean or null`

          Setting value immediately before this change. Null means the setting had not been set for the organization, so it was off.

      - `ClaudeScienceAutoModeEnabled object`

        The setting that lets members use auto mode in the standalone Claude Science desktop app was changed for the organization. In auto mode, Claude approves its own actions instead of asking the member to approve each one.

        - `type: optional "claude_science_auto_mode_enabled"`

          default: claude_science_auto_mode_enabled

        - `current_value: optional boolean or null`

          Setting value immediately after this change

        - `previous_value: optional boolean or null`

          Setting value immediately before this change

      - `ConnectorRequestsOptedIn object`

        The organization's opt-in to connector requests, which lets members ask the organization's owners to add a connector, was changed. The "Let members request connectors" switch sets it the first time it is turned on; turning that switch off, or on again, is recorded as a `disabled_admin_request_types` change (`enable_connector` joins or leaves the list).

        - `type: optional "connector_requests_opted_in"`

          default: connector_requests_opted_in

        - `current_value: optional boolean or null`

          Setting value immediately after this change

        - `previous_value: optional boolean or null`

          Setting value immediately before this change. Null means the organization had never opted in or out.

      - `ProductFeedbackEnabled object`

        The setting that lets members share product feedback with Anthropic was changed for the organization.

        - `type: optional "product_feedback_enabled"`

          default: product_feedback_enabled

        - `current_value: optional boolean or null`

          Setting value immediately after this change

        - `previous_value: optional boolean or null`

          Setting value immediately before this change. Null means the setting had not been set for the organization.

      - `ClaudeSecurityManageAllProjectsEnabled object`

        The Claude Security "Manage all projects" setting (whether members who have "Triage all projects" may also manage every project in their workspace, including archived projects and projects not shared with them, and change any project's owner) was changed for the organization.

        - `type: optional "claude_security_manage_all_projects_enabled"`

          default: claude_security_manage_all_projects_enabled

        - `current_value: optional boolean or null`

          Setting value immediately after this change. Null means the setting is not set, so its default applies.

        - `previous_value: optional boolean or null`

          Setting value immediately before this change. Null means the setting was not set, so its default applied.

      - `ArtifactOrganizationWideSharingEnabled object`

        The artifact organization-wide sharing setting was changed for the organization.

        - `type: optional "artifact_organization_wide_sharing_enabled"`

          default: artifact_organization_wide_sharing_enabled

        - `current_value: optional boolean or null`

          Setting value immediately after this change

        - `previous_value: optional boolean or null`

          Setting value immediately before this change. Null means the setting had not been set for the organization, so the plan default applied.

      - `ArtifactOutsideOrganizationInvitesEnabled object`

        The setting that allows email invitations to an artifact for people outside the organization was changed for the organization.

        - `type: optional "artifact_outside_organization_invites_enabled"`

          default: artifact_outside_organization_invites_enabled

        - `current_value: optional boolean or null`

          Setting value immediately after this change

        - `previous_value: optional boolean or null`

          Setting value immediately before this change. Null means the setting had not been set for the organization, so the plan default applied.

      - `ClaudeDuetProactiveUsageCreditsEnabled object`

        The setting that lets Claude Duet's scheduled morning briefs and check-ins use usage credits when a member is at a usage limit was changed.

        - `type: optional "claude_duet_proactive_usage_credits_enabled"`

          default: claude_duet_proactive_usage_credits_enabled

        - `current_value: optional boolean or null`

          Setting value immediately after this change

        - `previous_value: optional boolean or null`

          Setting value immediately before this change. Null means the setting had not been set for the organization, so the organization's default applied.

      - `ArtifactPublicBrowsingEnabled object`

        The setting that lets members browse public artifacts and their creators in Explore was changed for the organization.

        - `type: optional "artifact_public_browsing_enabled"`

          default: artifact_public_browsing_enabled

        - `current_value: optional boolean or null`

          Setting value immediately after this change

        - `previous_value: optional boolean or null`

          Setting value immediately before this change. Null means the setting had not been set for the organization, so the plan default applied.

      - `ArtifactSharedBrowsingEnabled object`

        The setting that lets members browse a list of the artifacts shared across the organization was changed for the organization.

        - `type: optional "artifact_shared_browsing_enabled"`

          default: artifact_shared_browsing_enabled

        - `current_value: optional boolean or null`

          Setting value immediately after this change

        - `previous_value: optional boolean or null`

          Setting value immediately before this change. Null means the setting had not been set for the organization, so the plan default applied.

      - `ArtifactListedByDefaultEnabled object`

        The setting that lists artifacts shared across the organization by default was changed for the organization.

        - `type: optional "artifact_listed_by_default_enabled"`

          default: artifact_listed_by_default_enabled

        - `current_value: optional boolean or null`

          Setting value immediately after this change

        - `previous_value: optional boolean or null`

          Setting value immediately before this change. Null means the setting had not been set for the organization, so the plan default applied.

      - `ArtifactBadgesEnabled object`

        The Achievements setting, which shows members achievements and rankings for the artifacts shared across the organization, was changed for the organization.

        - `type: optional "artifact_badges_enabled"`

          default: artifact_badges_enabled

        - `current_value: optional boolean or null`

          Setting value immediately after this change

        - `previous_value: optional boolean or null`

          Setting value immediately before this change. Null means the setting had not been set for the organization, so the plan default applied.

      - `ArtifactListedByDefaultSince object`

        The time from which artifacts shared across the organization are listed by default was changed for the organization.

        - `type: optional "artifact_listed_by_default_since"`

          default: artifact_listed_by_default_since

        - `current_value: optional string or null`

          The time immediately after this change. Artifacts created before it are not listed by default, and 1970-01-01T00:00:00Z covers all of them.

          format: date-time

        - `previous_value: optional string or null`

          The time immediately before this change. Null means none had been set.

          format: date-time

      - `ArtifactPersonalizedRecommendationsEnabled object`

        The setting that recommends artifacts shared across the organization to each member was changed for the organization.

        - `type: optional "artifact_personalized_recommendations_enabled"`

          default: artifact_personalized_recommendations_enabled

        - `current_value: optional boolean or null`

          Setting value immediately after this change

        - `previous_value: optional boolean or null`

          Setting value immediately before this change. Null means the setting had not been set for the organization, so the plan default applied.

      - `ClaudeDesktopAutoUpdatesDisabled object`

        The Claude Desktop "Auto-updates" setting (whether the app downloads and installs new versions on its own) was changed for the organization.

        - `type: optional "claude_desktop_auto_updates_disabled"`

          default: claude_desktop_auto_updates_disabled

        - `current_value: optional boolean or null`

          Setting value immediately after this change: true means "Auto-updates" is off; false or null means it is on.

        - `previous_value: optional boolean or null`

          Setting value immediately before this change: true means "Auto-updates" was off; false or null means it was on.

      - `ClaudeDesktopLocalMcpServersDisabled object`

        The Claude Desktop "Allow local MCP servers" setting (whether members may add MCP servers that run on their computer) was changed for the organization.

        - `type: optional "claude_desktop_local_mcp_servers_disabled"`

          default: claude_desktop_local_mcp_servers_disabled

        - `current_value: optional boolean or null`

          Setting value immediately after this change: true means "Allow local MCP servers" is off; false or null means it is on.

        - `previous_value: optional boolean or null`

          Setting value immediately before this change: true means "Allow local MCP servers" was off; false or null means it was on.

      - `ClaudeDesktopExtensionsBlocked object`

        The Claude Desktop option "Block all desktop extensions" (which blocks every desktop extension, even those on the organization's desktop extension allowlist) was chosen or cleared for the organization.

        - `type: optional "claude_desktop_extensions_blocked"`

          default: claude_desktop_extensions_blocked

        - `current_value: optional boolean or null`

          Setting value immediately after this change: true means "Block all desktop extensions" is chosen; false or null means it is not.

        - `previous_value: optional boolean or null`

          Setting value immediately before this change: true means "Block all desktop extensions" was chosen; false or null means it was not.

      - `ClaudeDesktopExtensionDirectoryHidden object`

        The setting that hides the extension directory in members' Claude Desktop apps was changed for the organization, either by the "Block all desktop extensions" option, which also hides the directory, or by the "Show extension directory" switch.

        - `type: optional "claude_desktop_extension_directory_hidden"`

          default: claude_desktop_extension_directory_hidden

        - `current_value: optional boolean or null`

          Setting value immediately after this change: true means this setting hides the extension directory; false or null means it does not.

        - `previous_value: optional boolean or null`

          Setting value immediately before this change: true means this setting hid the extension directory; false or null means it did not.

      - `ClaudeDesktopWorkspaceFoldersDisabled object`

        The Claude Desktop "Allow workspace folders" setting (whether members may open folders on their computer in the app) was changed for the organization.

        - `type: optional "claude_desktop_workspace_folders_disabled"`

          default: claude_desktop_workspace_folders_disabled

        - `current_value: optional boolean or null`

          Setting value immediately after this change: true means "Allow workspace folders" is off; false or null means it is on.

        - `previous_value: optional boolean or null`

          Setting value immediately before this change: true means "Allow workspace folders" was off; false or null means it was on.

      - `ClaudeDesktopWorkspaceFoldersLimited object`

        The Claude Desktop choice between "Allow all folders" and "Allow only the folders on the list", under "Allow workspace folders", was changed for the organization.

        - `type: optional "claude_desktop_workspace_folders_limited"`

          default: claude_desktop_workspace_folders_limited

        - `current_value: optional boolean or null`

          Setting value immediately after this change: true means "Allow only the folders on the list" is chosen; false or null means "Allow all folders" is. Neither applies while "Allow workspace folders" is off.

        - `previous_value: optional boolean or null`

          Setting value immediately before this change: true means "Allow only the folders on the list" was chosen; false or null means "Allow all folders" was. Neither applied while "Allow workspace folders" was off.

      - `ClaudeDesktopAllowedFoldersChanged object`

        The Claude Desktop folder lists for "Allow only the folders on the list" were changed for the organization. The folder counts can stay the same, for example when one folder replaces another or a folder is made read-only.

        - `type: optional "claude_desktop_allowed_folders_changed"`

          default: claude_desktop_allowed_folders_changed

        - `current_value: optional object or null`

          The lists immediately after this change. Always set.

          - `mac_and_linux_all_folders: optional boolean or null`

            True means "All folders" is chosen for Mac and Linux, so that list limits nothing; false means the list applies. Always set.

          - `mac_and_linux_folder_count: optional number or null`

            Number of folders on the Mac and Linux list; 0 means "No folders" is chosen. Null or absent exactly when mac_and_linux_all_folders is true.

          - `windows_all_folders: optional boolean or null`

            True means "All folders" is chosen for Windows, so that list limits nothing; false means the list applies. Always set.

          - `windows_folder_count: optional number or null`

            Number of folders on the Windows list; 0 means "No folders" is chosen. Null or absent exactly when windows_all_folders is true.

        - `previous_value: optional object or null`

          The lists immediately before this change. Null if no lists were saved before, if the earlier lists could not be read, or if another save of the lists happened at the same time. In the last two cases, the entry may record no real change.

          - `mac_and_linux_all_folders: optional boolean or null`

            True means "All folders" is chosen for Mac and Linux, so that list limits nothing; false means the list applies. Always set.

          - `mac_and_linux_folder_count: optional number or null`

            Number of folders on the Mac and Linux list; 0 means "No folders" is chosen. Null or absent exactly when mac_and_linux_all_folders is true.

          - `windows_all_folders: optional boolean or null`

            True means "All folders" is chosen for Windows, so that list limits nothing; false means the list applies. Always set.

          - `windows_folder_count: optional number or null`

            Number of folders on the Windows list; 0 means "No folders" is chosen. Null or absent exactly when windows_all_folders is true.

      - `ClaudeDesktopOrganizationRequired object`

        The "Require this organization in Claude Desktop" setting (whether members who also belong to another organization must switch to this one in Claude Desktop) was changed for the organization.

        - `type: optional "claude_desktop_organization_required"`

          default: claude_desktop_organization_required

        - `current_value: optional boolean or null`

          Setting value immediately after this change. Null means the setting is no longer set for the organization, so it is off.

        - `previous_value: optional boolean or null`

          Setting value immediately before this change. Null means the setting had not been set for the organization, so it was off.

      - `ClaudeComputerUseEnabled object`

        The "Computer use" setting (whether members whose role allows it may let Claude see the screen and use the mouse and keyboard of their own computer) was changed for the organization.

        - `type: optional "claude_computer_use_enabled"`

          default: claude_computer_use_enabled

        - `current_value: optional boolean or null`

          Setting value immediately after this change. Always set.

        - `previous_value: optional boolean or null`

          Setting value immediately before this change. Null means the setting had not been set for the organization, so the plan default applied.

      - `ClaudeComputerUseDeniedAppsChanged object`

        The organization's list of denied apps for computer use (while in use, the apps on members' computers that Claude cannot ask to use) was changed. The entry gives only the number of app IDs (one app can have several), never the IDs or what was added or removed: the number can stay the same.

        - `type: optional "claude_computer_use_denied_apps_changed"`

          default: claude_computer_use_denied_apps_changed

        - `current_value: optional number or null`

          Number of app IDs on the list immediately after this change. 0 means the list was cleared. Always set.

        - `previous_value: optional number or null`

          Number of app IDs on the list immediately before this change. 0 means the organization had no list. Null means the stored list could not be read.

      - `ClaudeComputerUseAllowedAppsChanged object`

        The organization's list of allowed apps for computer use (while in use, the only apps on members' computers that Claude can ask to use) was changed. The entry gives only the number of app IDs (one app can have several), never the IDs or what was added or removed: the number can stay the same.

        - `type: optional "claude_computer_use_allowed_apps_changed"`

          default: claude_computer_use_allowed_apps_changed

        - `current_value: optional number or null`

          Number of app IDs on the list immediately after this change. 0 means the list allows no app. Always set.

        - `previous_value: optional number or null`

          Number of app IDs on the list immediately before this change. Null means no list had been saved, or the stored list could not be read.

      - `ClaudeComputerUseAppListMode object`

        The choice of which app list applies to computer use was changed for the organization. Changing it keeps both lists.

        - `type: optional "claude_computer_use_app_list_mode"`

          default: claude_computer_use_app_list_mode

        - `current_value: optional "allowed_apps" or "denied_apps" or "unspecified" or null`

          The saved choice immediately after this change. Always set.

          - `"allowed_apps"`

          - `"denied_apps"`

          - `"unspecified"`

        - `previous_value: optional "allowed_apps" or "denied_apps" or "unspecified" or null`

          The saved choice immediately before this change. Null means no choice had been saved, or it could not be read.

          - `"allowed_apps"`

          - `"denied_apps"`

          - `"unspecified"`

      - `ComputerAccessEnabled object`

        The "Computer access" setting (whether members whose role allows it may let Claude reach the files, apps, and browser on their own computer from scheduled tasks, Claude on the web, or Claude for iOS and Android) was changed for the organization.

        - `type: optional "computer_access_enabled"`

          default: computer_access_enabled

        - `current_value: optional boolean or null`

          Setting value immediately after this change. Null means the saved value was cleared, so the organization's default applies again.

        - `previous_value: optional boolean or null`

          Setting value immediately before this change. Null means the setting had no saved value, so the organization's default applied.

      - `AskYourOrgEnabled object`

        The "Ask your org" setting, which lets members search across the organization's connected sources, was changed for the organization.

        - `type: optional "ask_your_org_enabled"`

          default: ask_your_org_enabled

        - `current_value: optional boolean or null`

          Setting value immediately after this change

        - `previous_value: optional boolean or null`

          Setting value immediately before this change. Null means the setting had not been set for the organization.

      - `ManagedMobileAppsEnabled object`

        The organization's "Mobile app restriction" setting was changed to allow or block Claude for Intune.

        - `type: optional "managed_mobile_apps_enabled"`

          default: managed_mobile_apps_enabled

        - `current_value: optional boolean or null`

          Setting value immediately after this change. False means the setting blocks Claude for Intune (option "Block all mobile apps"). True or null means it does not (options "No restriction" and "Block unmanaged apps").

        - `previous_value: optional boolean or null`

          Setting value immediately before this change. Null means the value had never been saved, which has the same effect as true.

      - `PublicMobileAppsEnabled object`

        The organization's "Mobile app restriction" setting was changed to allow or block Claude's mobile apps other than Claude for Intune, such as Claude for iOS and Claude for Android.

        - `type: optional "public_mobile_apps_enabled"`

          default: public_mobile_apps_enabled

        - `current_value: optional boolean or null`

          Setting value immediately after this change. False means the setting blocks Claude's mobile apps other than Claude for Intune, such as Claude for iOS and Claude for Android (options "Block unmanaged apps" and "Block all mobile apps"). True or null means it does not (option "No restriction").

        - `previous_value: optional boolean or null`

          Setting value immediately before this change. Null means the value had never been saved, which has the same effect as true.

      - `ClaudeForAppleWatchEnabled object`

        The setting that turns Claude for Apple Watch on or off for the organization was changed.

        - `type: optional "claude_for_apple_watch_enabled"`

          default: claude_for_apple_watch_enabled

        - `current_value: optional boolean or null`

          Setting value immediately after this change

        - `previous_value: optional boolean or null`

          Setting value immediately before this change. Null means the setting had not been set for the organization, so the plan default applied.

      - `ArtifactTypeWhiteboardEnabled object`

        The setting that lets members create Whiteboards, one of Anthropic's built-in Artifact types, was changed for the organization.

        - `type: optional "artifact_type_whiteboard_enabled"`

          default: artifact_type_whiteboard_enabled

        - `current_value: optional boolean or null`

          Setting value immediately after this change

        - `previous_value: optional boolean or null`

          Setting value immediately before this change. Null means the setting had not been set for the organization, so the plan default applied.

      - `ArtifactTypeSheetsEnabled object`

        The setting that lets members create Sheets, one of Anthropic's built-in Artifact types, was changed for the organization.

        - `type: optional "artifact_type_sheets_enabled"`

          default: artifact_type_sheets_enabled

        - `current_value: optional boolean or null`

          Setting value immediately after this change

        - `previous_value: optional boolean or null`

          Setting value immediately before this change. Null means the setting had not been set for the organization, so the plan default applied.

      - `ClaudeDataLiveSharingEnabled object`

        The Claude Data live sharing setting, which lets a member show an artifact's viewers results from the member's own connection, was changed for the organization.

        - `type: optional "claude_data_live_sharing_enabled"`

          default: claude_data_live_sharing_enabled

        - `current_value: optional boolean or null`

          Setting value immediately after this change

        - `previous_value: optional boolean or null`

          Setting value immediately before this change. Null means the setting had not been set for the organization, so its default applied.

      - `ClaudeDataCertifiedQueriesEnabled object`

        The Claude Data certified queries setting, which lets members mark queries as trusted for Claude to reuse, was changed for the organization.

        - `type: optional "claude_data_certified_queries_enabled"`

          default: claude_data_certified_queries_enabled

        - `current_value: optional boolean or null`

          Setting value immediately after this change

        - `previous_value: optional boolean or null`

          Setting value immediately before this change. Null means the setting had not been set for the organization, so its default applied.

      - `ClaudeDataCertifiedQueriesPluginID object`

        The plugin that holds the organization's Claude Data certified queries was chosen, changed or cleared.

        - `type: optional "claude_data_certified_queries_plugin_id"`

          default: claude_data_certified_queries_plugin_id

        - `current_value: optional string or null`

          Tagged ID of the plugin chosen immediately after this change. Null means the choice was cleared.

        - `previous_value: optional string or null`

          Tagged ID of the plugin chosen immediately before this change. Null means no plugin had been chosen, or its ID had not been recorded.

      - `OrganizationInstructions object`

        The organization instructions, standing instructions for Claude that apply to every member, were added, edited or cleared. This entry shows only whether instructions were saved, never their text.

        - `type: optional "organization_instructions"`

          default: organization_instructions

        - `current_value: optional boolean or null`

          True if the organization has instructions saved immediately after this change. Read with previous_value: false then true means that instructions were added, true then true that their text was edited, and true then false that they were cleared.

        - `previous_value: optional boolean or null`

          True if the organization had instructions saved immediately before this change

      - `ConnectorFileUploadsEnabled object`

        The setting that lets members send files to connectors was changed for the organization.

        - `type: optional "connector_file_uploads_enabled"`

          default: connector_file_uploads_enabled

        - `current_value: optional boolean or null`

          Setting value immediately after this change

        - `previous_value: optional boolean or null`

          Setting value immediately before this change. Null means the setting had not been set for the organization, so the plan default applied.

      - `ConnectorFileDownloadsEnabled object`

        The setting that lets members get files from connectors was changed for the organization.

        - `type: optional "connector_file_downloads_enabled"`

          default: connector_file_downloads_enabled

        - `current_value: optional boolean or null`

          Setting value immediately after this change

        - `previous_value: optional boolean or null`

          Setting value immediately before this change. Null means the setting had not been set for the organization, so the plan default applied.

      - `SkillsOverMcpEnabled object`

        The Skills over MCP setting, which lets members use the skills that connectors serve, was changed for the organization.

        - `type: optional "skills_over_mcp_enabled"`

          default: skills_over_mcp_enabled

        - `current_value: optional boolean or null`

          Setting value immediately after this change

        - `previous_value: optional boolean or null`

          Setting value immediately before this change. Null means the setting had not been set for the organization, so the default applied.

      - `ArtifactInstallAsAppEnabled object`

        The setting that lets members install artifacts as apps in Claude Desktop was changed for the organization.

        - `type: optional "artifact_install_as_app_enabled"`

          default: artifact_install_as_app_enabled

        - `current_value: optional boolean or null`

          Setting value immediately after this change

        - `previous_value: optional boolean or null`

          Setting value immediately before this change. Null means the setting had not been set for the organization, so the plan default applied.

      - `ArtifactAppPermissionsEnabled object`

        The setting that lets installed artifact apps ask members for desktop features, such as notifications and keyboard shortcuts, was changed for the organization.

        - `type: optional "artifact_app_permissions_enabled"`

          default: artifact_app_permissions_enabled

        - `current_value: optional boolean or null`

          Setting value immediately after this change

        - `previous_value: optional boolean or null`

          Setting value immediately before this change. Null means the setting had not been set for the organization, so the plan default applied.

      - `ArtifactAppFullAccessEnabled object`

        The setting that lets installed artifact apps ask members for full access to their computer was changed for the organization.

        - `type: optional "artifact_app_full_access_enabled"`

          default: artifact_app_full_access_enabled

        - `current_value: optional boolean or null`

          Setting value immediately after this change

        - `previous_value: optional boolean or null`

          Setting value immediately before this change. Null means the setting had not been set for the organization, so the plan default applied.

      - `CoworkLiveArtifactsEnabled object`

        The "Live Artifacts in Cowork" setting (whether members may use and share the pages Cowork saves on their computer) was changed for the organization.

        - `type: optional "cowork_live_artifacts_enabled"`

          default: cowork_live_artifacts_enabled

        - `current_value: optional boolean or null`

          Setting value immediately after this change

        - `previous_value: optional boolean or null`

          Setting value immediately before this change. Null means the setting had not been set for the organization.

      - `CoworkAutoModeByDefaultEnabled object`

        The "Start new tasks in 'Automatically approve' mode" setting was changed for the organization. While it is off, new tasks don't start in that mode by default. While it is on or not set, Anthropic's default applies.

        - `type: optional "cowork_auto_mode_by_default_enabled"`

          default: cowork_auto_mode_by_default_enabled

        - `current_value: optional boolean or null`

          Setting value immediately after this change

        - `previous_value: optional boolean or null`

          Setting value immediately before this change. Null means the setting had not been set for the organization.

      - `CoordinatedProjectsEnabled object`

        The "Project coordinator" setting (whether members may work in projects that Claude coordinates, those whose `is_coordinated` is true) was changed for the organization.

        - `type: optional "coordinated_projects_enabled"`

          default: coordinated_projects_enabled

        - `current_value: optional boolean or null`

          Setting value immediately after this change

        - `previous_value: optional boolean or null`

          Setting value immediately before this change. Null means the setting had not been set for the organization, so the plan default applied.

      - `ClaudeScienceLocalExecutionEnabled object`

        The setting that lets members have Claude Science run code on their own computer, in the Claude desktop app's virtual machine, was changed for the organization.

        - `type: optional "claude_science_local_execution_enabled"`

          default: claude_science_local_execution_enabled

        - `current_value: optional boolean or null`

          Setting value immediately after this change

        - `previous_value: optional boolean or null`

          Setting value immediately before this change

      - `ClaudeScienceCloudExecutionDisabled object`

        The setting that keeps Claude Science from running code in Anthropic-hosted cloud environments was changed for the organization.

        - `type: optional "claude_science_cloud_execution_disabled"`

          default: claude_science_cloud_execution_disabled

        - `current_value: optional boolean or null`

          Setting value immediately after this change

        - `previous_value: optional boolean or null`

          Setting value immediately before this change. Null means the setting had not been set for the organization, so it did not restrict Claude Science.

      - `ClaudeScienceAutoReviewEnabled object`

        The setting that lets members turn on Claude Science auto-review was changed for the organization.

        - `type: optional "claude_science_auto_review_enabled"`

          default: claude_science_auto_review_enabled

        - `current_value: optional boolean or null`

          Setting value immediately after this change

        - `previous_value: optional boolean or null`

          Setting value immediately before this change. Null means the setting had not been set for the organization, so the default applied.

      - `ClaudeScienceSavedWorkImportEnabled object`

        The setting that lets members add Claude Science app work saved on their computer to Claude was changed for the organization.

        - `type: optional "claude_science_saved_work_import_enabled"`

          default: claude_science_saved_work_import_enabled

        - `current_value: optional boolean or null`

          Setting value immediately after this change

        - `previous_value: optional boolean or null`

          Setting value immediately before this change

      - `PluginListedWebRequestsEnabled object`

        The "Allow plugin-listed web requests" setting, which lets plugins make the web requests they list, was changed for the organization.

        - `type: optional "plugin_listed_web_requests_enabled"`

          default: plugin_listed_web_requests_enabled

        - `current_value: optional boolean or null`

          Setting value immediately after this change

        - `previous_value: optional boolean or null`

          Setting value immediately before this change. Null means the setting had not been set for the organization, so the default (off) applied.

      - `MemberChatAPIKeysEnabled object`

        The setting that lets members save their own API keys for the sites that plugins use in their chats was changed for the organization.

        - `type: optional "member_chat_api_keys_enabled"`

          default: member_chat_api_keys_enabled

        - `current_value: optional boolean or null`

          Setting value immediately after this change

        - `previous_value: optional boolean or null`

          Setting value immediately before this change. Null means the setting had not been set for the organization, so the organization's default applied.

      - `ClaudeCodePersonalEnvironmentsDisabled object`

        The Claude Code setting that stops members from creating personal Anthropic-hosted environments was changed for the organization.

        - `type: optional "claude_code_personal_environments_disabled"`

          default: claude_code_personal_environments_disabled

        - `current_value: optional boolean or null`

          Setting value immediately after this change

        - `previous_value: optional boolean or null`

          Setting value immediately before this change

      - `ClaudeCodeSelfHostedEnvironmentsEnabled object`

        The Claude Code self-hosted environments setting was changed for the organization.

        - `type: optional "claude_code_self_hosted_environments_enabled"`

          default: claude_code_self_hosted_environments_enabled

        - `current_value: optional boolean or null`

          Setting value immediately after this change

        - `previous_value: optional boolean or null`

          Setting value immediately before this change. Null or absent means the setting had not been set for the organization, so the default (off) applied.

      - `ClaudeCodeMcpEventsEnabled object`

        The setting that lets members have Claude Code watch MCP servers for events and act on them was changed for the organization.

        - `type: optional "claude_code_mcp_events_enabled"`

          default: claude_code_mcp_events_enabled

        - `current_value: optional boolean or null`

          Setting value immediately after this change

        - `previous_value: optional boolean or null`

          Setting value immediately before this change. Null means the setting had not been set for the organization, so the default applied.

      - `ClaudeCodeDesktopMobileSimulatorsEnabled object`

        The setting that lets members, and Claude on their behalf, use mobile simulators in Claude Code Desktop was changed for the organization.

        - `type: optional "claude_code_desktop_mobile_simulators_enabled"`

          default: claude_code_desktop_mobile_simulators_enabled

        - `current_value: optional boolean or null`

          Setting value immediately after this change

        - `previous_value: optional boolean or null`

          Setting value immediately before this change. Null means the setting had no saved value, so the organization's default applied.

      - `ArtifactConnectorsEnabled object`

        The setting that lets artifacts use connectors was changed for the organization.

        - `type: optional "artifact_connectors_enabled"`

          default: artifact_connectors_enabled

        - `current_value: optional boolean or null`

          Setting value immediately after this change

        - `previous_value: optional boolean or null`

          Setting value immediately before this change. Null means the setting had not been set for the organization, so its default applied.

      - `ThirdPartyInteractiveContentEnabled object`

        The setting that lets Claude display maps, images and other visual content from third-party services was changed for the organization.

        - `type: optional "third_party_interactive_content_enabled"`

          default: third_party_interactive_content_enabled

        - `current_value: optional boolean or null`

          Setting value immediately after this change

        - `previous_value: optional boolean or null`

          Setting value immediately before this change. Null means the setting had not been set for the organization, so its default applied.

      - `ClaudeMeetingsEnabled object`

        The Claude Meetings setting, which lets members add Claude to their meetings, was changed for the organization.

        - `type: optional "claude_meetings_enabled"`

          default: claude_meetings_enabled

        - `current_value: optional boolean or null`

          Setting value immediately after this change

        - `previous_value: optional boolean or null`

          Setting value immediately before this change. Null means the setting had not been set for the organization, so its default applied.

      - `ClaudeMeetingsExternalGuestsEnabled object`

        The setting that lets Claude join meetings that include people from outside the organization was changed for the organization.

        - `type: optional "claude_meetings_external_guests_enabled"`

          default: claude_meetings_external_guests_enabled

        - `current_value: optional boolean or null`

          Setting value immediately after this change

        - `previous_value: optional boolean or null`

          Setting value immediately before this change. Null means the setting had not been set for the organization, so its default applied.

      - `ClaudeMeetingsMemberConnectorsEnabled object`

        The setting that lets Claude use a member's connectors when that member asks during a meeting was changed for the organization.

        - `type: optional "claude_meetings_member_connectors_enabled"`

          default: claude_meetings_member_connectors_enabled

        - `current_value: optional boolean or null`

          Setting value immediately after this change

        - `previous_value: optional boolean or null`

          Setting value immediately before this change. Null means the setting had not been set for the organization, so its default applied.

      - `CodeExecutionEnabled object`

        The code execution setting, which lets Claude run code and create files, was changed for the organization.

        - `type: optional "code_execution_enabled"`

          default: code_execution_enabled

        - `current_value: optional boolean or null`

          Setting value immediately after this change

        - `previous_value: optional boolean or null`

          Setting value immediately before this change. Null means the setting had not been set for the organization.

      - `VoiceModeEnabled object`

        The setting that allows voice mode (spoken conversations with Claude) was changed for the organization.

        - `type: optional "voice_mode_enabled"`

          default: voice_mode_enabled

        - `current_value: optional boolean or null`

          Setting value immediately after this change

        - `previous_value: optional boolean or null`

          Setting value immediately before this change. Null means the setting had not been set for the organization, so its default applied.

      - `ClaudeMeetingsVoiceRequestsEnabled object`

        The setting that lets members ask Claude out loud, in meetings, for what needs their connectors was changed for the organization.

        - `type: optional "claude_meetings_voice_requests_enabled"`

          default: claude_meetings_voice_requests_enabled

        - `current_value: optional boolean or null`

          Setting value immediately after this change

        - `previous_value: optional boolean or null`

          Setting value immediately before this change. Null means the setting had not been set for the organization, so the plan default applied.

      - `ClaudeMeetingsTrustedGuestsEnabled object`

        The setting that allows trusted guests, people from outside the organization whom a member trusts, was changed.

        - `type: optional "claude_meetings_trusted_guests_enabled"`

          default: claude_meetings_trusted_guests_enabled

        - `current_value: optional boolean or null`

          Setting value immediately after this change

        - `previous_value: optional boolean or null`

          Setting value immediately before this change. Null means the setting had not been set for the organization, so the plan default applied.

      - `ClaudeMeetingsReplyLimitMembers object`

        The limit on how replies from members' connectors post, in meetings with only members and trusted guests, was changed.

        - `type: optional "claude_meetings_reply_limit_members"`

          default: claude_meetings_reply_limit_members

        - `current_value: optional "members_choose" or "never_post" or "require_review" or "unspecified" or null`

          Setting value immediately after this change

          - `"members_choose"`

          - `"never_post"`

          - `"require_review"`

          - `"unspecified"`

        - `previous_value: optional "members_choose" or "never_post" or "require_review" or "unspecified" or null`

          Setting value immediately before this change. Null means the setting had not been set for the organization, so members chose.

          - `"members_choose"`

          - `"never_post"`

          - `"require_review"`

          - `"unspecified"`

      - `ClaudeMeetingsReplyLimitGuests object`

        The limit on how replies from members' connectors post, in meetings with other external guests, was changed.

        - `type: optional "claude_meetings_reply_limit_guests"`

          default: claude_meetings_reply_limit_guests

        - `current_value: optional "members_choose" or "never_post" or "require_review" or "unspecified" or null`

          Setting value immediately after this change

          - `"members_choose"`

          - `"never_post"`

          - `"require_review"`

          - `"unspecified"`

        - `previous_value: optional "members_choose" or "never_post" or "require_review" or "unspecified" or null`

          Setting value immediately before this change. Null means the setting had not been set for the organization, so the default applied.

          - `"members_choose"`

          - `"never_post"`

          - `"require_review"`

          - `"unspecified"`

      - `ArtifactMotionRecordEnabled object`

        The setting that lets members record their screen, camera and microphone and add the recording to a Motion piece was changed for the organization.

        - `type: optional "artifact_motion_record_enabled"`

          default: artifact_motion_record_enabled

        - `current_value: optional boolean or null`

          Setting value immediately after this change

        - `previous_value: optional boolean or null`

          Setting value immediately before this change. Null means the setting had not been set for the organization, so the plan default applied.

      - `ClaudeMeetingsGuestCallLimit object`

        The most that Claude may do in meetings with other external guests was changed: answer, answer once a member approves it, or only transcribe.

        - `type: optional "claude_meetings_guest_call_limit"`

          default: claude_meetings_guest_call_limit

        - `current_value: optional "answers" or "asks_first" or "only_transcribes" or "unspecified" or null`

          Setting value immediately after this change

          - `"answers"`

          - `"asks_first"`

          - `"only_transcribes"`

          - `"unspecified"`

        - `previous_value: optional "answers" or "asks_first" or "only_transcribes" or "unspecified" or null`

          Setting value immediately before this change. Null means the setting had not been set for the organization, so the default applied.

          - `"answers"`

          - `"asks_first"`

          - `"only_transcribes"`

          - `"unspecified"`

      - `ClaudeMeetingsAutoJoinDefaultEnabled object`

        The setting for whether Auto-join in Claude Meetings is preselected and offered to members who have not chosen was changed for the organization.

        - `type: optional "claude_meetings_auto_join_default_enabled"`

          default: claude_meetings_auto_join_default_enabled

        - `current_value: optional boolean or null`

          Setting value immediately after this change

        - `previous_value: optional boolean or null`

          Setting value immediately before this change. Null means the setting had not been set for the organization, so it was on.

      - `ClaudeInXcodeEnabled object`

        The setting that lets members use Claude in Xcode was changed for the organization.

        - `type: optional "claude_in_xcode_enabled"`

          default: claude_in_xcode_enabled

        - `current_value: optional boolean or null`

          Setting value immediately after this change

        - `previous_value: optional boolean or null`

          Setting value immediately before this change. Null means the setting had not been set for the organization, so the default applied.

    - `id: optional string`

      Unique identifier for the activity e.g. 'activity_abcd1234'

    - `attestations: optional array of object`

      Legal attestations given with this change, such as "safe_for_phi"; empty when the request carried none.

      - `type: string`

        Attestation type, such as "safe_for_phi" (acceptance of the HIPAA notice shown for the change).

      - `content_hash: string`

        Digest of the legal text that was accepted, identifying its version, as the actor's client reported it (not verified against a known document).

    - `created_at: optional string`

      When this activity occurred.

      format: date-time

    - `organization_id: optional string or null`

      Organization ID this activity is associated with

    - `organization_uuid: optional string or null`

      Organization UUID where the activity occurred. Null when the activity is not tied to an organization (for example, login and logout events or calls to the Compliance API).

  - `OwnedProjectsAccessRestored object`

    Access to owned projects was restored.

    - `type: optional "owned_projects_access_restored"`

      default: owned_projects_access_restored

    - `actor: APIActor or UserActor or UnauthenticatedUserActor or 9 more`

      - `APIActor object`

        - `type: optional "api_actor"`

          default: api_actor

        - `api_key_id: string`

        - `ip_address: string`

        - `user_agent: string`

      - `UserActor object`

        - `type: optional "user_actor"`

          default: user_actor

        - `email_address: string`

          format: email

        - `ip_address: string`

        - `user_agent: string`

        - `user_id: string`

      - `UnauthenticatedUserActor object`

        - `type: optional "unauthenticated_user_actor"`

          default: unauthenticated_user_actor

        - `ip_address: string`

        - `user_agent: string`

        - `unauthenticated_email_address: optional string or null`

          format: email

      - `AnthropicActor object`

        - `type: optional "anthropic_actor"`

          default: anthropic_actor

        - `email_address: optional string or null`

          format: email

      - `SystemActor object`

        Automated background processing performed by Anthropic systems, acting
        without a user or customer credential.

        - `type: optional "system_actor"`

          default: system_actor

        - `service: optional string or null`

          Name of the automated process that performed the action, when known.

      - `AgentActor object`

        An agent acting under its own identity rather than a user's.

        - `type: optional "agent_actor"`

          default: agent_actor

        - `agent_id: string`

          The agent's ID, such as "cagt_01HX...".

      - `AdminAPIKeyActor object`

        - `type: optional "admin_api_key_actor"`

          default: admin_api_key_actor

        - `admin_api_key_id: string`

        - `ip_address: string`

        - `user_agent: string`

      - `ServiceAccountActor object`

        - `type: optional "service_account_actor"`

          default: service_account_actor

        - `ip_address: string`

        - `service_account_id: string`

        - `user_agent: string`

      - `ScimDirectorySyncActor object`

        - `type: optional "scim_directory_sync_actor"`

          default: scim_directory_sync_actor

        - `directory_id: string`

        - `workos_event_id: string`

        - `idp_connection_type: optional string or null`

      - `FederatedIdentityActor object`

        A federated external workload authenticated via a verified OIDC token.

        Carries the verified issuer, subject, and audience claims from the
        presented JWT.

        - `type: optional "federated_identity_actor"`

          default: federated_identity_actor

        - `issuer: string`

        - `subject: string`

        - `audience: optional array of string`

        - `ip_address: optional string or null`

        - `user_agent: optional string or null`

      - `FederatedActor object`

        An external identity asserted by a trusted provider — a cloud-provider
        gateway or a customer-registered federation issuer — acting without an
        Anthropic-provisioned account or service account.

        - `type: optional "federated_actor"`

          default: federated_actor

        - `provider: Aws or Azure or Gcp or Oidc`

          - `Aws object`

            Asserting party: the AWS account the organization is bound to.

            - `type: optional "aws"`

              default: aws

            - `account_id: string`

            - `signed_principal: string`

              The AWS-signed ARN of the IAM principal that requested the token.

          - `Azure object`

            Asserting party: the Azure subscription the organization is bound to.

            - `type: optional "azure"`

              default: azure

            - `subscription_id: string`

          - `Gcp object`

            Asserting party: the GCP project the organization is bound to.

            - `type: optional "gcp"`

              default: gcp

            - `project_number: string`

          - `Oidc object`

            Asserting party: a customer-registered OIDC federation issuer.

            - `type: optional "oidc"`

              default: oidc

            - `issuer: optional string or null`

              The federation issuer's URL. Null when the presented credential failed verification.

        - `ip_address: optional string or null`

        - `subject: optional string or null`

          The provider's verified identifier for the caller; its form depends on the provider.

        - `user_agent: optional string or null`

      - `AttestedDeviceActor object`

        An attested mobile device authenticated via Apple App Attest.

        - `type: optional "attested_device_actor"`

          default: attested_device_actor

        - `external_client_id: string`

        - `kid_hash: string`

        - `ip_address: optional string or null`

        - `user_agent: optional string or null`

    - `id: optional string`

      Unique identifier for the activity e.g. 'activity_abcd1234'

    - `created_at: optional string`

      When this activity occurred.

      format: date-time

    - `organization_id: optional string or null`

      Organization ID this activity is associated with

    - `organization_uuid: optional string or null`

      Organization UUID where the activity occurred. Null when the activity is not tied to an organization (for example, login and logout events or calls to the Compliance API).

    - `user_id: optional string or null`

      Tagged ID of the member whose access to their owned projects was restored, when known.

  - `ParentOrganizationCentralizedManagementEnrolled object`

    A parent organization was enrolled in centralized management.

    - `type: optional "parent_organization_centralized_management_enrolled"`

      default: parent_organization_centralized_management_enrolled

    - `actor: APIActor or UserActor or UnauthenticatedUserActor or 9 more`

      - `APIActor object`

        - `type: optional "api_actor"`

          default: api_actor

        - `api_key_id: string`

        - `ip_address: string`

        - `user_agent: string`

      - `UserActor object`

        - `type: optional "user_actor"`

          default: user_actor

        - `email_address: string`

          format: email

        - `ip_address: string`

        - `user_agent: string`

        - `user_id: string`

      - `UnauthenticatedUserActor object`

        - `type: optional "unauthenticated_user_actor"`

          default: unauthenticated_user_actor

        - `ip_address: string`

        - `user_agent: string`

        - `unauthenticated_email_address: optional string or null`

          format: email

      - `AnthropicActor object`

        - `type: optional "anthropic_actor"`

          default: anthropic_actor

        - `email_address: optional string or null`

          format: email

      - `SystemActor object`

        Automated background processing performed by Anthropic systems, acting
        without a user or customer credential.

        - `type: optional "system_actor"`

          default: system_actor

        - `service: optional string or null`

          Name of the automated process that performed the action, when known.

      - `AgentActor object`

        An agent acting under its own identity rather than a user's.

        - `type: optional "agent_actor"`

          default: agent_actor

        - `agent_id: string`

          The agent's ID, such as "cagt_01HX...".

      - `AdminAPIKeyActor object`

        - `type: optional "admin_api_key_actor"`

          default: admin_api_key_actor

        - `admin_api_key_id: string`

        - `ip_address: string`

        - `user_agent: string`

      - `ServiceAccountActor object`

        - `type: optional "service_account_actor"`

          default: service_account_actor

        - `ip_address: string`

        - `service_account_id: string`

        - `user_agent: string`

      - `ScimDirectorySyncActor object`

        - `type: optional "scim_directory_sync_actor"`

          default: scim_directory_sync_actor

        - `directory_id: string`

        - `workos_event_id: string`

        - `idp_connection_type: optional string or null`

      - `FederatedIdentityActor object`

        A federated external workload authenticated via a verified OIDC token.

        Carries the verified issuer, subject, and audience claims from the
        presented JWT.

        - `type: optional "federated_identity_actor"`

          default: federated_identity_actor

        - `issuer: string`

        - `subject: string`

        - `audience: optional array of string`

        - `ip_address: optional string or null`

        - `user_agent: optional string or null`

      - `FederatedActor object`

        An external identity asserted by a trusted provider — a cloud-provider
        gateway or a customer-registered federation issuer — acting without an
        Anthropic-provisioned account or service account.

        - `type: optional "federated_actor"`

          default: federated_actor

        - `provider: Aws or Azure or Gcp or Oidc`

          - `Aws object`

            Asserting party: the AWS account the organization is bound to.

            - `type: optional "aws"`

              default: aws

            - `account_id: string`

            - `signed_principal: string`

              The AWS-signed ARN of the IAM principal that requested the token.

          - `Azure object`

            Asserting party: the Azure subscription the organization is bound to.

            - `type: optional "azure"`

              default: azure

            - `subscription_id: string`

          - `Gcp object`

            Asserting party: the GCP project the organization is bound to.

            - `type: optional "gcp"`

              default: gcp

            - `project_number: string`

          - `Oidc object`

            Asserting party: a customer-registered OIDC federation issuer.

            - `type: optional "oidc"`

              default: oidc

            - `issuer: optional string or null`

              The federation issuer's URL. Null when the presented credential failed verification.

        - `ip_address: optional string or null`

        - `subject: optional string or null`

          The provider's verified identifier for the caller; its form depends on the provider.

        - `user_agent: optional string or null`

      - `AttestedDeviceActor object`

        An attested mobile device authenticated via Apple App Attest.

        - `type: optional "attested_device_actor"`

          default: attested_device_actor

        - `external_client_id: string`

        - `kid_hash: string`

        - `ip_address: optional string or null`

        - `user_agent: optional string or null`

    - `parent_organization_id: string`

      The parent organization that was enrolled in centralized management.

    - `id: optional string`

      Unique identifier for the activity e.g. 'activity_abcd1234'

    - `created_at: optional string`

      When this activity occurred.

      format: date-time

    - `members: optional array of object`

      The members granted parent-organization roles at enrollment.

      - `role: "admin" or "owner" or "unspecified"`

        The parent-organization role held.

        - `"admin"`

        - `"owner"`

        - `"unspecified"`

      - `user_id: string`

        Tagged ID of the member's account.

    - `organization_id: optional string or null`

      Organization ID this activity is associated with

    - `organization_uuid: optional string or null`

      Organization UUID where the activity occurred. Null when the activity is not tied to an organization (for example, login and logout events or calls to the Compliance API).

  - `ParentOrganizationCentralizedManagementOrganizationUpdated object`

    An organization's approval of its parent organization's Centralized Management setup changed, or its administrators were reminded to approve.

    - `type: optional "parent_organization_centralized_management_organization_updated"`

      default: parent_organization_centralized_management_organization_updated

    - `action: "approval_withdrawn" or "approved" or "force_included" or 3 more`

      How the organization's approval changed.

      - `"approval_withdrawn"`

      - `"approved"`

      - `"force_included"`

      - `"joined"`

      - `"reminder_sent"`

      - `"unspecified"`

    - `actor: APIActor or UserActor or UnauthenticatedUserActor or 9 more`

      - `APIActor object`

        - `type: optional "api_actor"`

          default: api_actor

        - `api_key_id: string`

        - `ip_address: string`

        - `user_agent: string`

      - `UserActor object`

        - `type: optional "user_actor"`

          default: user_actor

        - `email_address: string`

          format: email

        - `ip_address: string`

        - `user_agent: string`

        - `user_id: string`

      - `UnauthenticatedUserActor object`

        - `type: optional "unauthenticated_user_actor"`

          default: unauthenticated_user_actor

        - `ip_address: string`

        - `user_agent: string`

        - `unauthenticated_email_address: optional string or null`

          format: email

      - `AnthropicActor object`

        - `type: optional "anthropic_actor"`

          default: anthropic_actor

        - `email_address: optional string or null`

          format: email

      - `SystemActor object`

        Automated background processing performed by Anthropic systems, acting
        without a user or customer credential.

        - `type: optional "system_actor"`

          default: system_actor

        - `service: optional string or null`

          Name of the automated process that performed the action, when known.

      - `AgentActor object`

        An agent acting under its own identity rather than a user's.

        - `type: optional "agent_actor"`

          default: agent_actor

        - `agent_id: string`

          The agent's ID, such as "cagt_01HX...".

      - `AdminAPIKeyActor object`

        - `type: optional "admin_api_key_actor"`

          default: admin_api_key_actor

        - `admin_api_key_id: string`

        - `ip_address: string`

        - `user_agent: string`

      - `ServiceAccountActor object`

        - `type: optional "service_account_actor"`

          default: service_account_actor

        - `ip_address: string`

        - `service_account_id: string`

        - `user_agent: string`

      - `ScimDirectorySyncActor object`

        - `type: optional "scim_directory_sync_actor"`

          default: scim_directory_sync_actor

        - `directory_id: string`

        - `workos_event_id: string`

        - `idp_connection_type: optional string or null`

      - `FederatedIdentityActor object`

        A federated external workload authenticated via a verified OIDC token.

        Carries the verified issuer, subject, and audience claims from the
        presented JWT.

        - `type: optional "federated_identity_actor"`

          default: federated_identity_actor

        - `issuer: string`

        - `subject: string`

        - `audience: optional array of string`

        - `ip_address: optional string or null`

        - `user_agent: optional string or null`

      - `FederatedActor object`

        An external identity asserted by a trusted provider — a cloud-provider
        gateway or a customer-registered federation issuer — acting without an
        Anthropic-provisioned account or service account.

        - `type: optional "federated_actor"`

          default: federated_actor

        - `provider: Aws or Azure or Gcp or Oidc`

          - `Aws object`

            Asserting party: the AWS account the organization is bound to.

            - `type: optional "aws"`

              default: aws

            - `account_id: string`

            - `signed_principal: string`

              The AWS-signed ARN of the IAM principal that requested the token.

          - `Azure object`

            Asserting party: the Azure subscription the organization is bound to.

            - `type: optional "azure"`

              default: azure

            - `subscription_id: string`

          - `Gcp object`

            Asserting party: the GCP project the organization is bound to.

            - `type: optional "gcp"`

              default: gcp

            - `project_number: string`

          - `Oidc object`

            Asserting party: a customer-registered OIDC federation issuer.

            - `type: optional "oidc"`

              default: oidc

            - `issuer: optional string or null`

              The federation issuer's URL. Null when the presented credential failed verification.

        - `ip_address: optional string or null`

        - `subject: optional string or null`

          The provider's verified identifier for the caller; its form depends on the provider.

        - `user_agent: optional string or null`

      - `AttestedDeviceActor object`

        An attested mobile device authenticated via Apple App Attest.

        - `type: optional "attested_device_actor"`

          default: attested_device_actor

        - `external_client_id: string`

        - `kid_hash: string`

        - `ip_address: optional string or null`

        - `user_agent: optional string or null`

    - `parent_organization_id: string`

      The parent organization running the setup, e.g. "parent_org_01HX...".

    - `id: optional string`

      Unique identifier for the activity e.g. 'activity_abcd1234'

    - `created_at: optional string`

      When this activity occurred.

      format: date-time

    - `organization_id: optional string or null`

      Organization ID this activity is associated with

    - `organization_uuid: optional string or null`

      Organization UUID where the activity occurred. Null when the activity is not tied to an organization (for example, login and logout events or calls to the Compliance API).

    - `set_changed_at: optional string or null`

      The version of the proposed administrators the approval, withdrawal or inclusion applied to (absent for reminders).

      format: date-time

    - `target_organization_uuid: optional string or null`

      The UUID of the organization whose approval changed. Not set on events recorded before this field existed.

    - `target_organization_id: string`

      **Deprecated**

      The organization whose approval changed, e.g. "org_01HX...". Deprecated: use target_organization_uuid instead.

  - `ParentOrganizationCentralizedManagementSetupUpdated object`

    The Centralized Management setup of a parent organization changed: it was started or abandoned, its proposed administrators changed, its remaining organizations were force approved, or it completed.

    - `type: optional "parent_organization_centralized_management_setup_updated"`

      default: parent_organization_centralized_management_setup_updated

    - `action: "abandoned" or "child_joined" or "completed" or 7 more`

      How the setup changed.

      - `"abandoned"`

      - `"child_joined"`

      - `"completed"`

      - `"force_approved"`

      - `"nominee_added"`

      - `"nominee_removed"`

      - `"nominee_role_changed"`

      - `"restarted"`

      - `"started"`

      - `"unspecified"`

    - `actor: APIActor or UserActor or UnauthenticatedUserActor or 9 more`

      - `APIActor object`

        - `type: optional "api_actor"`

          default: api_actor

        - `api_key_id: string`

        - `ip_address: string`

        - `user_agent: string`

      - `UserActor object`

        - `type: optional "user_actor"`

          default: user_actor

        - `email_address: string`

          format: email

        - `ip_address: string`

        - `user_agent: string`

        - `user_id: string`

      - `UnauthenticatedUserActor object`

        - `type: optional "unauthenticated_user_actor"`

          default: unauthenticated_user_actor

        - `ip_address: string`

        - `user_agent: string`

        - `unauthenticated_email_address: optional string or null`

          format: email

      - `AnthropicActor object`

        - `type: optional "anthropic_actor"`

          default: anthropic_actor

        - `email_address: optional string or null`

          format: email

      - `SystemActor object`

        Automated background processing performed by Anthropic systems, acting
        without a user or customer credential.

        - `type: optional "system_actor"`

          default: system_actor

        - `service: optional string or null`

          Name of the automated process that performed the action, when known.

      - `AgentActor object`

        An agent acting under its own identity rather than a user's.

        - `type: optional "agent_actor"`

          default: agent_actor

        - `agent_id: string`

          The agent's ID, such as "cagt_01HX...".

      - `AdminAPIKeyActor object`

        - `type: optional "admin_api_key_actor"`

          default: admin_api_key_actor

        - `admin_api_key_id: string`

        - `ip_address: string`

        - `user_agent: string`

      - `ServiceAccountActor object`

        - `type: optional "service_account_actor"`

          default: service_account_actor

        - `ip_address: string`

        - `service_account_id: string`

        - `user_agent: string`

      - `ScimDirectorySyncActor object`

        - `type: optional "scim_directory_sync_actor"`

          default: scim_directory_sync_actor

        - `directory_id: string`

        - `workos_event_id: string`

        - `idp_connection_type: optional string or null`

      - `FederatedIdentityActor object`

        A federated external workload authenticated via a verified OIDC token.

        Carries the verified issuer, subject, and audience claims from the
        presented JWT.

        - `type: optional "federated_identity_actor"`

          default: federated_identity_actor

        - `issuer: string`

        - `subject: string`

        - `audience: optional array of string`

        - `ip_address: optional string or null`

        - `user_agent: optional string or null`

      - `FederatedActor object`

        An external identity asserted by a trusted provider — a cloud-provider
        gateway or a customer-registered federation issuer — acting without an
        Anthropic-provisioned account or service account.

        - `type: optional "federated_actor"`

          default: federated_actor

        - `provider: Aws or Azure or Gcp or Oidc`

          - `Aws object`

            Asserting party: the AWS account the organization is bound to.

            - `type: optional "aws"`

              default: aws

            - `account_id: string`

            - `signed_principal: string`

              The AWS-signed ARN of the IAM principal that requested the token.

          - `Azure object`

            Asserting party: the Azure subscription the organization is bound to.

            - `type: optional "azure"`

              default: azure

            - `subscription_id: string`

          - `Gcp object`

            Asserting party: the GCP project the organization is bound to.

            - `type: optional "gcp"`

              default: gcp

            - `project_number: string`

          - `Oidc object`

            Asserting party: a customer-registered OIDC federation issuer.

            - `type: optional "oidc"`

              default: oidc

            - `issuer: optional string or null`

              The federation issuer's URL. Null when the presented credential failed verification.

        - `ip_address: optional string or null`

        - `subject: optional string or null`

          The provider's verified identifier for the caller; its form depends on the provider.

        - `user_agent: optional string or null`

      - `AttestedDeviceActor object`

        An attested mobile device authenticated via Apple App Attest.

        - `type: optional "attested_device_actor"`

          default: attested_device_actor

        - `external_client_id: string`

        - `kid_hash: string`

        - `ip_address: optional string or null`

        - `user_agent: optional string or null`

    - `parent_organization_id: string`

      The parent organization whose setup changed, e.g. "parent_org_01HX...".

    - `id: optional string`

      Unique identifier for the activity e.g. 'activity_abcd1234'

    - `created_at: optional string`

      When this activity occurred.

      format: date-time

    - `nominated_via_organization_uuid: optional string or null`

      The UUID of the organization the administrator was proposed through (nominee_added). Not set on events recorded before this field existed.

    - `nominee_account_id: optional string or null`

      The administrator added to or removed from the proposed administrators, or whose role changed (nominee_added, nominee_removed, nominee_role_changed), e.g. "user_01HX...".

    - `nominee_role: optional "admin" or "owner" or "unspecified" or null`

      The role the administrator is proposed for (nominee_added, nominee_role_changed).

      - `"admin"`

      - `"owner"`

      - `"unspecified"`

    - `organization_id: optional string or null`

      Organization ID this activity is associated with

    - `organization_uuid: optional string or null`

      Organization UUID where the activity occurred. Null when the activity is not tied to an organization (for example, login and logout events or calls to the Compliance API).

    - `set_changed_at: optional string or null`

      When the proposed administrators last changed as of this event; events sharing this value belong to the same version of the proposed administrators.

      format: date-time

    - `nominated_via_organization_id: optional string or null`

      **Deprecated**

      The organization the administrator was proposed through (nominee_added), e.g. "org_01HX...". Deprecated: use nominated_via_organization_uuid instead.

  - `ParentOrganizationCentralizedManagementUnenrolled object`

    A parent organization was unenrolled from centralized management.

    - `type: optional "parent_organization_centralized_management_unenrolled"`

      default: parent_organization_centralized_management_unenrolled

    - `actor: APIActor or UserActor or UnauthenticatedUserActor or 9 more`

      - `APIActor object`

        - `type: optional "api_actor"`

          default: api_actor

        - `api_key_id: string`

        - `ip_address: string`

        - `user_agent: string`

      - `UserActor object`

        - `type: optional "user_actor"`

          default: user_actor

        - `email_address: string`

          format: email

        - `ip_address: string`

        - `user_agent: string`

        - `user_id: string`

      - `UnauthenticatedUserActor object`

        - `type: optional "unauthenticated_user_actor"`

          default: unauthenticated_user_actor

        - `ip_address: string`

        - `user_agent: string`

        - `unauthenticated_email_address: optional string or null`

          format: email

      - `AnthropicActor object`

        - `type: optional "anthropic_actor"`

          default: anthropic_actor

        - `email_address: optional string or null`

          format: email

      - `SystemActor object`

        Automated background processing performed by Anthropic systems, acting
        without a user or customer credential.

        - `type: optional "system_actor"`

          default: system_actor

        - `service: optional string or null`

          Name of the automated process that performed the action, when known.

      - `AgentActor object`

        An agent acting under its own identity rather than a user's.

        - `type: optional "agent_actor"`

          default: agent_actor

        - `agent_id: string`

          The agent's ID, such as "cagt_01HX...".

      - `AdminAPIKeyActor object`

        - `type: optional "admin_api_key_actor"`

          default: admin_api_key_actor

        - `admin_api_key_id: string`

        - `ip_address: string`

        - `user_agent: string`

      - `ServiceAccountActor object`

        - `type: optional "service_account_actor"`

          default: service_account_actor

        - `ip_address: string`

        - `service_account_id: string`

        - `user_agent: string`

      - `ScimDirectorySyncActor object`

        - `type: optional "scim_directory_sync_actor"`

          default: scim_directory_sync_actor

        - `directory_id: string`

        - `workos_event_id: string`

        - `idp_connection_type: optional string or null`

      - `FederatedIdentityActor object`

        A federated external workload authenticated via a verified OIDC token.

        Carries the verified issuer, subject, and audience claims from the
        presented JWT.

        - `type: optional "federated_identity_actor"`

          default: federated_identity_actor

        - `issuer: string`

        - `subject: string`

        - `audience: optional array of string`

        - `ip_address: optional string or null`

        - `user_agent: optional string or null`

      - `FederatedActor object`

        An external identity asserted by a trusted provider — a cloud-provider
        gateway or a customer-registered federation issuer — acting without an
        Anthropic-provisioned account or service account.

        - `type: optional "federated_actor"`

          default: federated_actor

        - `provider: Aws or Azure or Gcp or Oidc`

          - `Aws object`

            Asserting party: the AWS account the organization is bound to.

            - `type: optional "aws"`

              default: aws

            - `account_id: string`

            - `signed_principal: string`

              The AWS-signed ARN of the IAM principal that requested the token.

          - `Azure object`

            Asserting party: the Azure subscription the organization is bound to.

            - `type: optional "azure"`

              default: azure

            - `subscription_id: string`

          - `Gcp object`

            Asserting party: the GCP project the organization is bound to.

            - `type: optional "gcp"`

              default: gcp

            - `project_number: string`

          - `Oidc object`

            Asserting party: a customer-registered OIDC federation issuer.

            - `type: optional "oidc"`

              default: oidc

            - `issuer: optional string or null`

              The federation issuer's URL. Null when the presented credential failed verification.

        - `ip_address: optional string or null`

        - `subject: optional string or null`

          The provider's verified identifier for the caller; its form depends on the provider.

        - `user_agent: optional string or null`

      - `AttestedDeviceActor object`

        An attested mobile device authenticated via Apple App Attest.

        - `type: optional "attested_device_actor"`

          default: attested_device_actor

        - `external_client_id: string`

        - `kid_hash: string`

        - `ip_address: optional string or null`

        - `user_agent: optional string or null`

    - `parent_organization_id: string`

      The parent organization that was unenrolled from centralized management.

    - `id: optional string`

      Unique identifier for the activity e.g. 'activity_abcd1234'

    - `created_at: optional string`

      When this activity occurred.

      format: date-time

    - `members: optional array of object`

      The members whose parent-organization roles were revoked at unenrollment.

      - `role: "admin" or "owner" or "unspecified"`

        The parent-organization role held.

        - `"admin"`

        - `"owner"`

        - `"unspecified"`

      - `user_id: string`

        Tagged ID of the member's account.

    - `organization_id: optional string or null`

      Organization ID this activity is associated with

    - `organization_uuid: optional string or null`

      Organization UUID where the activity occurred. Null when the activity is not tied to an organization (for example, login and logout events or calls to the Compliance API).

  - `ParentOrganizationChildAttached object`

    An organization was attached to a parent organization.

    - `type: optional "parent_organization_child_attached"`

      default: parent_organization_child_attached

    - `actor: APIActor or UserActor or UnauthenticatedUserActor or 9 more`

      - `APIActor object`

        - `type: optional "api_actor"`

          default: api_actor

        - `api_key_id: string`

        - `ip_address: string`

        - `user_agent: string`

      - `UserActor object`

        - `type: optional "user_actor"`

          default: user_actor

        - `email_address: string`

          format: email

        - `ip_address: string`

        - `user_agent: string`

        - `user_id: string`

      - `UnauthenticatedUserActor object`

        - `type: optional "unauthenticated_user_actor"`

          default: unauthenticated_user_actor

        - `ip_address: string`

        - `user_agent: string`

        - `unauthenticated_email_address: optional string or null`

          format: email

      - `AnthropicActor object`

        - `type: optional "anthropic_actor"`

          default: anthropic_actor

        - `email_address: optional string or null`

          format: email

      - `SystemActor object`

        Automated background processing performed by Anthropic systems, acting
        without a user or customer credential.

        - `type: optional "system_actor"`

          default: system_actor

        - `service: optional string or null`

          Name of the automated process that performed the action, when known.

      - `AgentActor object`

        An agent acting under its own identity rather than a user's.

        - `type: optional "agent_actor"`

          default: agent_actor

        - `agent_id: string`

          The agent's ID, such as "cagt_01HX...".

      - `AdminAPIKeyActor object`

        - `type: optional "admin_api_key_actor"`

          default: admin_api_key_actor

        - `admin_api_key_id: string`

        - `ip_address: string`

        - `user_agent: string`

      - `ServiceAccountActor object`

        - `type: optional "service_account_actor"`

          default: service_account_actor

        - `ip_address: string`

        - `service_account_id: string`

        - `user_agent: string`

      - `ScimDirectorySyncActor object`

        - `type: optional "scim_directory_sync_actor"`

          default: scim_directory_sync_actor

        - `directory_id: string`

        - `workos_event_id: string`

        - `idp_connection_type: optional string or null`

      - `FederatedIdentityActor object`

        A federated external workload authenticated via a verified OIDC token.

        Carries the verified issuer, subject, and audience claims from the
        presented JWT.

        - `type: optional "federated_identity_actor"`

          default: federated_identity_actor

        - `issuer: string`

        - `subject: string`

        - `audience: optional array of string`

        - `ip_address: optional string or null`

        - `user_agent: optional string or null`

      - `FederatedActor object`

        An external identity asserted by a trusted provider — a cloud-provider
        gateway or a customer-registered federation issuer — acting without an
        Anthropic-provisioned account or service account.

        - `type: optional "federated_actor"`

          default: federated_actor

        - `provider: Aws or Azure or Gcp or Oidc`

          - `Aws object`

            Asserting party: the AWS account the organization is bound to.

            - `type: optional "aws"`

              default: aws

            - `account_id: string`

            - `signed_principal: string`

              The AWS-signed ARN of the IAM principal that requested the token.

          - `Azure object`

            Asserting party: the Azure subscription the organization is bound to.

            - `type: optional "azure"`

              default: azure

            - `subscription_id: string`

          - `Gcp object`

            Asserting party: the GCP project the organization is bound to.

            - `type: optional "gcp"`

              default: gcp

            - `project_number: string`

          - `Oidc object`

            Asserting party: a customer-registered OIDC federation issuer.

            - `type: optional "oidc"`

              default: oidc

            - `issuer: optional string or null`

              The federation issuer's URL. Null when the presented credential failed verification.

        - `ip_address: optional string or null`

        - `subject: optional string or null`

          The provider's verified identifier for the caller; its form depends on the provider.

        - `user_agent: optional string or null`

      - `AttestedDeviceActor object`

        An attested mobile device authenticated via Apple App Attest.

        - `type: optional "attested_device_actor"`

          default: attested_device_actor

        - `external_client_id: string`

        - `kid_hash: string`

        - `ip_address: optional string or null`

        - `user_agent: optional string or null`

    - `attached_organization_uuid: string`

      The UUID of the organization that was attached.

    - `parent_organization_id: string`

      The parent organization that the organization joined, e.g. "parent_org_01HX...".

    - `id: optional string`

      Unique identifier for the activity e.g. 'activity_abcd1234'

    - `created_at: optional string`

      When this activity occurred.

      format: date-time

    - `organization_id: optional string or null`

      Organization ID this activity is associated with

    - `organization_uuid: optional string or null`

      Organization UUID where the activity occurred. Null when the activity is not tied to an organization (for example, login and logout events or calls to the Compliance API).

  - `ParentOrganizationChildDetached object`

    An organization was detached from its parent organization.

    - `type: optional "parent_organization_child_detached"`

      default: parent_organization_child_detached

    - `actor: APIActor or UserActor or UnauthenticatedUserActor or 9 more`

      - `APIActor object`

        - `type: optional "api_actor"`

          default: api_actor

        - `api_key_id: string`

        - `ip_address: string`

        - `user_agent: string`

      - `UserActor object`

        - `type: optional "user_actor"`

          default: user_actor

        - `email_address: string`

          format: email

        - `ip_address: string`

        - `user_agent: string`

        - `user_id: string`

      - `UnauthenticatedUserActor object`

        - `type: optional "unauthenticated_user_actor"`

          default: unauthenticated_user_actor

        - `ip_address: string`

        - `user_agent: string`

        - `unauthenticated_email_address: optional string or null`

          format: email

      - `AnthropicActor object`

        - `type: optional "anthropic_actor"`

          default: anthropic_actor

        - `email_address: optional string or null`

          format: email

      - `SystemActor object`

        Automated background processing performed by Anthropic systems, acting
        without a user or customer credential.

        - `type: optional "system_actor"`

          default: system_actor

        - `service: optional string or null`

          Name of the automated process that performed the action, when known.

      - `AgentActor object`

        An agent acting under its own identity rather than a user's.

        - `type: optional "agent_actor"`

          default: agent_actor

        - `agent_id: string`

          The agent's ID, such as "cagt_01HX...".

      - `AdminAPIKeyActor object`

        - `type: optional "admin_api_key_actor"`

          default: admin_api_key_actor

        - `admin_api_key_id: string`

        - `ip_address: string`

        - `user_agent: string`

      - `ServiceAccountActor object`

        - `type: optional "service_account_actor"`

          default: service_account_actor

        - `ip_address: string`

        - `service_account_id: string`

        - `user_agent: string`

      - `ScimDirectorySyncActor object`

        - `type: optional "scim_directory_sync_actor"`

          default: scim_directory_sync_actor

        - `directory_id: string`

        - `workos_event_id: string`

        - `idp_connection_type: optional string or null`

      - `FederatedIdentityActor object`

        A federated external workload authenticated via a verified OIDC token.

        Carries the verified issuer, subject, and audience claims from the
        presented JWT.

        - `type: optional "federated_identity_actor"`

          default: federated_identity_actor

        - `issuer: string`

        - `subject: string`

        - `audience: optional array of string`

        - `ip_address: optional string or null`

        - `user_agent: optional string or null`

      - `FederatedActor object`

        An external identity asserted by a trusted provider — a cloud-provider
        gateway or a customer-registered federation issuer — acting without an
        Anthropic-provisioned account or service account.

        - `type: optional "federated_actor"`

          default: federated_actor

        - `provider: Aws or Azure or Gcp or Oidc`

          - `Aws object`

            Asserting party: the AWS account the organization is bound to.

            - `type: optional "aws"`

              default: aws

            - `account_id: string`

            - `signed_principal: string`

              The AWS-signed ARN of the IAM principal that requested the token.

          - `Azure object`

            Asserting party: the Azure subscription the organization is bound to.

            - `type: optional "azure"`

              default: azure

            - `subscription_id: string`

          - `Gcp object`

            Asserting party: the GCP project the organization is bound to.

            - `type: optional "gcp"`

              default: gcp

            - `project_number: string`

          - `Oidc object`

            Asserting party: a customer-registered OIDC federation issuer.

            - `type: optional "oidc"`

              default: oidc

            - `issuer: optional string or null`

              The federation issuer's URL. Null when the presented credential failed verification.

        - `ip_address: optional string or null`

        - `subject: optional string or null`

          The provider's verified identifier for the caller; its form depends on the provider.

        - `user_agent: optional string or null`

      - `AttestedDeviceActor object`

        An attested mobile device authenticated via Apple App Attest.

        - `type: optional "attested_device_actor"`

          default: attested_device_actor

        - `external_client_id: string`

        - `kid_hash: string`

        - `ip_address: optional string or null`

        - `user_agent: optional string or null`

    - `parent_organization_id: string`

      The parent organization that the organization left, e.g. "parent_org_01HX...".

    - `id: optional string`

      Unique identifier for the activity e.g. 'activity_abcd1234'

    - `created_at: optional string`

      When this activity occurred.

      format: date-time

    - `detached_organization_uuid: optional string or null`

      The UUID of the organization that was detached. Not set on events recorded before this field existed.

    - `organization_id: optional string or null`

      Organization ID this activity is associated with

    - `organization_uuid: optional string or null`

      Organization UUID where the activity occurred. Null when the activity is not tied to an organization (for example, login and logout events or calls to the Compliance API).

    - `detached_organization_id: string`

      **Deprecated**

      The organization that was detached, e.g. "org_01HX...". Deprecated: use detached_organization_uuid instead.

  - `ParentOrganizationMemberRemoved object`

    A parent-organization admin role was removed from a user.

    - `type: optional "parent_organization_member_removed"`

      default: parent_organization_member_removed

    - `actor: APIActor or UserActor or UnauthenticatedUserActor or 9 more`

      - `APIActor object`

        - `type: optional "api_actor"`

          default: api_actor

        - `api_key_id: string`

        - `ip_address: string`

        - `user_agent: string`

      - `UserActor object`

        - `type: optional "user_actor"`

          default: user_actor

        - `email_address: string`

          format: email

        - `ip_address: string`

        - `user_agent: string`

        - `user_id: string`

      - `UnauthenticatedUserActor object`

        - `type: optional "unauthenticated_user_actor"`

          default: unauthenticated_user_actor

        - `ip_address: string`

        - `user_agent: string`

        - `unauthenticated_email_address: optional string or null`

          format: email

      - `AnthropicActor object`

        - `type: optional "anthropic_actor"`

          default: anthropic_actor

        - `email_address: optional string or null`

          format: email

      - `SystemActor object`

        Automated background processing performed by Anthropic systems, acting
        without a user or customer credential.

        - `type: optional "system_actor"`

          default: system_actor

        - `service: optional string or null`

          Name of the automated process that performed the action, when known.

      - `AgentActor object`

        An agent acting under its own identity rather than a user's.

        - `type: optional "agent_actor"`

          default: agent_actor

        - `agent_id: string`

          The agent's ID, such as "cagt_01HX...".

      - `AdminAPIKeyActor object`

        - `type: optional "admin_api_key_actor"`

          default: admin_api_key_actor

        - `admin_api_key_id: string`

        - `ip_address: string`

        - `user_agent: string`

      - `ServiceAccountActor object`

        - `type: optional "service_account_actor"`

          default: service_account_actor

        - `ip_address: string`

        - `service_account_id: string`

        - `user_agent: string`

      - `ScimDirectorySyncActor object`

        - `type: optional "scim_directory_sync_actor"`

          default: scim_directory_sync_actor

        - `directory_id: string`

        - `workos_event_id: string`

        - `idp_connection_type: optional string or null`

      - `FederatedIdentityActor object`

        A federated external workload authenticated via a verified OIDC token.

        Carries the verified issuer, subject, and audience claims from the
        presented JWT.

        - `type: optional "federated_identity_actor"`

          default: federated_identity_actor

        - `issuer: string`

        - `subject: string`

        - `audience: optional array of string`

        - `ip_address: optional string or null`

        - `user_agent: optional string or null`

      - `FederatedActor object`

        An external identity asserted by a trusted provider — a cloud-provider
        gateway or a customer-registered federation issuer — acting without an
        Anthropic-provisioned account or service account.

        - `type: optional "federated_actor"`

          default: federated_actor

        - `provider: Aws or Azure or Gcp or Oidc`

          - `Aws object`

            Asserting party: the AWS account the organization is bound to.

            - `type: optional "aws"`

              default: aws

            - `account_id: string`

            - `signed_principal: string`

              The AWS-signed ARN of the IAM principal that requested the token.

          - `Azure object`

            Asserting party: the Azure subscription the organization is bound to.

            - `type: optional "azure"`

              default: azure

            - `subscription_id: string`

          - `Gcp object`

            Asserting party: the GCP project the organization is bound to.

            - `type: optional "gcp"`

              default: gcp

            - `project_number: string`

          - `Oidc object`

            Asserting party: a customer-registered OIDC federation issuer.

            - `type: optional "oidc"`

              default: oidc

            - `issuer: optional string or null`

              The federation issuer's URL. Null when the presented credential failed verification.

        - `ip_address: optional string or null`

        - `subject: optional string or null`

          The provider's verified identifier for the caller; its form depends on the provider.

        - `user_agent: optional string or null`

      - `AttestedDeviceActor object`

        An attested mobile device authenticated via Apple App Attest.

        - `type: optional "attested_device_actor"`

          default: attested_device_actor

        - `external_client_id: string`

        - `kid_hash: string`

        - `ip_address: optional string or null`

        - `user_agent: optional string or null`

    - `parent_organization_id: string`

      The parent organization whose admin roster was changed.

    - `role: string`

      The role the user held on the parent organization at the time of removal.

    - `user_id: string`

      The user whose parent-organization admin role was removed.

    - `id: optional string`

      Unique identifier for the activity e.g. 'activity_abcd1234'

    - `created_at: optional string`

      When this activity occurred.

      format: date-time

    - `organization_id: optional string or null`

      Organization ID this activity is associated with

    - `organization_uuid: optional string or null`

      Organization UUID where the activity occurred. Null when the activity is not tied to an organization (for example, login and logout events or calls to the Compliance API).

  - `ParentOrganizationMemberUpdated object`

    A parent-organization admin role was granted or changed for a user.

    - `type: optional "parent_organization_member_updated"`

      default: parent_organization_member_updated

    - `action: "added" or "role_changed" or "unspecified"`

      Whether the user was newly granted the role or had an existing role changed.

      - `"added"`

      - `"role_changed"`

      - `"unspecified"`

    - `actor: APIActor or UserActor or UnauthenticatedUserActor or 9 more`

      - `APIActor object`

        - `type: optional "api_actor"`

          default: api_actor

        - `api_key_id: string`

        - `ip_address: string`

        - `user_agent: string`

      - `UserActor object`

        - `type: optional "user_actor"`

          default: user_actor

        - `email_address: string`

          format: email

        - `ip_address: string`

        - `user_agent: string`

        - `user_id: string`

      - `UnauthenticatedUserActor object`

        - `type: optional "unauthenticated_user_actor"`

          default: unauthenticated_user_actor

        - `ip_address: string`

        - `user_agent: string`

        - `unauthenticated_email_address: optional string or null`

          format: email

      - `AnthropicActor object`

        - `type: optional "anthropic_actor"`

          default: anthropic_actor

        - `email_address: optional string or null`

          format: email

      - `SystemActor object`

        Automated background processing performed by Anthropic systems, acting
        without a user or customer credential.

        - `type: optional "system_actor"`

          default: system_actor

        - `service: optional string or null`

          Name of the automated process that performed the action, when known.

      - `AgentActor object`

        An agent acting under its own identity rather than a user's.

        - `type: optional "agent_actor"`

          default: agent_actor

        - `agent_id: string`

          The agent's ID, such as "cagt_01HX...".

      - `AdminAPIKeyActor object`

        - `type: optional "admin_api_key_actor"`

          default: admin_api_key_actor

        - `admin_api_key_id: string`

        - `ip_address: string`

        - `user_agent: string`

      - `ServiceAccountActor object`

        - `type: optional "service_account_actor"`

          default: service_account_actor

        - `ip_address: string`

        - `service_account_id: string`

        - `user_agent: string`

      - `ScimDirectorySyncActor object`

        - `type: optional "scim_directory_sync_actor"`

          default: scim_directory_sync_actor

        - `directory_id: string`

        - `workos_event_id: string`

        - `idp_connection_type: optional string or null`

      - `FederatedIdentityActor object`

        A federated external workload authenticated via a verified OIDC token.

        Carries the verified issuer, subject, and audience claims from the
        presented JWT.

        - `type: optional "federated_identity_actor"`

          default: federated_identity_actor

        - `issuer: string`

        - `subject: string`

        - `audience: optional array of string`

        - `ip_address: optional string or null`

        - `user_agent: optional string or null`

      - `FederatedActor object`

        An external identity asserted by a trusted provider — a cloud-provider
        gateway or a customer-registered federation issuer — acting without an
        Anthropic-provisioned account or service account.

        - `type: optional "federated_actor"`

          default: federated_actor

        - `provider: Aws or Azure or Gcp or Oidc`

          - `Aws object`

            Asserting party: the AWS account the organization is bound to.

            - `type: optional "aws"`

              default: aws

            - `account_id: string`

            - `signed_principal: string`

              The AWS-signed ARN of the IAM principal that requested the token.

          - `Azure object`

            Asserting party: the Azure subscription the organization is bound to.

            - `type: optional "azure"`

              default: azure

            - `subscription_id: string`

          - `Gcp object`

            Asserting party: the GCP project the organization is bound to.

            - `type: optional "gcp"`

              default: gcp

            - `project_number: string`

          - `Oidc object`

            Asserting party: a customer-registered OIDC federation issuer.

            - `type: optional "oidc"`

              default: oidc

            - `issuer: optional string or null`

              The federation issuer's URL. Null when the presented credential failed verification.

        - `ip_address: optional string or null`

        - `subject: optional string or null`

          The provider's verified identifier for the caller; its form depends on the provider.

        - `user_agent: optional string or null`

      - `AttestedDeviceActor object`

        An attested mobile device authenticated via Apple App Attest.

        - `type: optional "attested_device_actor"`

          default: attested_device_actor

        - `external_client_id: string`

        - `kid_hash: string`

        - `ip_address: optional string or null`

        - `user_agent: optional string or null`

    - `parent_organization_id: string`

      The parent organization whose admin roster was changed.

    - `role: string`

      The role the user now holds on the parent organization.

    - `user_id: string`

      The user whose parent-organization admin role was set.

    - `id: optional string`

      Unique identifier for the activity e.g. 'activity_abcd1234'

    - `created_at: optional string`

      When this activity occurred.

      format: date-time

    - `organization_id: optional string or null`

      Organization ID this activity is associated with

    - `organization_uuid: optional string or null`

      Organization UUID where the activity occurred. Null when the activity is not tied to an organization (for example, login and logout events or calls to the Compliance API).

  - `ParentOrganizationSettingsUpdated object`

    Parent organization settings were updated.

    - `type: optional "parent_organization_settings_updated"`

      default: parent_organization_settings_updated

    - `actor: APIActor or UserActor or UnauthenticatedUserActor or 9 more`

      - `APIActor object`

        - `type: optional "api_actor"`

          default: api_actor

        - `api_key_id: string`

        - `ip_address: string`

        - `user_agent: string`

      - `UserActor object`

        - `type: optional "user_actor"`

          default: user_actor

        - `email_address: string`

          format: email

        - `ip_address: string`

        - `user_agent: string`

        - `user_id: string`

      - `UnauthenticatedUserActor object`

        - `type: optional "unauthenticated_user_actor"`

          default: unauthenticated_user_actor

        - `ip_address: string`

        - `user_agent: string`

        - `unauthenticated_email_address: optional string or null`

          format: email

      - `AnthropicActor object`

        - `type: optional "anthropic_actor"`

          default: anthropic_actor

        - `email_address: optional string or null`

          format: email

      - `SystemActor object`

        Automated background processing performed by Anthropic systems, acting
        without a user or customer credential.

        - `type: optional "system_actor"`

          default: system_actor

        - `service: optional string or null`

          Name of the automated process that performed the action, when known.

      - `AgentActor object`

        An agent acting under its own identity rather than a user's.

        - `type: optional "agent_actor"`

          default: agent_actor

        - `agent_id: string`

          The agent's ID, such as "cagt_01HX...".

      - `AdminAPIKeyActor object`

        - `type: optional "admin_api_key_actor"`

          default: admin_api_key_actor

        - `admin_api_key_id: string`

        - `ip_address: string`

        - `user_agent: string`

      - `ServiceAccountActor object`

        - `type: optional "service_account_actor"`

          default: service_account_actor

        - `ip_address: string`

        - `service_account_id: string`

        - `user_agent: string`

      - `ScimDirectorySyncActor object`

        - `type: optional "scim_directory_sync_actor"`

          default: scim_directory_sync_actor

        - `directory_id: string`

        - `workos_event_id: string`

        - `idp_connection_type: optional string or null`

      - `FederatedIdentityActor object`

        A federated external workload authenticated via a verified OIDC token.

        Carries the verified issuer, subject, and audience claims from the
        presented JWT.

        - `type: optional "federated_identity_actor"`

          default: federated_identity_actor

        - `issuer: string`

        - `subject: string`

        - `audience: optional array of string`

        - `ip_address: optional string or null`

        - `user_agent: optional string or null`

      - `FederatedActor object`

        An external identity asserted by a trusted provider — a cloud-provider
        gateway or a customer-registered federation issuer — acting without an
        Anthropic-provisioned account or service account.

        - `type: optional "federated_actor"`

          default: federated_actor

        - `provider: Aws or Azure or Gcp or Oidc`

          - `Aws object`

            Asserting party: the AWS account the organization is bound to.

            - `type: optional "aws"`

              default: aws

            - `account_id: string`

            - `signed_principal: string`

              The AWS-signed ARN of the IAM principal that requested the token.

          - `Azure object`

            Asserting party: the Azure subscription the organization is bound to.

            - `type: optional "azure"`

              default: azure

            - `subscription_id: string`

          - `Gcp object`

            Asserting party: the GCP project the organization is bound to.

            - `type: optional "gcp"`

              default: gcp

            - `project_number: string`

          - `Oidc object`

            Asserting party: a customer-registered OIDC federation issuer.

            - `type: optional "oidc"`

              default: oidc

            - `issuer: optional string or null`

              The federation issuer's URL. Null when the presented credential failed verification.

        - `ip_address: optional string or null`

        - `subject: optional string or null`

          The provider's verified identifier for the caller; its form depends on the provider.

        - `user_agent: optional string or null`

      - `AttestedDeviceActor object`

        An attested mobile device authenticated via Apple App Attest.

        - `type: optional "attested_device_actor"`

          default: attested_device_actor

        - `external_client_id: string`

        - `kid_hash: string`

        - `ip_address: optional string or null`

        - `user_agent: optional string or null`

    - `parent_organization_id: string`

      The parent organization whose settings were updated.

    - `updates: array of Name or ClaudeForIntuneBrowserSSOEnabled or MicrosoftLoginDomains or ComplianceKeysDisabled`

      The setting changes applied in this update.

      - `Name object`

        The parent organization name setting was changed.

        - `type: optional "name"`

          default: name

        - `current_value: string`

          Setting value immediately after this change

        - `previous_value: string`

          Setting value immediately before this change

      - `ClaudeForIntuneBrowserSSOEnabled object`

        The parent organization setting that turns on browser single sign-on for Claude for Intune, for all of its organizations, was changed.

        - `type: optional "claude_for_intune_browser_sso_enabled"`

          default: claude_for_intune_browser_sso_enabled

        - `current_value: optional boolean or null`

          Whether the setting was on immediately after this change

        - `previous_value: optional boolean or null`

          Whether the setting was on immediately before this change

      - `MicrosoftLoginDomains object`

        The list of the parent organization's verified email domains for which Microsoft sign-in is enabled was changed.

        - `type: optional "microsoft_login_domains"`

          default: microsoft_login_domains

        - `current_value: optional array of string`

          The domains immediately after this change

        - `previous_value: optional array of string`

          The domains immediately before this change

      - `ComplianceKeysDisabled object`

        The parent organization setting that stops its owners and admins from creating API keys with compliance access was changed. Existing keys and the keys of its organizations aren't affected.

        - `type: optional "compliance_keys_disabled"`

          default: compliance_keys_disabled

        - `current_value: optional boolean or null`

          Whether the setting was on immediately after this change

        - `previous_value: optional boolean or null`

          Whether the setting was on immediately before this change

    - `id: optional string`

      Unique identifier for the activity e.g. 'activity_abcd1234'

    - `created_at: optional string`

      When this activity occurred.

      format: date-time

    - `organization_id: optional string or null`

      Organization ID this activity is associated with

    - `organization_uuid: optional string or null`

      Organization UUID where the activity occurred. Null when the activity is not tied to an organization (for example, login and logout events or calls to the Compliance API).

  - `PaymentMethodRemoved object`

    A saved payment method was removed from the organization.

    - `type: optional "payment_method_removed"`

      default: payment_method_removed

    - `actor: APIActor or UserActor or UnauthenticatedUserActor or 9 more`

      - `APIActor object`

        - `type: optional "api_actor"`

          default: api_actor

        - `api_key_id: string`

        - `ip_address: string`

        - `user_agent: string`

      - `UserActor object`

        - `type: optional "user_actor"`

          default: user_actor

        - `email_address: string`

          format: email

        - `ip_address: string`

        - `user_agent: string`

        - `user_id: string`

      - `UnauthenticatedUserActor object`

        - `type: optional "unauthenticated_user_actor"`

          default: unauthenticated_user_actor

        - `ip_address: string`

        - `user_agent: string`

        - `unauthenticated_email_address: optional string or null`

          format: email

      - `AnthropicActor object`

        - `type: optional "anthropic_actor"`

          default: anthropic_actor

        - `email_address: optional string or null`

          format: email

      - `SystemActor object`

        Automated background processing performed by Anthropic systems, acting
        without a user or customer credential.

        - `type: optional "system_actor"`

          default: system_actor

        - `service: optional string or null`

          Name of the automated process that performed the action, when known.

      - `AgentActor object`

        An agent acting under its own identity rather than a user's.

        - `type: optional "agent_actor"`

          default: agent_actor

        - `agent_id: string`

          The agent's ID, such as "cagt_01HX...".

      - `AdminAPIKeyActor object`

        - `type: optional "admin_api_key_actor"`

          default: admin_api_key_actor

        - `admin_api_key_id: string`

        - `ip_address: string`

        - `user_agent: string`

      - `ServiceAccountActor object`

        - `type: optional "service_account_actor"`

          default: service_account_actor

        - `ip_address: string`

        - `service_account_id: string`

        - `user_agent: string`

      - `ScimDirectorySyncActor object`

        - `type: optional "scim_directory_sync_actor"`

          default: scim_directory_sync_actor

        - `directory_id: string`

        - `workos_event_id: string`

        - `idp_connection_type: optional string or null`

      - `FederatedIdentityActor object`

        A federated external workload authenticated via a verified OIDC token.

        Carries the verified issuer, subject, and audience claims from the
        presented JWT.

        - `type: optional "federated_identity_actor"`

          default: federated_identity_actor

        - `issuer: string`

        - `subject: string`

        - `audience: optional array of string`

        - `ip_address: optional string or null`

        - `user_agent: optional string or null`

      - `FederatedActor object`

        An external identity asserted by a trusted provider — a cloud-provider
        gateway or a customer-registered federation issuer — acting without an
        Anthropic-provisioned account or service account.

        - `type: optional "federated_actor"`

          default: federated_actor

        - `provider: Aws or Azure or Gcp or Oidc`

          - `Aws object`

            Asserting party: the AWS account the organization is bound to.

            - `type: optional "aws"`

              default: aws

            - `account_id: string`

            - `signed_principal: string`

              The AWS-signed ARN of the IAM principal that requested the token.

          - `Azure object`

            Asserting party: the Azure subscription the organization is bound to.

            - `type: optional "azure"`

              default: azure

            - `subscription_id: string`

          - `Gcp object`

            Asserting party: the GCP project the organization is bound to.

            - `type: optional "gcp"`

              default: gcp

            - `project_number: string`

          - `Oidc object`

            Asserting party: a customer-registered OIDC federation issuer.

            - `type: optional "oidc"`

              default: oidc

            - `issuer: optional string or null`

              The federation issuer's URL. Null when the presented credential failed verification.

        - `ip_address: optional string or null`

        - `subject: optional string or null`

          The provider's verified identifier for the caller; its form depends on the provider.

        - `user_agent: optional string or null`

      - `AttestedDeviceActor object`

        An attested mobile device authenticated via Apple App Attest.

        - `type: optional "attested_device_actor"`

          default: attested_device_actor

        - `external_client_id: string`

        - `kid_hash: string`

        - `ip_address: optional string or null`

        - `user_agent: optional string or null`

    - `id: optional string`

      Unique identifier for the activity e.g. 'activity_abcd1234'

    - `created_at: optional string`

      When this activity occurred.

      format: date-time

    - `organization_id: optional string or null`

      Organization ID this activity is associated with

    - `organization_uuid: optional string or null`

      Organization UUID where the activity occurred. Null when the activity is not tied to an organization (for example, login and logout events or calls to the Compliance API).

  - `PaymentMethodUpdated object`

    The organization's default payment method was updated.

    - `type: optional "payment_method_updated"`

      default: payment_method_updated

    - `actor: APIActor or UserActor or UnauthenticatedUserActor or 9 more`

      - `APIActor object`

        - `type: optional "api_actor"`

          default: api_actor

        - `api_key_id: string`

        - `ip_address: string`

        - `user_agent: string`

      - `UserActor object`

        - `type: optional "user_actor"`

          default: user_actor

        - `email_address: string`

          format: email

        - `ip_address: string`

        - `user_agent: string`

        - `user_id: string`

      - `UnauthenticatedUserActor object`

        - `type: optional "unauthenticated_user_actor"`

          default: unauthenticated_user_actor

        - `ip_address: string`

        - `user_agent: string`

        - `unauthenticated_email_address: optional string or null`

          format: email

      - `AnthropicActor object`

        - `type: optional "anthropic_actor"`

          default: anthropic_actor

        - `email_address: optional string or null`

          format: email

      - `SystemActor object`

        Automated background processing performed by Anthropic systems, acting
        without a user or customer credential.

        - `type: optional "system_actor"`

          default: system_actor

        - `service: optional string or null`

          Name of the automated process that performed the action, when known.

      - `AgentActor object`

        An agent acting under its own identity rather than a user's.

        - `type: optional "agent_actor"`

          default: agent_actor

        - `agent_id: string`

          The agent's ID, such as "cagt_01HX...".

      - `AdminAPIKeyActor object`

        - `type: optional "admin_api_key_actor"`

          default: admin_api_key_actor

        - `admin_api_key_id: string`

        - `ip_address: string`

        - `user_agent: string`

      - `ServiceAccountActor object`

        - `type: optional "service_account_actor"`

          default: service_account_actor

        - `ip_address: string`

        - `service_account_id: string`

        - `user_agent: string`

      - `ScimDirectorySyncActor object`

        - `type: optional "scim_directory_sync_actor"`

          default: scim_directory_sync_actor

        - `directory_id: string`

        - `workos_event_id: string`

        - `idp_connection_type: optional string or null`

      - `FederatedIdentityActor object`

        A federated external workload authenticated via a verified OIDC token.

        Carries the verified issuer, subject, and audience claims from the
        presented JWT.

        - `type: optional "federated_identity_actor"`

          default: federated_identity_actor

        - `issuer: string`

        - `subject: string`

        - `audience: optional array of string`

        - `ip_address: optional string or null`

        - `user_agent: optional string or null`

      - `FederatedActor object`

        An external identity asserted by a trusted provider — a cloud-provider
        gateway or a customer-registered federation issuer — acting without an
        Anthropic-provisioned account or service account.

        - `type: optional "federated_actor"`

          default: federated_actor

        - `provider: Aws or Azure or Gcp or Oidc`

          - `Aws object`

            Asserting party: the AWS account the organization is bound to.

            - `type: optional "aws"`

              default: aws

            - `account_id: string`

            - `signed_principal: string`

              The AWS-signed ARN of the IAM principal that requested the token.

          - `Azure object`

            Asserting party: the Azure subscription the organization is bound to.

            - `type: optional "azure"`

              default: azure

            - `subscription_id: string`

          - `Gcp object`

            Asserting party: the GCP project the organization is bound to.

            - `type: optional "gcp"`

              default: gcp

            - `project_number: string`

          - `Oidc object`

            Asserting party: a customer-registered OIDC federation issuer.

            - `type: optional "oidc"`

              default: oidc

            - `issuer: optional string or null`

              The federation issuer's URL. Null when the presented credential failed verification.

        - `ip_address: optional string or null`

        - `subject: optional string or null`

          The provider's verified identifier for the caller; its form depends on the provider.

        - `user_agent: optional string or null`

      - `AttestedDeviceActor object`

        An attested mobile device authenticated via Apple App Attest.

        - `type: optional "attested_device_actor"`

          default: attested_device_actor

        - `external_client_id: string`

        - `kid_hash: string`

        - `ip_address: optional string or null`

        - `user_agent: optional string or null`

    - `id: optional string`

      Unique identifier for the activity e.g. 'activity_abcd1234'

    - `created_at: optional string`

      When this activity occurred.

      format: date-time

    - `organization_id: optional string or null`

      Organization ID this activity is associated with

    - `organization_uuid: optional string or null`

      Organization UUID where the activity occurred. Null when the activity is not tied to an organization (for example, login and logout events or calls to the Compliance API).

  - `PendingShareCreated object`

    A pending share of a project or skill was created for an email address that is not yet an organization member.

    - `type: optional "pending_share_created"`

      default: pending_share_created

    - `actor: APIActor or UserActor or UnauthenticatedUserActor or 9 more`

      - `APIActor object`

        - `type: optional "api_actor"`

          default: api_actor

        - `api_key_id: string`

        - `ip_address: string`

        - `user_agent: string`

      - `UserActor object`

        - `type: optional "user_actor"`

          default: user_actor

        - `email_address: string`

          format: email

        - `ip_address: string`

        - `user_agent: string`

        - `user_id: string`

      - `UnauthenticatedUserActor object`

        - `type: optional "unauthenticated_user_actor"`

          default: unauthenticated_user_actor

        - `ip_address: string`

        - `user_agent: string`

        - `unauthenticated_email_address: optional string or null`

          format: email

      - `AnthropicActor object`

        - `type: optional "anthropic_actor"`

          default: anthropic_actor

        - `email_address: optional string or null`

          format: email

      - `SystemActor object`

        Automated background processing performed by Anthropic systems, acting
        without a user or customer credential.

        - `type: optional "system_actor"`

          default: system_actor

        - `service: optional string or null`

          Name of the automated process that performed the action, when known.

      - `AgentActor object`

        An agent acting under its own identity rather than a user's.

        - `type: optional "agent_actor"`

          default: agent_actor

        - `agent_id: string`

          The agent's ID, such as "cagt_01HX...".

      - `AdminAPIKeyActor object`

        - `type: optional "admin_api_key_actor"`

          default: admin_api_key_actor

        - `admin_api_key_id: string`

        - `ip_address: string`

        - `user_agent: string`

      - `ServiceAccountActor object`

        - `type: optional "service_account_actor"`

          default: service_account_actor

        - `ip_address: string`

        - `service_account_id: string`

        - `user_agent: string`

      - `ScimDirectorySyncActor object`

        - `type: optional "scim_directory_sync_actor"`

          default: scim_directory_sync_actor

        - `directory_id: string`

        - `workos_event_id: string`

        - `idp_connection_type: optional string or null`

      - `FederatedIdentityActor object`

        A federated external workload authenticated via a verified OIDC token.

        Carries the verified issuer, subject, and audience claims from the
        presented JWT.

        - `type: optional "federated_identity_actor"`

          default: federated_identity_actor

        - `issuer: string`

        - `subject: string`

        - `audience: optional array of string`

        - `ip_address: optional string or null`

        - `user_agent: optional string or null`

      - `FederatedActor object`

        An external identity asserted by a trusted provider — a cloud-provider
        gateway or a customer-registered federation issuer — acting without an
        Anthropic-provisioned account or service account.

        - `type: optional "federated_actor"`

          default: federated_actor

        - `provider: Aws or Azure or Gcp or Oidc`

          - `Aws object`

            Asserting party: the AWS account the organization is bound to.

            - `type: optional "aws"`

              default: aws

            - `account_id: string`

            - `signed_principal: string`

              The AWS-signed ARN of the IAM principal that requested the token.

          - `Azure object`

            Asserting party: the Azure subscription the organization is bound to.

            - `type: optional "azure"`

              default: azure

            - `subscription_id: string`

          - `Gcp object`

            Asserting party: the GCP project the organization is bound to.

            - `type: optional "gcp"`

              default: gcp

            - `project_number: string`

          - `Oidc object`

            Asserting party: a customer-registered OIDC federation issuer.

            - `type: optional "oidc"`

              default: oidc

            - `issuer: optional string or null`

              The federation issuer's URL. Null when the presented credential failed verification.

        - `ip_address: optional string or null`

        - `subject: optional string or null`

          The provider's verified identifier for the caller; its form depends on the provider.

        - `user_agent: optional string or null`

      - `AttestedDeviceActor object`

        An attested mobile device authenticated via Apple App Attest.

        - `type: optional "attested_device_actor"`

          default: attested_device_actor

        - `external_client_id: string`

        - `kid_hash: string`

        - `ip_address: optional string or null`

        - `user_agent: optional string or null`

    - `invitee_email: string`

      Email address the share was created for.

    - `resource_id: string`

      Tagged ID of the resource being shared.

    - `resource_type: string`

      The type of resource being shared.

    - `role: string`

      The role that will be granted when the invitee joins the organization.

    - `id: optional string`

      Unique identifier for the activity e.g. 'activity_abcd1234'

    - `created_at: optional string`

      When this activity occurred.

      format: date-time

    - `organization_id: optional string or null`

      Organization ID this activity is associated with

    - `organization_uuid: optional string or null`

      Organization UUID where the activity occurred. Null when the activity is not tied to an organization (for example, login and logout events or calls to the Compliance API).

  - `PendingShareRevoked object`

    A pending share of a project or skill was revoked before the invitee joined the organization.

    - `type: optional "pending_share_revoked"`

      default: pending_share_revoked

    - `actor: APIActor or UserActor or UnauthenticatedUserActor or 9 more`

      - `APIActor object`

        - `type: optional "api_actor"`

          default: api_actor

        - `api_key_id: string`

        - `ip_address: string`

        - `user_agent: string`

      - `UserActor object`

        - `type: optional "user_actor"`

          default: user_actor

        - `email_address: string`

          format: email

        - `ip_address: string`

        - `user_agent: string`

        - `user_id: string`

      - `UnauthenticatedUserActor object`

        - `type: optional "unauthenticated_user_actor"`

          default: unauthenticated_user_actor

        - `ip_address: string`

        - `user_agent: string`

        - `unauthenticated_email_address: optional string or null`

          format: email

      - `AnthropicActor object`

        - `type: optional "anthropic_actor"`

          default: anthropic_actor

        - `email_address: optional string or null`

          format: email

      - `SystemActor object`

        Automated background processing performed by Anthropic systems, acting
        without a user or customer credential.

        - `type: optional "system_actor"`

          default: system_actor

        - `service: optional string or null`

          Name of the automated process that performed the action, when known.

      - `AgentActor object`

        An agent acting under its own identity rather than a user's.

        - `type: optional "agent_actor"`

          default: agent_actor

        - `agent_id: string`

          The agent's ID, such as "cagt_01HX...".

      - `AdminAPIKeyActor object`

        - `type: optional "admin_api_key_actor"`

          default: admin_api_key_actor

        - `admin_api_key_id: string`

        - `ip_address: string`

        - `user_agent: string`

      - `ServiceAccountActor object`

        - `type: optional "service_account_actor"`

          default: service_account_actor

        - `ip_address: string`

        - `service_account_id: string`

        - `user_agent: string`

      - `ScimDirectorySyncActor object`

        - `type: optional "scim_directory_sync_actor"`

          default: scim_directory_sync_actor

        - `directory_id: string`

        - `workos_event_id: string`

        - `idp_connection_type: optional string or null`

      - `FederatedIdentityActor object`

        A federated external workload authenticated via a verified OIDC token.

        Carries the verified issuer, subject, and audience claims from the
        presented JWT.

        - `type: optional "federated_identity_actor"`

          default: federated_identity_actor

        - `issuer: string`

        - `subject: string`

        - `audience: optional array of string`

        - `ip_address: optional string or null`

        - `user_agent: optional string or null`

      - `FederatedActor object`

        An external identity asserted by a trusted provider — a cloud-provider
        gateway or a customer-registered federation issuer — acting without an
        Anthropic-provisioned account or service account.

        - `type: optional "federated_actor"`

          default: federated_actor

        - `provider: Aws or Azure or Gcp or Oidc`

          - `Aws object`

            Asserting party: the AWS account the organization is bound to.

            - `type: optional "aws"`

              default: aws

            - `account_id: string`

            - `signed_principal: string`

              The AWS-signed ARN of the IAM principal that requested the token.

          - `Azure object`

            Asserting party: the Azure subscription the organization is bound to.

            - `type: optional "azure"`

              default: azure

            - `subscription_id: string`

          - `Gcp object`

            Asserting party: the GCP project the organization is bound to.

            - `type: optional "gcp"`

              default: gcp

            - `project_number: string`

          - `Oidc object`

            Asserting party: a customer-registered OIDC federation issuer.

            - `type: optional "oidc"`

              default: oidc

            - `issuer: optional string or null`

              The federation issuer's URL. Null when the presented credential failed verification.

        - `ip_address: optional string or null`

        - `subject: optional string or null`

          The provider's verified identifier for the caller; its form depends on the provider.

        - `user_agent: optional string or null`

      - `AttestedDeviceActor object`

        An attested mobile device authenticated via Apple App Attest.

        - `type: optional "attested_device_actor"`

          default: attested_device_actor

        - `external_client_id: string`

        - `kid_hash: string`

        - `ip_address: optional string or null`

        - `user_agent: optional string or null`

    - `invitee_email: string`

      Email address the share had been created for.

    - `resource_id: string`

      Tagged ID of the resource that was shared.

    - `resource_type: string`

      The type of resource that was shared.

    - `id: optional string`

      Unique identifier for the activity e.g. 'activity_abcd1234'

    - `created_at: optional string`

      When this activity occurred.

      format: date-time

    - `organization_id: optional string or null`

      Organization ID this activity is associated with

    - `organization_uuid: optional string or null`

      Organization UUID where the activity occurred. Null when the activity is not tied to an organization (for example, login and logout events or calls to the Compliance API).

  - `PhoneCodeSent object`

    User requested a phone verification code.

    - `type: optional "phone_code_sent"`

      default: phone_code_sent

    - `actor: APIActor or UserActor or UnauthenticatedUserActor or 9 more`

      - `APIActor object`

        - `type: optional "api_actor"`

          default: api_actor

        - `api_key_id: string`

        - `ip_address: string`

        - `user_agent: string`

      - `UserActor object`

        - `type: optional "user_actor"`

          default: user_actor

        - `email_address: string`

          format: email

        - `ip_address: string`

        - `user_agent: string`

        - `user_id: string`

      - `UnauthenticatedUserActor object`

        - `type: optional "unauthenticated_user_actor"`

          default: unauthenticated_user_actor

        - `ip_address: string`

        - `user_agent: string`

        - `unauthenticated_email_address: optional string or null`

          format: email

      - `AnthropicActor object`

        - `type: optional "anthropic_actor"`

          default: anthropic_actor

        - `email_address: optional string or null`

          format: email

      - `SystemActor object`

        Automated background processing performed by Anthropic systems, acting
        without a user or customer credential.

        - `type: optional "system_actor"`

          default: system_actor

        - `service: optional string or null`

          Name of the automated process that performed the action, when known.

      - `AgentActor object`

        An agent acting under its own identity rather than a user's.

        - `type: optional "agent_actor"`

          default: agent_actor

        - `agent_id: string`

          The agent's ID, such as "cagt_01HX...".

      - `AdminAPIKeyActor object`

        - `type: optional "admin_api_key_actor"`

          default: admin_api_key_actor

        - `admin_api_key_id: string`

        - `ip_address: string`

        - `user_agent: string`

      - `ServiceAccountActor object`

        - `type: optional "service_account_actor"`

          default: service_account_actor

        - `ip_address: string`

        - `service_account_id: string`

        - `user_agent: string`

      - `ScimDirectorySyncActor object`

        - `type: optional "scim_directory_sync_actor"`

          default: scim_directory_sync_actor

        - `directory_id: string`

        - `workos_event_id: string`

        - `idp_connection_type: optional string or null`

      - `FederatedIdentityActor object`

        A federated external workload authenticated via a verified OIDC token.

        Carries the verified issuer, subject, and audience claims from the
        presented JWT.

        - `type: optional "federated_identity_actor"`

          default: federated_identity_actor

        - `issuer: string`

        - `subject: string`

        - `audience: optional array of string`

        - `ip_address: optional string or null`

        - `user_agent: optional string or null`

      - `FederatedActor object`

        An external identity asserted by a trusted provider — a cloud-provider
        gateway or a customer-registered federation issuer — acting without an
        Anthropic-provisioned account or service account.

        - `type: optional "federated_actor"`

          default: federated_actor

        - `provider: Aws or Azure or Gcp or Oidc`

          - `Aws object`

            Asserting party: the AWS account the organization is bound to.

            - `type: optional "aws"`

              default: aws

            - `account_id: string`

            - `signed_principal: string`

              The AWS-signed ARN of the IAM principal that requested the token.

          - `Azure object`

            Asserting party: the Azure subscription the organization is bound to.

            - `type: optional "azure"`

              default: azure

            - `subscription_id: string`

          - `Gcp object`

            Asserting party: the GCP project the organization is bound to.

            - `type: optional "gcp"`

              default: gcp

            - `project_number: string`

          - `Oidc object`

            Asserting party: a customer-registered OIDC federation issuer.

            - `type: optional "oidc"`

              default: oidc

            - `issuer: optional string or null`

              The federation issuer's URL. Null when the presented credential failed verification.

        - `ip_address: optional string or null`

        - `subject: optional string or null`

          The provider's verified identifier for the caller; its form depends on the provider.

        - `user_agent: optional string or null`

      - `AttestedDeviceActor object`

        An attested mobile device authenticated via Apple App Attest.

        - `type: optional "attested_device_actor"`

          default: attested_device_actor

        - `external_client_id: string`

        - `kid_hash: string`

        - `ip_address: optional string or null`

        - `user_agent: optional string or null`

    - `id: optional string`

      Unique identifier for the activity e.g. 'activity_abcd1234'

    - `created_at: optional string`

      When this activity occurred.

      format: date-time

    - `organization_id: optional string or null`

      Organization ID this activity is associated with

    - `organization_uuid: optional string or null`

      Organization UUID where the activity occurred. Null when the activity is not tied to an organization (for example, login and logout events or calls to the Compliance API).

  - `PhoneCodeVerified object`

    User successfully verified their phone code.

    - `type: optional "phone_code_verified"`

      default: phone_code_verified

    - `actor: APIActor or UserActor or UnauthenticatedUserActor or 9 more`

      - `APIActor object`

        - `type: optional "api_actor"`

          default: api_actor

        - `api_key_id: string`

        - `ip_address: string`

        - `user_agent: string`

      - `UserActor object`

        - `type: optional "user_actor"`

          default: user_actor

        - `email_address: string`

          format: email

        - `ip_address: string`

        - `user_agent: string`

        - `user_id: string`

      - `UnauthenticatedUserActor object`

        - `type: optional "unauthenticated_user_actor"`

          default: unauthenticated_user_actor

        - `ip_address: string`

        - `user_agent: string`

        - `unauthenticated_email_address: optional string or null`

          format: email

      - `AnthropicActor object`

        - `type: optional "anthropic_actor"`

          default: anthropic_actor

        - `email_address: optional string or null`

          format: email

      - `SystemActor object`

        Automated background processing performed by Anthropic systems, acting
        without a user or customer credential.

        - `type: optional "system_actor"`

          default: system_actor

        - `service: optional string or null`

          Name of the automated process that performed the action, when known.

      - `AgentActor object`

        An agent acting under its own identity rather than a user's.

        - `type: optional "agent_actor"`

          default: agent_actor

        - `agent_id: string`

          The agent's ID, such as "cagt_01HX...".

      - `AdminAPIKeyActor object`

        - `type: optional "admin_api_key_actor"`

          default: admin_api_key_actor

        - `admin_api_key_id: string`

        - `ip_address: string`

        - `user_agent: string`

      - `ServiceAccountActor object`

        - `type: optional "service_account_actor"`

          default: service_account_actor

        - `ip_address: string`

        - `service_account_id: string`

        - `user_agent: string`

      - `ScimDirectorySyncActor object`

        - `type: optional "scim_directory_sync_actor"`

          default: scim_directory_sync_actor

        - `directory_id: string`

        - `workos_event_id: string`

        - `idp_connection_type: optional string or null`

      - `FederatedIdentityActor object`

        A federated external workload authenticated via a verified OIDC token.

        Carries the verified issuer, subject, and audience claims from the
        presented JWT.

        - `type: optional "federated_identity_actor"`

          default: federated_identity_actor

        - `issuer: string`

        - `subject: string`

        - `audience: optional array of string`

        - `ip_address: optional string or null`

        - `user_agent: optional string or null`

      - `FederatedActor object`

        An external identity asserted by a trusted provider — a cloud-provider
        gateway or a customer-registered federation issuer — acting without an
        Anthropic-provisioned account or service account.

        - `type: optional "federated_actor"`

          default: federated_actor

        - `provider: Aws or Azure or Gcp or Oidc`

          - `Aws object`

            Asserting party: the AWS account the organization is bound to.

            - `type: optional "aws"`

              default: aws

            - `account_id: string`

            - `signed_principal: string`

              The AWS-signed ARN of the IAM principal that requested the token.

          - `Azure object`

            Asserting party: the Azure subscription the organization is bound to.

            - `type: optional "azure"`

              default: azure

            - `subscription_id: string`

          - `Gcp object`

            Asserting party: the GCP project the organization is bound to.

            - `type: optional "gcp"`

              default: gcp

            - `project_number: string`

          - `Oidc object`

            Asserting party: a customer-registered OIDC federation issuer.

            - `type: optional "oidc"`

              default: oidc

            - `issuer: optional string or null`

              The federation issuer's URL. Null when the presented credential failed verification.

        - `ip_address: optional string or null`

        - `subject: optional string or null`

          The provider's verified identifier for the caller; its form depends on the provider.

        - `user_agent: optional string or null`

      - `AttestedDeviceActor object`

        An attested mobile device authenticated via Apple App Attest.

        - `type: optional "attested_device_actor"`

          default: attested_device_actor

        - `external_client_id: string`

        - `kid_hash: string`

        - `ip_address: optional string or null`

        - `user_agent: optional string or null`

    - `id: optional string`

      Unique identifier for the activity e.g. 'activity_abcd1234'

    - `created_at: optional string`

      When this activity occurred.

      format: date-time

    - `organization_id: optional string or null`

      Organization ID this activity is associated with

    - `organization_uuid: optional string or null`

      Organization UUID where the activity occurred. Null when the activity is not tied to an organization (for example, login and logout events or calls to the Compliance API).

  - `PlatformAgentArchived object`

    An agent was archived on the API platform.

    - `type: optional "platform_agent_archived"`

      default: platform_agent_archived

    - `actor: APIActor or UserActor or UnauthenticatedUserActor or 9 more`

      - `APIActor object`

        - `type: optional "api_actor"`

          default: api_actor

        - `api_key_id: string`

        - `ip_address: string`

        - `user_agent: string`

      - `UserActor object`

        - `type: optional "user_actor"`

          default: user_actor

        - `email_address: string`

          format: email

        - `ip_address: string`

        - `user_agent: string`

        - `user_id: string`

      - `UnauthenticatedUserActor object`

        - `type: optional "unauthenticated_user_actor"`

          default: unauthenticated_user_actor

        - `ip_address: string`

        - `user_agent: string`

        - `unauthenticated_email_address: optional string or null`

          format: email

      - `AnthropicActor object`

        - `type: optional "anthropic_actor"`

          default: anthropic_actor

        - `email_address: optional string or null`

          format: email

      - `SystemActor object`

        Automated background processing performed by Anthropic systems, acting
        without a user or customer credential.

        - `type: optional "system_actor"`

          default: system_actor

        - `service: optional string or null`

          Name of the automated process that performed the action, when known.

      - `AgentActor object`

        An agent acting under its own identity rather than a user's.

        - `type: optional "agent_actor"`

          default: agent_actor

        - `agent_id: string`

          The agent's ID, such as "cagt_01HX...".

      - `AdminAPIKeyActor object`

        - `type: optional "admin_api_key_actor"`

          default: admin_api_key_actor

        - `admin_api_key_id: string`

        - `ip_address: string`

        - `user_agent: string`

      - `ServiceAccountActor object`

        - `type: optional "service_account_actor"`

          default: service_account_actor

        - `ip_address: string`

        - `service_account_id: string`

        - `user_agent: string`

      - `ScimDirectorySyncActor object`

        - `type: optional "scim_directory_sync_actor"`

          default: scim_directory_sync_actor

        - `directory_id: string`

        - `workos_event_id: string`

        - `idp_connection_type: optional string or null`

      - `FederatedIdentityActor object`

        A federated external workload authenticated via a verified OIDC token.

        Carries the verified issuer, subject, and audience claims from the
        presented JWT.

        - `type: optional "federated_identity_actor"`

          default: federated_identity_actor

        - `issuer: string`

        - `subject: string`

        - `audience: optional array of string`

        - `ip_address: optional string or null`

        - `user_agent: optional string or null`

      - `FederatedActor object`

        An external identity asserted by a trusted provider — a cloud-provider
        gateway or a customer-registered federation issuer — acting without an
        Anthropic-provisioned account or service account.

        - `type: optional "federated_actor"`

          default: federated_actor

        - `provider: Aws or Azure or Gcp or Oidc`

          - `Aws object`

            Asserting party: the AWS account the organization is bound to.

            - `type: optional "aws"`

              default: aws

            - `account_id: string`

            - `signed_principal: string`

              The AWS-signed ARN of the IAM principal that requested the token.

          - `Azure object`

            Asserting party: the Azure subscription the organization is bound to.

            - `type: optional "azure"`

              default: azure

            - `subscription_id: string`

          - `Gcp object`

            Asserting party: the GCP project the organization is bound to.

            - `type: optional "gcp"`

              default: gcp

            - `project_number: string`

          - `Oidc object`

            Asserting party: a customer-registered OIDC federation issuer.

            - `type: optional "oidc"`

              default: oidc

            - `issuer: optional string or null`

              The federation issuer's URL. Null when the presented credential failed verification.

        - `ip_address: optional string or null`

        - `subject: optional string or null`

          The provider's verified identifier for the caller; its form depends on the provider.

        - `user_agent: optional string or null`

      - `AttestedDeviceActor object`

        An attested mobile device authenticated via Apple App Attest.

        - `type: optional "attested_device_actor"`

          default: attested_device_actor

        - `external_client_id: string`

        - `kid_hash: string`

        - `ip_address: optional string or null`

        - `user_agent: optional string or null`

    - `agent_id: string`

      The agent that was archived, e.g. "agent_01HX...".

    - `id: optional string`

      Unique identifier for the activity e.g. 'activity_abcd1234'

    - `created_at: optional string`

      When this activity occurred.

      format: date-time

    - `organization_id: optional string or null`

      Organization ID this activity is associated with

    - `organization_uuid: optional string or null`

      Organization UUID where the activity occurred. Null when the activity is not tied to an organization (for example, login and logout events or calls to the Compliance API).

    - `workspace_id: optional string or null`

      Tagged workspace ID, e.g. "wrkspc_01HX...". Optional because org-scoped credentials may not resolve a workspace at request time.

  - `PlatformAgentCreated object`

    An agent was created on the API platform.

    - `type: optional "platform_agent_created"`

      default: platform_agent_created

    - `actor: APIActor or UserActor or UnauthenticatedUserActor or 9 more`

      - `APIActor object`

        - `type: optional "api_actor"`

          default: api_actor

        - `api_key_id: string`

        - `ip_address: string`

        - `user_agent: string`

      - `UserActor object`

        - `type: optional "user_actor"`

          default: user_actor

        - `email_address: string`

          format: email

        - `ip_address: string`

        - `user_agent: string`

        - `user_id: string`

      - `UnauthenticatedUserActor object`

        - `type: optional "unauthenticated_user_actor"`

          default: unauthenticated_user_actor

        - `ip_address: string`

        - `user_agent: string`

        - `unauthenticated_email_address: optional string or null`

          format: email

      - `AnthropicActor object`

        - `type: optional "anthropic_actor"`

          default: anthropic_actor

        - `email_address: optional string or null`

          format: email

      - `SystemActor object`

        Automated background processing performed by Anthropic systems, acting
        without a user or customer credential.

        - `type: optional "system_actor"`

          default: system_actor

        - `service: optional string or null`

          Name of the automated process that performed the action, when known.

      - `AgentActor object`

        An agent acting under its own identity rather than a user's.

        - `type: optional "agent_actor"`

          default: agent_actor

        - `agent_id: string`

          The agent's ID, such as "cagt_01HX...".

      - `AdminAPIKeyActor object`

        - `type: optional "admin_api_key_actor"`

          default: admin_api_key_actor

        - `admin_api_key_id: string`

        - `ip_address: string`

        - `user_agent: string`

      - `ServiceAccountActor object`

        - `type: optional "service_account_actor"`

          default: service_account_actor

        - `ip_address: string`

        - `service_account_id: string`

        - `user_agent: string`

      - `ScimDirectorySyncActor object`

        - `type: optional "scim_directory_sync_actor"`

          default: scim_directory_sync_actor

        - `directory_id: string`

        - `workos_event_id: string`

        - `idp_connection_type: optional string or null`

      - `FederatedIdentityActor object`

        A federated external workload authenticated via a verified OIDC token.

        Carries the verified issuer, subject, and audience claims from the
        presented JWT.

        - `type: optional "federated_identity_actor"`

          default: federated_identity_actor

        - `issuer: string`

        - `subject: string`

        - `audience: optional array of string`

        - `ip_address: optional string or null`

        - `user_agent: optional string or null`

      - `FederatedActor object`

        An external identity asserted by a trusted provider — a cloud-provider
        gateway or a customer-registered federation issuer — acting without an
        Anthropic-provisioned account or service account.

        - `type: optional "federated_actor"`

          default: federated_actor

        - `provider: Aws or Azure or Gcp or Oidc`

          - `Aws object`

            Asserting party: the AWS account the organization is bound to.

            - `type: optional "aws"`

              default: aws

            - `account_id: string`

            - `signed_principal: string`

              The AWS-signed ARN of the IAM principal that requested the token.

          - `Azure object`

            Asserting party: the Azure subscription the organization is bound to.

            - `type: optional "azure"`

              default: azure

            - `subscription_id: string`

          - `Gcp object`

            Asserting party: the GCP project the organization is bound to.

            - `type: optional "gcp"`

              default: gcp

            - `project_number: string`

          - `Oidc object`

            Asserting party: a customer-registered OIDC federation issuer.

            - `type: optional "oidc"`

              default: oidc

            - `issuer: optional string or null`

              The federation issuer's URL. Null when the presented credential failed verification.

        - `ip_address: optional string or null`

        - `subject: optional string or null`

          The provider's verified identifier for the caller; its form depends on the provider.

        - `user_agent: optional string or null`

      - `AttestedDeviceActor object`

        An attested mobile device authenticated via Apple App Attest.

        - `type: optional "attested_device_actor"`

          default: attested_device_actor

        - `external_client_id: string`

        - `kid_hash: string`

        - `ip_address: optional string or null`

        - `user_agent: optional string or null`

    - `agent_id: string`

      The agent that was created, e.g. "agent_01HX...".

    - `id: optional string`

      Unique identifier for the activity e.g. 'activity_abcd1234'

    - `created_at: optional string`

      When this activity occurred.

      format: date-time

    - `organization_id: optional string or null`

      Organization ID this activity is associated with

    - `organization_uuid: optional string or null`

      Organization UUID where the activity occurred. Null when the activity is not tied to an organization (for example, login and logout events or calls to the Compliance API).

    - `workspace_id: optional string or null`

      Tagged workspace ID, e.g. "wrkspc_01HX...". Optional because org-scoped credentials may not resolve a workspace at request time.

  - `PlatformAgentDeleted object`

    An agent was deleted from the API platform.

    - `type: optional "platform_agent_deleted"`

      default: platform_agent_deleted

    - `actor: APIActor or UserActor or UnauthenticatedUserActor or 9 more`

      - `APIActor object`

        - `type: optional "api_actor"`

          default: api_actor

        - `api_key_id: string`

        - `ip_address: string`

        - `user_agent: string`

      - `UserActor object`

        - `type: optional "user_actor"`

          default: user_actor

        - `email_address: string`

          format: email

        - `ip_address: string`

        - `user_agent: string`

        - `user_id: string`

      - `UnauthenticatedUserActor object`

        - `type: optional "unauthenticated_user_actor"`

          default: unauthenticated_user_actor

        - `ip_address: string`

        - `user_agent: string`

        - `unauthenticated_email_address: optional string or null`

          format: email

      - `AnthropicActor object`

        - `type: optional "anthropic_actor"`

          default: anthropic_actor

        - `email_address: optional string or null`

          format: email

      - `SystemActor object`

        Automated background processing performed by Anthropic systems, acting
        without a user or customer credential.

        - `type: optional "system_actor"`

          default: system_actor

        - `service: optional string or null`

          Name of the automated process that performed the action, when known.

      - `AgentActor object`

        An agent acting under its own identity rather than a user's.

        - `type: optional "agent_actor"`

          default: agent_actor

        - `agent_id: string`

          The agent's ID, such as "cagt_01HX...".

      - `AdminAPIKeyActor object`

        - `type: optional "admin_api_key_actor"`

          default: admin_api_key_actor

        - `admin_api_key_id: string`

        - `ip_address: string`

        - `user_agent: string`

      - `ServiceAccountActor object`

        - `type: optional "service_account_actor"`

          default: service_account_actor

        - `ip_address: string`

        - `service_account_id: string`

        - `user_agent: string`

      - `ScimDirectorySyncActor object`

        - `type: optional "scim_directory_sync_actor"`

          default: scim_directory_sync_actor

        - `directory_id: string`

        - `workos_event_id: string`

        - `idp_connection_type: optional string or null`

      - `FederatedIdentityActor object`

        A federated external workload authenticated via a verified OIDC token.

        Carries the verified issuer, subject, and audience claims from the
        presented JWT.

        - `type: optional "federated_identity_actor"`

          default: federated_identity_actor

        - `issuer: string`

        - `subject: string`

        - `audience: optional array of string`

        - `ip_address: optional string or null`

        - `user_agent: optional string or null`

      - `FederatedActor object`

        An external identity asserted by a trusted provider — a cloud-provider
        gateway or a customer-registered federation issuer — acting without an
        Anthropic-provisioned account or service account.

        - `type: optional "federated_actor"`

          default: federated_actor

        - `provider: Aws or Azure or Gcp or Oidc`

          - `Aws object`

            Asserting party: the AWS account the organization is bound to.

            - `type: optional "aws"`

              default: aws

            - `account_id: string`

            - `signed_principal: string`

              The AWS-signed ARN of the IAM principal that requested the token.

          - `Azure object`

            Asserting party: the Azure subscription the organization is bound to.

            - `type: optional "azure"`

              default: azure

            - `subscription_id: string`

          - `Gcp object`

            Asserting party: the GCP project the organization is bound to.

            - `type: optional "gcp"`

              default: gcp

            - `project_number: string`

          - `Oidc object`

            Asserting party: a customer-registered OIDC federation issuer.

            - `type: optional "oidc"`

              default: oidc

            - `issuer: optional string or null`

              The federation issuer's URL. Null when the presented credential failed verification.

        - `ip_address: optional string or null`

        - `subject: optional string or null`

          The provider's verified identifier for the caller; its form depends on the provider.

        - `user_agent: optional string or null`

      - `AttestedDeviceActor object`

        An attested mobile device authenticated via Apple App Attest.

        - `type: optional "attested_device_actor"`

          default: attested_device_actor

        - `external_client_id: string`

        - `kid_hash: string`

        - `ip_address: optional string or null`

        - `user_agent: optional string or null`

    - `agent_id: string`

      The agent that was deleted, e.g. "agent_01HX...".

    - `id: optional string`

      Unique identifier for the activity e.g. 'activity_abcd1234'

    - `created_at: optional string`

      When this activity occurred.

      format: date-time

    - `organization_id: optional string or null`

      Organization ID this activity is associated with

    - `organization_uuid: optional string or null`

      Organization UUID where the activity occurred. Null when the activity is not tied to an organization (for example, login and logout events or calls to the Compliance API).

    - `workspace_id: optional string or null`

      Tagged workspace ID, e.g. "wrkspc_01HX...". Optional because org-scoped credentials may not resolve a workspace at request time.

  - `PlatformAgentDeploymentArchived object`

    An agent deployment was archived on the API platform.

    - `type: optional "platform_agent_deployment_archived"`

      default: platform_agent_deployment_archived

    - `actor: APIActor or UserActor or UnauthenticatedUserActor or 9 more`

      - `APIActor object`

        - `type: optional "api_actor"`

          default: api_actor

        - `api_key_id: string`

        - `ip_address: string`

        - `user_agent: string`

      - `UserActor object`

        - `type: optional "user_actor"`

          default: user_actor

        - `email_address: string`

          format: email

        - `ip_address: string`

        - `user_agent: string`

        - `user_id: string`

      - `UnauthenticatedUserActor object`

        - `type: optional "unauthenticated_user_actor"`

          default: unauthenticated_user_actor

        - `ip_address: string`

        - `user_agent: string`

        - `unauthenticated_email_address: optional string or null`

          format: email

      - `AnthropicActor object`

        - `type: optional "anthropic_actor"`

          default: anthropic_actor

        - `email_address: optional string or null`

          format: email

      - `SystemActor object`

        Automated background processing performed by Anthropic systems, acting
        without a user or customer credential.

        - `type: optional "system_actor"`

          default: system_actor

        - `service: optional string or null`

          Name of the automated process that performed the action, when known.

      - `AgentActor object`

        An agent acting under its own identity rather than a user's.

        - `type: optional "agent_actor"`

          default: agent_actor

        - `agent_id: string`

          The agent's ID, such as "cagt_01HX...".

      - `AdminAPIKeyActor object`

        - `type: optional "admin_api_key_actor"`

          default: admin_api_key_actor

        - `admin_api_key_id: string`

        - `ip_address: string`

        - `user_agent: string`

      - `ServiceAccountActor object`

        - `type: optional "service_account_actor"`

          default: service_account_actor

        - `ip_address: string`

        - `service_account_id: string`

        - `user_agent: string`

      - `ScimDirectorySyncActor object`

        - `type: optional "scim_directory_sync_actor"`

          default: scim_directory_sync_actor

        - `directory_id: string`

        - `workos_event_id: string`

        - `idp_connection_type: optional string or null`

      - `FederatedIdentityActor object`

        A federated external workload authenticated via a verified OIDC token.

        Carries the verified issuer, subject, and audience claims from the
        presented JWT.

        - `type: optional "federated_identity_actor"`

          default: federated_identity_actor

        - `issuer: string`

        - `subject: string`

        - `audience: optional array of string`

        - `ip_address: optional string or null`

        - `user_agent: optional string or null`

      - `FederatedActor object`

        An external identity asserted by a trusted provider — a cloud-provider
        gateway or a customer-registered federation issuer — acting without an
        Anthropic-provisioned account or service account.

        - `type: optional "federated_actor"`

          default: federated_actor

        - `provider: Aws or Azure or Gcp or Oidc`

          - `Aws object`

            Asserting party: the AWS account the organization is bound to.

            - `type: optional "aws"`

              default: aws

            - `account_id: string`

            - `signed_principal: string`

              The AWS-signed ARN of the IAM principal that requested the token.

          - `Azure object`

            Asserting party: the Azure subscription the organization is bound to.

            - `type: optional "azure"`

              default: azure

            - `subscription_id: string`

          - `Gcp object`

            Asserting party: the GCP project the organization is bound to.

            - `type: optional "gcp"`

              default: gcp

            - `project_number: string`

          - `Oidc object`

            Asserting party: a customer-registered OIDC federation issuer.

            - `type: optional "oidc"`

              default: oidc

            - `issuer: optional string or null`

              The federation issuer's URL. Null when the presented credential failed verification.

        - `ip_address: optional string or null`

        - `subject: optional string or null`

          The provider's verified identifier for the caller; its form depends on the provider.

        - `user_agent: optional string or null`

      - `AttestedDeviceActor object`

        An attested mobile device authenticated via Apple App Attest.

        - `type: optional "attested_device_actor"`

          default: attested_device_actor

        - `external_client_id: string`

        - `kid_hash: string`

        - `ip_address: optional string or null`

        - `user_agent: optional string or null`

    - `deployment_id: string`

      The agent deployment that was archived, e.g. "depl_01HX...".

    - `id: optional string`

      Unique identifier for the activity e.g. 'activity_abcd1234'

    - `created_at: optional string`

      When this activity occurred.

      format: date-time

    - `organization_id: optional string or null`

      Organization ID this activity is associated with

    - `organization_uuid: optional string or null`

      Organization UUID where the activity occurred. Null when the activity is not tied to an organization (for example, login and logout events or calls to the Compliance API).

    - `workspace_id: optional string or null`

      Tagged workspace ID, e.g. "wrkspc_01HX...". Optional because org-scoped credentials may not resolve a workspace at request time.

  - `PlatformAgentDeploymentCreated object`

    An agent deployment was created on the API platform.

    - `type: optional "platform_agent_deployment_created"`

      default: platform_agent_deployment_created

    - `actor: APIActor or UserActor or UnauthenticatedUserActor or 9 more`

      - `APIActor object`

        - `type: optional "api_actor"`

          default: api_actor

        - `api_key_id: string`

        - `ip_address: string`

        - `user_agent: string`

      - `UserActor object`

        - `type: optional "user_actor"`

          default: user_actor

        - `email_address: string`

          format: email

        - `ip_address: string`

        - `user_agent: string`

        - `user_id: string`

      - `UnauthenticatedUserActor object`

        - `type: optional "unauthenticated_user_actor"`

          default: unauthenticated_user_actor

        - `ip_address: string`

        - `user_agent: string`

        - `unauthenticated_email_address: optional string or null`

          format: email

      - `AnthropicActor object`

        - `type: optional "anthropic_actor"`

          default: anthropic_actor

        - `email_address: optional string or null`

          format: email

      - `SystemActor object`

        Automated background processing performed by Anthropic systems, acting
        without a user or customer credential.

        - `type: optional "system_actor"`

          default: system_actor

        - `service: optional string or null`

          Name of the automated process that performed the action, when known.

      - `AgentActor object`

        An agent acting under its own identity rather than a user's.

        - `type: optional "agent_actor"`

          default: agent_actor

        - `agent_id: string`

          The agent's ID, such as "cagt_01HX...".

      - `AdminAPIKeyActor object`

        - `type: optional "admin_api_key_actor"`

          default: admin_api_key_actor

        - `admin_api_key_id: string`

        - `ip_address: string`

        - `user_agent: string`

      - `ServiceAccountActor object`

        - `type: optional "service_account_actor"`

          default: service_account_actor

        - `ip_address: string`

        - `service_account_id: string`

        - `user_agent: string`

      - `ScimDirectorySyncActor object`

        - `type: optional "scim_directory_sync_actor"`

          default: scim_directory_sync_actor

        - `directory_id: string`

        - `workos_event_id: string`

        - `idp_connection_type: optional string or null`

      - `FederatedIdentityActor object`

        A federated external workload authenticated via a verified OIDC token.

        Carries the verified issuer, subject, and audience claims from the
        presented JWT.

        - `type: optional "federated_identity_actor"`

          default: federated_identity_actor

        - `issuer: string`

        - `subject: string`

        - `audience: optional array of string`

        - `ip_address: optional string or null`

        - `user_agent: optional string or null`

      - `FederatedActor object`

        An external identity asserted by a trusted provider — a cloud-provider
        gateway or a customer-registered federation issuer — acting without an
        Anthropic-provisioned account or service account.

        - `type: optional "federated_actor"`

          default: federated_actor

        - `provider: Aws or Azure or Gcp or Oidc`

          - `Aws object`

            Asserting party: the AWS account the organization is bound to.

            - `type: optional "aws"`

              default: aws

            - `account_id: string`

            - `signed_principal: string`

              The AWS-signed ARN of the IAM principal that requested the token.

          - `Azure object`

            Asserting party: the Azure subscription the organization is bound to.

            - `type: optional "azure"`

              default: azure

            - `subscription_id: string`

          - `Gcp object`

            Asserting party: the GCP project the organization is bound to.

            - `type: optional "gcp"`

              default: gcp

            - `project_number: string`

          - `Oidc object`

            Asserting party: a customer-registered OIDC federation issuer.

            - `type: optional "oidc"`

              default: oidc

            - `issuer: optional string or null`

              The federation issuer's URL. Null when the presented credential failed verification.

        - `ip_address: optional string or null`

        - `subject: optional string or null`

          The provider's verified identifier for the caller; its form depends on the provider.

        - `user_agent: optional string or null`

      - `AttestedDeviceActor object`

        An attested mobile device authenticated via Apple App Attest.

        - `type: optional "attested_device_actor"`

          default: attested_device_actor

        - `external_client_id: string`

        - `kid_hash: string`

        - `ip_address: optional string or null`

        - `user_agent: optional string or null`

    - `deployment_id: string`

      The agent deployment that was created, e.g. "depl_01HX...".

    - `id: optional string`

      Unique identifier for the activity e.g. 'activity_abcd1234'

    - `created_at: optional string`

      When this activity occurred.

      format: date-time

    - `organization_id: optional string or null`

      Organization ID this activity is associated with

    - `organization_uuid: optional string or null`

      Organization UUID where the activity occurred. Null when the activity is not tied to an organization (for example, login and logout events or calls to the Compliance API).

    - `workspace_id: optional string or null`

      Tagged workspace ID, e.g. "wrkspc_01HX...". Optional because org-scoped credentials may not resolve a workspace at request time.

  - `PlatformAgentDeploymentDeleted object`

    An agent deployment was deleted from the API platform.

    - `type: optional "platform_agent_deployment_deleted"`

      default: platform_agent_deployment_deleted

    - `actor: APIActor or UserActor or UnauthenticatedUserActor or 9 more`

      - `APIActor object`

        - `type: optional "api_actor"`

          default: api_actor

        - `api_key_id: string`

        - `ip_address: string`

        - `user_agent: string`

      - `UserActor object`

        - `type: optional "user_actor"`

          default: user_actor

        - `email_address: string`

          format: email

        - `ip_address: string`

        - `user_agent: string`

        - `user_id: string`

      - `UnauthenticatedUserActor object`

        - `type: optional "unauthenticated_user_actor"`

          default: unauthenticated_user_actor

        - `ip_address: string`

        - `user_agent: string`

        - `unauthenticated_email_address: optional string or null`

          format: email

      - `AnthropicActor object`

        - `type: optional "anthropic_actor"`

          default: anthropic_actor

        - `email_address: optional string or null`

          format: email

      - `SystemActor object`

        Automated background processing performed by Anthropic systems, acting
        without a user or customer credential.

        - `type: optional "system_actor"`

          default: system_actor

        - `service: optional string or null`

          Name of the automated process that performed the action, when known.

      - `AgentActor object`

        An agent acting under its own identity rather than a user's.

        - `type: optional "agent_actor"`

          default: agent_actor

        - `agent_id: string`

          The agent's ID, such as "cagt_01HX...".

      - `AdminAPIKeyActor object`

        - `type: optional "admin_api_key_actor"`

          default: admin_api_key_actor

        - `admin_api_key_id: string`

        - `ip_address: string`

        - `user_agent: string`

      - `ServiceAccountActor object`

        - `type: optional "service_account_actor"`

          default: service_account_actor

        - `ip_address: string`

        - `service_account_id: string`

        - `user_agent: string`

      - `ScimDirectorySyncActor object`

        - `type: optional "scim_directory_sync_actor"`

          default: scim_directory_sync_actor

        - `directory_id: string`

        - `workos_event_id: string`

        - `idp_connection_type: optional string or null`

      - `FederatedIdentityActor object`

        A federated external workload authenticated via a verified OIDC token.

        Carries the verified issuer, subject, and audience claims from the
        presented JWT.

        - `type: optional "federated_identity_actor"`

          default: federated_identity_actor

        - `issuer: string`

        - `subject: string`

        - `audience: optional array of string`

        - `ip_address: optional string or null`

        - `user_agent: optional string or null`

      - `FederatedActor object`

        An external identity asserted by a trusted provider — a cloud-provider
        gateway or a customer-registered federation issuer — acting without an
        Anthropic-provisioned account or service account.

        - `type: optional "federated_actor"`

          default: federated_actor

        - `provider: Aws or Azure or Gcp or Oidc`

          - `Aws object`

            Asserting party: the AWS account the organization is bound to.

            - `type: optional "aws"`

              default: aws

            - `account_id: string`

            - `signed_principal: string`

              The AWS-signed ARN of the IAM principal that requested the token.

          - `Azure object`

            Asserting party: the Azure subscription the organization is bound to.

            - `type: optional "azure"`

              default: azure

            - `subscription_id: string`

          - `Gcp object`

            Asserting party: the GCP project the organization is bound to.

            - `type: optional "gcp"`

              default: gcp

            - `project_number: string`

          - `Oidc object`

            Asserting party: a customer-registered OIDC federation issuer.

            - `type: optional "oidc"`

              default: oidc

            - `issuer: optional string or null`

              The federation issuer's URL. Null when the presented credential failed verification.

        - `ip_address: optional string or null`

        - `subject: optional string or null`

          The provider's verified identifier for the caller; its form depends on the provider.

        - `user_agent: optional string or null`

      - `AttestedDeviceActor object`

        An attested mobile device authenticated via Apple App Attest.

        - `type: optional "attested_device_actor"`

          default: attested_device_actor

        - `external_client_id: string`

        - `kid_hash: string`

        - `ip_address: optional string or null`

        - `user_agent: optional string or null`

    - `deployment_id: string`

      The agent deployment that was deleted, e.g. "depl_01HX...".

    - `id: optional string`

      Unique identifier for the activity e.g. 'activity_abcd1234'

    - `created_at: optional string`

      When this activity occurred.

      format: date-time

    - `organization_id: optional string or null`

      Organization ID this activity is associated with

    - `organization_uuid: optional string or null`

      Organization UUID where the activity occurred. Null when the activity is not tied to an organization (for example, login and logout events or calls to the Compliance API).

    - `workspace_id: optional string or null`

      Tagged workspace ID, e.g. "wrkspc_01HX...". Optional because org-scoped credentials may not resolve a workspace at request time.

  - `PlatformAgentDeploymentPaused object`

    An agent deployment was paused on the API platform.

    - `type: optional "platform_agent_deployment_paused"`

      default: platform_agent_deployment_paused

    - `actor: APIActor or UserActor or UnauthenticatedUserActor or 9 more`

      - `APIActor object`

        - `type: optional "api_actor"`

          default: api_actor

        - `api_key_id: string`

        - `ip_address: string`

        - `user_agent: string`

      - `UserActor object`

        - `type: optional "user_actor"`

          default: user_actor

        - `email_address: string`

          format: email

        - `ip_address: string`

        - `user_agent: string`

        - `user_id: string`

      - `UnauthenticatedUserActor object`

        - `type: optional "unauthenticated_user_actor"`

          default: unauthenticated_user_actor

        - `ip_address: string`

        - `user_agent: string`

        - `unauthenticated_email_address: optional string or null`

          format: email

      - `AnthropicActor object`

        - `type: optional "anthropic_actor"`

          default: anthropic_actor

        - `email_address: optional string or null`

          format: email

      - `SystemActor object`

        Automated background processing performed by Anthropic systems, acting
        without a user or customer credential.

        - `type: optional "system_actor"`

          default: system_actor

        - `service: optional string or null`

          Name of the automated process that performed the action, when known.

      - `AgentActor object`

        An agent acting under its own identity rather than a user's.

        - `type: optional "agent_actor"`

          default: agent_actor

        - `agent_id: string`

          The agent's ID, such as "cagt_01HX...".

      - `AdminAPIKeyActor object`

        - `type: optional "admin_api_key_actor"`

          default: admin_api_key_actor

        - `admin_api_key_id: string`

        - `ip_address: string`

        - `user_agent: string`

      - `ServiceAccountActor object`

        - `type: optional "service_account_actor"`

          default: service_account_actor

        - `ip_address: string`

        - `service_account_id: string`

        - `user_agent: string`

      - `ScimDirectorySyncActor object`

        - `type: optional "scim_directory_sync_actor"`

          default: scim_directory_sync_actor

        - `directory_id: string`

        - `workos_event_id: string`

        - `idp_connection_type: optional string or null`

      - `FederatedIdentityActor object`

        A federated external workload authenticated via a verified OIDC token.

        Carries the verified issuer, subject, and audience claims from the
        presented JWT.

        - `type: optional "federated_identity_actor"`

          default: federated_identity_actor

        - `issuer: string`

        - `subject: string`

        - `audience: optional array of string`

        - `ip_address: optional string or null`

        - `user_agent: optional string or null`

      - `FederatedActor object`

        An external identity asserted by a trusted provider — a cloud-provider
        gateway or a customer-registered federation issuer — acting without an
        Anthropic-provisioned account or service account.

        - `type: optional "federated_actor"`

          default: federated_actor

        - `provider: Aws or Azure or Gcp or Oidc`

          - `Aws object`

            Asserting party: the AWS account the organization is bound to.

            - `type: optional "aws"`

              default: aws

            - `account_id: string`

            - `signed_principal: string`

              The AWS-signed ARN of the IAM principal that requested the token.

          - `Azure object`

            Asserting party: the Azure subscription the organization is bound to.

            - `type: optional "azure"`

              default: azure

            - `subscription_id: string`

          - `Gcp object`

            Asserting party: the GCP project the organization is bound to.

            - `type: optional "gcp"`

              default: gcp

            - `project_number: string`

          - `Oidc object`

            Asserting party: a customer-registered OIDC federation issuer.

            - `type: optional "oidc"`

              default: oidc

            - `issuer: optional string or null`

              The federation issuer's URL. Null when the presented credential failed verification.

        - `ip_address: optional string or null`

        - `subject: optional string or null`

          The provider's verified identifier for the caller; its form depends on the provider.

        - `user_agent: optional string or null`

      - `AttestedDeviceActor object`

        An attested mobile device authenticated via Apple App Attest.

        - `type: optional "attested_device_actor"`

          default: attested_device_actor

        - `external_client_id: string`

        - `kid_hash: string`

        - `ip_address: optional string or null`

        - `user_agent: optional string or null`

    - `deployment_id: string`

      The agent deployment that was paused, e.g. "depl_01HX...".

    - `id: optional string`

      Unique identifier for the activity e.g. 'activity_abcd1234'

    - `created_at: optional string`

      When this activity occurred.

      format: date-time

    - `organization_id: optional string or null`

      Organization ID this activity is associated with

    - `organization_uuid: optional string or null`

      Organization UUID where the activity occurred. Null when the activity is not tied to an organization (for example, login and logout events or calls to the Compliance API).

    - `workspace_id: optional string or null`

      Tagged workspace ID, e.g. "wrkspc_01HX...". Optional because org-scoped credentials may not resolve a workspace at request time.

  - `PlatformAgentDeploymentRunTriggered object`

    An agent deployment was run on demand on the API platform.

    - `type: optional "platform_agent_deployment_run_triggered"`

      default: platform_agent_deployment_run_triggered

    - `actor: APIActor or UserActor or UnauthenticatedUserActor or 9 more`

      - `APIActor object`

        - `type: optional "api_actor"`

          default: api_actor

        - `api_key_id: string`

        - `ip_address: string`

        - `user_agent: string`

      - `UserActor object`

        - `type: optional "user_actor"`

          default: user_actor

        - `email_address: string`

          format: email

        - `ip_address: string`

        - `user_agent: string`

        - `user_id: string`

      - `UnauthenticatedUserActor object`

        - `type: optional "unauthenticated_user_actor"`

          default: unauthenticated_user_actor

        - `ip_address: string`

        - `user_agent: string`

        - `unauthenticated_email_address: optional string or null`

          format: email

      - `AnthropicActor object`

        - `type: optional "anthropic_actor"`

          default: anthropic_actor

        - `email_address: optional string or null`

          format: email

      - `SystemActor object`

        Automated background processing performed by Anthropic systems, acting
        without a user or customer credential.

        - `type: optional "system_actor"`

          default: system_actor

        - `service: optional string or null`

          Name of the automated process that performed the action, when known.

      - `AgentActor object`

        An agent acting under its own identity rather than a user's.

        - `type: optional "agent_actor"`

          default: agent_actor

        - `agent_id: string`

          The agent's ID, such as "cagt_01HX...".

      - `AdminAPIKeyActor object`

        - `type: optional "admin_api_key_actor"`

          default: admin_api_key_actor

        - `admin_api_key_id: string`

        - `ip_address: string`

        - `user_agent: string`

      - `ServiceAccountActor object`

        - `type: optional "service_account_actor"`

          default: service_account_actor

        - `ip_address: string`

        - `service_account_id: string`

        - `user_agent: string`

      - `ScimDirectorySyncActor object`

        - `type: optional "scim_directory_sync_actor"`

          default: scim_directory_sync_actor

        - `directory_id: string`

        - `workos_event_id: string`

        - `idp_connection_type: optional string or null`

      - `FederatedIdentityActor object`

        A federated external workload authenticated via a verified OIDC token.

        Carries the verified issuer, subject, and audience claims from the
        presented JWT.

        - `type: optional "federated_identity_actor"`

          default: federated_identity_actor

        - `issuer: string`

        - `subject: string`

        - `audience: optional array of string`

        - `ip_address: optional string or null`

        - `user_agent: optional string or null`

      - `FederatedActor object`

        An external identity asserted by a trusted provider — a cloud-provider
        gateway or a customer-registered federation issuer — acting without an
        Anthropic-provisioned account or service account.

        - `type: optional "federated_actor"`

          default: federated_actor

        - `provider: Aws or Azure or Gcp or Oidc`

          - `Aws object`

            Asserting party: the AWS account the organization is bound to.

            - `type: optional "aws"`

              default: aws

            - `account_id: string`

            - `signed_principal: string`

              The AWS-signed ARN of the IAM principal that requested the token.

          - `Azure object`

            Asserting party: the Azure subscription the organization is bound to.

            - `type: optional "azure"`

              default: azure

            - `subscription_id: string`

          - `Gcp object`

            Asserting party: the GCP project the organization is bound to.

            - `type: optional "gcp"`

              default: gcp

            - `project_number: string`

          - `Oidc object`

            Asserting party: a customer-registered OIDC federation issuer.

            - `type: optional "oidc"`

              default: oidc

            - `issuer: optional string or null`

              The federation issuer's URL. Null when the presented credential failed verification.

        - `ip_address: optional string or null`

        - `subject: optional string or null`

          The provider's verified identifier for the caller; its form depends on the provider.

        - `user_agent: optional string or null`

      - `AttestedDeviceActor object`

        An attested mobile device authenticated via Apple App Attest.

        - `type: optional "attested_device_actor"`

          default: attested_device_actor

        - `external_client_id: string`

        - `kid_hash: string`

        - `ip_address: optional string or null`

        - `user_agent: optional string or null`

    - `deployment_id: string`

      The agent deployment that was run, e.g. "depl_01HX...".

    - `id: optional string`

      Unique identifier for the activity e.g. 'activity_abcd1234'

    - `created_at: optional string`

      When this activity occurred.

      format: date-time

    - `organization_id: optional string or null`

      Organization ID this activity is associated with

    - `organization_uuid: optional string or null`

      Organization UUID where the activity occurred. Null when the activity is not tied to an organization (for example, login and logout events or calls to the Compliance API).

    - `workspace_id: optional string or null`

      Tagged workspace ID, e.g. "wrkspc_01HX...". Optional because org-scoped credentials may not resolve a workspace at request time.

  - `PlatformAgentDeploymentUnpaused object`

    An agent deployment was resumed on the API platform.

    - `type: optional "platform_agent_deployment_unpaused"`

      default: platform_agent_deployment_unpaused

    - `actor: APIActor or UserActor or UnauthenticatedUserActor or 9 more`

      - `APIActor object`

        - `type: optional "api_actor"`

          default: api_actor

        - `api_key_id: string`

        - `ip_address: string`

        - `user_agent: string`

      - `UserActor object`

        - `type: optional "user_actor"`

          default: user_actor

        - `email_address: string`

          format: email

        - `ip_address: string`

        - `user_agent: string`

        - `user_id: string`

      - `UnauthenticatedUserActor object`

        - `type: optional "unauthenticated_user_actor"`

          default: unauthenticated_user_actor

        - `ip_address: string`

        - `user_agent: string`

        - `unauthenticated_email_address: optional string or null`

          format: email

      - `AnthropicActor object`

        - `type: optional "anthropic_actor"`

          default: anthropic_actor

        - `email_address: optional string or null`

          format: email

      - `SystemActor object`

        Automated background processing performed by Anthropic systems, acting
        without a user or customer credential.

        - `type: optional "system_actor"`

          default: system_actor

        - `service: optional string or null`

          Name of the automated process that performed the action, when known.

      - `AgentActor object`

        An agent acting under its own identity rather than a user's.

        - `type: optional "agent_actor"`

          default: agent_actor

        - `agent_id: string`

          The agent's ID, such as "cagt_01HX...".

      - `AdminAPIKeyActor object`

        - `type: optional "admin_api_key_actor"`

          default: admin_api_key_actor

        - `admin_api_key_id: string`

        - `ip_address: string`

        - `user_agent: string`

      - `ServiceAccountActor object`

        - `type: optional "service_account_actor"`

          default: service_account_actor

        - `ip_address: string`

        - `service_account_id: string`

        - `user_agent: string`

      - `ScimDirectorySyncActor object`

        - `type: optional "scim_directory_sync_actor"`

          default: scim_directory_sync_actor

        - `directory_id: string`

        - `workos_event_id: string`

        - `idp_connection_type: optional string or null`

      - `FederatedIdentityActor object`

        A federated external workload authenticated via a verified OIDC token.

        Carries the verified issuer, subject, and audience claims from the
        presented JWT.

        - `type: optional "federated_identity_actor"`

          default: federated_identity_actor

        - `issuer: string`

        - `subject: string`

        - `audience: optional array of string`

        - `ip_address: optional string or null`

        - `user_agent: optional string or null`

      - `FederatedActor object`

        An external identity asserted by a trusted provider — a cloud-provider
        gateway or a customer-registered federation issuer — acting without an
        Anthropic-provisioned account or service account.

        - `type: optional "federated_actor"`

          default: federated_actor

        - `provider: Aws or Azure or Gcp or Oidc`

          - `Aws object`

            Asserting party: the AWS account the organization is bound to.

            - `type: optional "aws"`

              default: aws

            - `account_id: string`

            - `signed_principal: string`

              The AWS-signed ARN of the IAM principal that requested the token.

          - `Azure object`

            Asserting party: the Azure subscription the organization is bound to.

            - `type: optional "azure"`

              default: azure

            - `subscription_id: string`

          - `Gcp object`

            Asserting party: the GCP project the organization is bound to.

            - `type: optional "gcp"`

              default: gcp

            - `project_number: string`

          - `Oidc object`

            Asserting party: a customer-registered OIDC federation issuer.

            - `type: optional "oidc"`

              default: oidc

            - `issuer: optional string or null`

              The federation issuer's URL. Null when the presented credential failed verification.

        - `ip_address: optional string or null`

        - `subject: optional string or null`

          The provider's verified identifier for the caller; its form depends on the provider.

        - `user_agent: optional string or null`

      - `AttestedDeviceActor object`

        An attested mobile device authenticated via Apple App Attest.

        - `type: optional "attested_device_actor"`

          default: attested_device_actor

        - `external_client_id: string`

        - `kid_hash: string`

        - `ip_address: optional string or null`

        - `user_agent: optional string or null`

    - `deployment_id: string`

      The agent deployment that was resumed, e.g. "depl_01HX...".

    - `id: optional string`

      Unique identifier for the activity e.g. 'activity_abcd1234'

    - `created_at: optional string`

      When this activity occurred.

      format: date-time

    - `organization_id: optional string or null`

      Organization ID this activity is associated with

    - `organization_uuid: optional string or null`

      Organization UUID where the activity occurred. Null when the activity is not tied to an organization (for example, login and logout events or calls to the Compliance API).

    - `workspace_id: optional string or null`

      Tagged workspace ID, e.g. "wrkspc_01HX...". Optional because org-scoped credentials may not resolve a workspace at request time.

  - `PlatformAgentDeploymentUpdated object`

    An agent deployment was updated on the API platform.

    - `type: optional "platform_agent_deployment_updated"`

      default: platform_agent_deployment_updated

    - `actor: APIActor or UserActor or UnauthenticatedUserActor or 9 more`

      - `APIActor object`

        - `type: optional "api_actor"`

          default: api_actor

        - `api_key_id: string`

        - `ip_address: string`

        - `user_agent: string`

      - `UserActor object`

        - `type: optional "user_actor"`

          default: user_actor

        - `email_address: string`

          format: email

        - `ip_address: string`

        - `user_agent: string`

        - `user_id: string`

      - `UnauthenticatedUserActor object`

        - `type: optional "unauthenticated_user_actor"`

          default: unauthenticated_user_actor

        - `ip_address: string`

        - `user_agent: string`

        - `unauthenticated_email_address: optional string or null`

          format: email

      - `AnthropicActor object`

        - `type: optional "anthropic_actor"`

          default: anthropic_actor

        - `email_address: optional string or null`

          format: email

      - `SystemActor object`

        Automated background processing performed by Anthropic systems, acting
        without a user or customer credential.

        - `type: optional "system_actor"`

          default: system_actor

        - `service: optional string or null`

          Name of the automated process that performed the action, when known.

      - `AgentActor object`

        An agent acting under its own identity rather than a user's.

        - `type: optional "agent_actor"`

          default: agent_actor

        - `agent_id: string`

          The agent's ID, such as "cagt_01HX...".

      - `AdminAPIKeyActor object`

        - `type: optional "admin_api_key_actor"`

          default: admin_api_key_actor

        - `admin_api_key_id: string`

        - `ip_address: string`

        - `user_agent: string`

      - `ServiceAccountActor object`

        - `type: optional "service_account_actor"`

          default: service_account_actor

        - `ip_address: string`

        - `service_account_id: string`

        - `user_agent: string`

      - `ScimDirectorySyncActor object`

        - `type: optional "scim_directory_sync_actor"`

          default: scim_directory_sync_actor

        - `directory_id: string`

        - `workos_event_id: string`

        - `idp_connection_type: optional string or null`

      - `FederatedIdentityActor object`

        A federated external workload authenticated via a verified OIDC token.

        Carries the verified issuer, subject, and audience claims from the
        presented JWT.

        - `type: optional "federated_identity_actor"`

          default: federated_identity_actor

        - `issuer: string`

        - `subject: string`

        - `audience: optional array of string`

        - `ip_address: optional string or null`

        - `user_agent: optional string or null`

      - `FederatedActor object`

        An external identity asserted by a trusted provider — a cloud-provider
        gateway or a customer-registered federation issuer — acting without an
        Anthropic-provisioned account or service account.

        - `type: optional "federated_actor"`

          default: federated_actor

        - `provider: Aws or Azure or Gcp or Oidc`

          - `Aws object`

            Asserting party: the AWS account the organization is bound to.

            - `type: optional "aws"`

              default: aws

            - `account_id: string`

            - `signed_principal: string`

              The AWS-signed ARN of the IAM principal that requested the token.

          - `Azure object`

            Asserting party: the Azure subscription the organization is bound to.

            - `type: optional "azure"`

              default: azure

            - `subscription_id: string`

          - `Gcp object`

            Asserting party: the GCP project the organization is bound to.

            - `type: optional "gcp"`

              default: gcp

            - `project_number: string`

          - `Oidc object`

            Asserting party: a customer-registered OIDC federation issuer.

            - `type: optional "oidc"`

              default: oidc

            - `issuer: optional string or null`

              The federation issuer's URL. Null when the presented credential failed verification.

        - `ip_address: optional string or null`

        - `subject: optional string or null`

          The provider's verified identifier for the caller; its form depends on the provider.

        - `user_agent: optional string or null`

      - `AttestedDeviceActor object`

        An attested mobile device authenticated via Apple App Attest.

        - `type: optional "attested_device_actor"`

          default: attested_device_actor

        - `external_client_id: string`

        - `kid_hash: string`

        - `ip_address: optional string or null`

        - `user_agent: optional string or null`

    - `deployment_id: string`

      The agent deployment that was updated, e.g. "depl_01HX...".

    - `id: optional string`

      Unique identifier for the activity e.g. 'activity_abcd1234'

    - `created_at: optional string`

      When this activity occurred.

      format: date-time

    - `organization_id: optional string or null`

      Organization ID this activity is associated with

    - `organization_uuid: optional string or null`

      Organization UUID where the activity occurred. Null when the activity is not tied to an organization (for example, login and logout events or calls to the Compliance API).

    - `workspace_id: optional string or null`

      Tagged workspace ID, e.g. "wrkspc_01HX...". Optional because org-scoped credentials may not resolve a workspace at request time.

  - `PlatformAgentSessionArchived object`

    An agent session was archived on the API platform.

    - `type: optional "platform_agent_session_archived"`

      default: platform_agent_session_archived

    - `actor: APIActor or UserActor or UnauthenticatedUserActor or 9 more`

      - `APIActor object`

        - `type: optional "api_actor"`

          default: api_actor

        - `api_key_id: string`

        - `ip_address: string`

        - `user_agent: string`

      - `UserActor object`

        - `type: optional "user_actor"`

          default: user_actor

        - `email_address: string`

          format: email

        - `ip_address: string`

        - `user_agent: string`

        - `user_id: string`

      - `UnauthenticatedUserActor object`

        - `type: optional "unauthenticated_user_actor"`

          default: unauthenticated_user_actor

        - `ip_address: string`

        - `user_agent: string`

        - `unauthenticated_email_address: optional string or null`

          format: email

      - `AnthropicActor object`

        - `type: optional "anthropic_actor"`

          default: anthropic_actor

        - `email_address: optional string or null`

          format: email

      - `SystemActor object`

        Automated background processing performed by Anthropic systems, acting
        without a user or customer credential.

        - `type: optional "system_actor"`

          default: system_actor

        - `service: optional string or null`

          Name of the automated process that performed the action, when known.

      - `AgentActor object`

        An agent acting under its own identity rather than a user's.

        - `type: optional "agent_actor"`

          default: agent_actor

        - `agent_id: string`

          The agent's ID, such as "cagt_01HX...".

      - `AdminAPIKeyActor object`

        - `type: optional "admin_api_key_actor"`

          default: admin_api_key_actor

        - `admin_api_key_id: string`

        - `ip_address: string`

        - `user_agent: string`

      - `ServiceAccountActor object`

        - `type: optional "service_account_actor"`

          default: service_account_actor

        - `ip_address: string`

        - `service_account_id: string`

        - `user_agent: string`

      - `ScimDirectorySyncActor object`

        - `type: optional "scim_directory_sync_actor"`

          default: scim_directory_sync_actor

        - `directory_id: string`

        - `workos_event_id: string`

        - `idp_connection_type: optional string or null`

      - `FederatedIdentityActor object`

        A federated external workload authenticated via a verified OIDC token.

        Carries the verified issuer, subject, and audience claims from the
        presented JWT.

        - `type: optional "federated_identity_actor"`

          default: federated_identity_actor

        - `issuer: string`

        - `subject: string`

        - `audience: optional array of string`

        - `ip_address: optional string or null`

        - `user_agent: optional string or null`

      - `FederatedActor object`

        An external identity asserted by a trusted provider — a cloud-provider
        gateway or a customer-registered federation issuer — acting without an
        Anthropic-provisioned account or service account.

        - `type: optional "federated_actor"`

          default: federated_actor

        - `provider: Aws or Azure or Gcp or Oidc`

          - `Aws object`

            Asserting party: the AWS account the organization is bound to.

            - `type: optional "aws"`

              default: aws

            - `account_id: string`

            - `signed_principal: string`

              The AWS-signed ARN of the IAM principal that requested the token.

          - `Azure object`

            Asserting party: the Azure subscription the organization is bound to.

            - `type: optional "azure"`

              default: azure

            - `subscription_id: string`

          - `Gcp object`

            Asserting party: the GCP project the organization is bound to.

            - `type: optional "gcp"`

              default: gcp

            - `project_number: string`

          - `Oidc object`

            Asserting party: a customer-registered OIDC federation issuer.

            - `type: optional "oidc"`

              default: oidc

            - `issuer: optional string or null`

              The federation issuer's URL. Null when the presented credential failed verification.

        - `ip_address: optional string or null`

        - `subject: optional string or null`

          The provider's verified identifier for the caller; its form depends on the provider.

        - `user_agent: optional string or null`

      - `AttestedDeviceActor object`

        An attested mobile device authenticated via Apple App Attest.

        - `type: optional "attested_device_actor"`

          default: attested_device_actor

        - `external_client_id: string`

        - `kid_hash: string`

        - `ip_address: optional string or null`

        - `user_agent: optional string or null`

    - `session_id: string`

      The agent session that was archived, e.g. "session_01HX...".

    - `id: optional string`

      Unique identifier for the activity e.g. 'activity_abcd1234'

    - `created_at: optional string`

      When this activity occurred.

      format: date-time

    - `organization_id: optional string or null`

      Organization ID this activity is associated with

    - `organization_uuid: optional string or null`

      Organization UUID where the activity occurred. Null when the activity is not tied to an organization (for example, login and logout events or calls to the Compliance API).

    - `workspace_id: optional string or null`

      Tagged workspace ID, e.g. "wrkspc_01HX...". Optional because org-scoped credentials may not resolve a workspace at request time.

  - `PlatformAgentSessionCreated object`

    An agent session was created on the API platform.

    - `type: optional "platform_agent_session_created"`

      default: platform_agent_session_created

    - `actor: APIActor or UserActor or UnauthenticatedUserActor or 9 more`

      - `APIActor object`

        - `type: optional "api_actor"`

          default: api_actor

        - `api_key_id: string`

        - `ip_address: string`

        - `user_agent: string`

      - `UserActor object`

        - `type: optional "user_actor"`

          default: user_actor

        - `email_address: string`

          format: email

        - `ip_address: string`

        - `user_agent: string`

        - `user_id: string`

      - `UnauthenticatedUserActor object`

        - `type: optional "unauthenticated_user_actor"`

          default: unauthenticated_user_actor

        - `ip_address: string`

        - `user_agent: string`

        - `unauthenticated_email_address: optional string or null`

          format: email

      - `AnthropicActor object`

        - `type: optional "anthropic_actor"`

          default: anthropic_actor

        - `email_address: optional string or null`

          format: email

      - `SystemActor object`

        Automated background processing performed by Anthropic systems, acting
        without a user or customer credential.

        - `type: optional "system_actor"`

          default: system_actor

        - `service: optional string or null`

          Name of the automated process that performed the action, when known.

      - `AgentActor object`

        An agent acting under its own identity rather than a user's.

        - `type: optional "agent_actor"`

          default: agent_actor

        - `agent_id: string`

          The agent's ID, such as "cagt_01HX...".

      - `AdminAPIKeyActor object`

        - `type: optional "admin_api_key_actor"`

          default: admin_api_key_actor

        - `admin_api_key_id: string`

        - `ip_address: string`

        - `user_agent: string`

      - `ServiceAccountActor object`

        - `type: optional "service_account_actor"`

          default: service_account_actor

        - `ip_address: string`

        - `service_account_id: string`

        - `user_agent: string`

      - `ScimDirectorySyncActor object`

        - `type: optional "scim_directory_sync_actor"`

          default: scim_directory_sync_actor

        - `directory_id: string`

        - `workos_event_id: string`

        - `idp_connection_type: optional string or null`

      - `FederatedIdentityActor object`

        A federated external workload authenticated via a verified OIDC token.

        Carries the verified issuer, subject, and audience claims from the
        presented JWT.

        - `type: optional "federated_identity_actor"`

          default: federated_identity_actor

        - `issuer: string`

        - `subject: string`

        - `audience: optional array of string`

        - `ip_address: optional string or null`

        - `user_agent: optional string or null`

      - `FederatedActor object`

        An external identity asserted by a trusted provider — a cloud-provider
        gateway or a customer-registered federation issuer — acting without an
        Anthropic-provisioned account or service account.

        - `type: optional "federated_actor"`

          default: federated_actor

        - `provider: Aws or Azure or Gcp or Oidc`

          - `Aws object`

            Asserting party: the AWS account the organization is bound to.

            - `type: optional "aws"`

              default: aws

            - `account_id: string`

            - `signed_principal: string`

              The AWS-signed ARN of the IAM principal that requested the token.

          - `Azure object`

            Asserting party: the Azure subscription the organization is bound to.

            - `type: optional "azure"`

              default: azure

            - `subscription_id: string`

          - `Gcp object`

            Asserting party: the GCP project the organization is bound to.

            - `type: optional "gcp"`

              default: gcp

            - `project_number: string`

          - `Oidc object`

            Asserting party: a customer-registered OIDC federation issuer.

            - `type: optional "oidc"`

              default: oidc

            - `issuer: optional string or null`

              The federation issuer's URL. Null when the presented credential failed verification.

        - `ip_address: optional string or null`

        - `subject: optional string or null`

          The provider's verified identifier for the caller; its form depends on the provider.

        - `user_agent: optional string or null`

      - `AttestedDeviceActor object`

        An attested mobile device authenticated via Apple App Attest.

        - `type: optional "attested_device_actor"`

          default: attested_device_actor

        - `external_client_id: string`

        - `kid_hash: string`

        - `ip_address: optional string or null`

        - `user_agent: optional string or null`

    - `session_id: string`

      The agent session that was created, e.g. "session_01HX...".

    - `id: optional string`

      Unique identifier for the activity e.g. 'activity_abcd1234'

    - `created_at: optional string`

      When this activity occurred.

      format: date-time

    - `organization_id: optional string or null`

      Organization ID this activity is associated with

    - `organization_uuid: optional string or null`

      Organization UUID where the activity occurred. Null when the activity is not tied to an organization (for example, login and logout events or calls to the Compliance API).

    - `workspace_id: optional string or null`

      Tagged workspace ID, e.g. "wrkspc_01HX...". Optional because org-scoped credentials may not resolve a workspace at request time.

  - `PlatformAgentSessionDeleted object`

    An agent session was deleted from the API platform.

    - `type: optional "platform_agent_session_deleted"`

      default: platform_agent_session_deleted

    - `actor: APIActor or UserActor or UnauthenticatedUserActor or 9 more`

      - `APIActor object`

        - `type: optional "api_actor"`

          default: api_actor

        - `api_key_id: string`

        - `ip_address: string`

        - `user_agent: string`

      - `UserActor object`

        - `type: optional "user_actor"`

          default: user_actor

        - `email_address: string`

          format: email

        - `ip_address: string`

        - `user_agent: string`

        - `user_id: string`

      - `UnauthenticatedUserActor object`

        - `type: optional "unauthenticated_user_actor"`

          default: unauthenticated_user_actor

        - `ip_address: string`

        - `user_agent: string`

        - `unauthenticated_email_address: optional string or null`

          format: email

      - `AnthropicActor object`

        - `type: optional "anthropic_actor"`

          default: anthropic_actor

        - `email_address: optional string or null`

          format: email

      - `SystemActor object`

        Automated background processing performed by Anthropic systems, acting
        without a user or customer credential.

        - `type: optional "system_actor"`

          default: system_actor

        - `service: optional string or null`

          Name of the automated process that performed the action, when known.

      - `AgentActor object`

        An agent acting under its own identity rather than a user's.

        - `type: optional "agent_actor"`

          default: agent_actor

        - `agent_id: string`

          The agent's ID, such as "cagt_01HX...".

      - `AdminAPIKeyActor object`

        - `type: optional "admin_api_key_actor"`

          default: admin_api_key_actor

        - `admin_api_key_id: string`

        - `ip_address: string`

        - `user_agent: string`

      - `ServiceAccountActor object`

        - `type: optional "service_account_actor"`

          default: service_account_actor

        - `ip_address: string`

        - `service_account_id: string`

        - `user_agent: string`

      - `ScimDirectorySyncActor object`

        - `type: optional "scim_directory_sync_actor"`

          default: scim_directory_sync_actor

        - `directory_id: string`

        - `workos_event_id: string`

        - `idp_connection_type: optional string or null`

      - `FederatedIdentityActor object`

        A federated external workload authenticated via a verified OIDC token.

        Carries the verified issuer, subject, and audience claims from the
        presented JWT.

        - `type: optional "federated_identity_actor"`

          default: federated_identity_actor

        - `issuer: string`

        - `subject: string`

        - `audience: optional array of string`

        - `ip_address: optional string or null`

        - `user_agent: optional string or null`

      - `FederatedActor object`

        An external identity asserted by a trusted provider — a cloud-provider
        gateway or a customer-registered federation issuer — acting without an
        Anthropic-provisioned account or service account.

        - `type: optional "federated_actor"`

          default: federated_actor

        - `provider: Aws or Azure or Gcp or Oidc`

          - `Aws object`

            Asserting party: the AWS account the organization is bound to.

            - `type: optional "aws"`

              default: aws

            - `account_id: string`

            - `signed_principal: string`

              The AWS-signed ARN of the IAM principal that requested the token.

          - `Azure object`

            Asserting party: the Azure subscription the organization is bound to.

            - `type: optional "azure"`

              default: azure

            - `subscription_id: string`

          - `Gcp object`

            Asserting party: the GCP project the organization is bound to.

            - `type: optional "gcp"`

              default: gcp

            - `project_number: string`

          - `Oidc object`

            Asserting party: a customer-registered OIDC federation issuer.

            - `type: optional "oidc"`

              default: oidc

            - `issuer: optional string or null`

              The federation issuer's URL. Null when the presented credential failed verification.

        - `ip_address: optional string or null`

        - `subject: optional string or null`

          The provider's verified identifier for the caller; its form depends on the provider.

        - `user_agent: optional string or null`

      - `AttestedDeviceActor object`

        An attested mobile device authenticated via Apple App Attest.

        - `type: optional "attested_device_actor"`

          default: attested_device_actor

        - `external_client_id: string`

        - `kid_hash: string`

        - `ip_address: optional string or null`

        - `user_agent: optional string or null`

    - `session_id: string`

      The agent session that was deleted, e.g. "session_01HX...".

    - `id: optional string`

      Unique identifier for the activity e.g. 'activity_abcd1234'

    - `created_at: optional string`

      When this activity occurred.

      format: date-time

    - `organization_id: optional string or null`

      Organization ID this activity is associated with

    - `organization_uuid: optional string or null`

      Organization UUID where the activity occurred. Null when the activity is not tied to an organization (for example, login and logout events or calls to the Compliance API).

    - `workspace_id: optional string or null`

      Tagged workspace ID, e.g. "wrkspc_01HX...". Optional because org-scoped credentials may not resolve a workspace at request time.

  - `PlatformAgentSessionResourceAdded object`

    A resource was attached to an agent session.

    - `type: optional "platform_agent_session_resource_added"`

      default: platform_agent_session_resource_added

    - `actor: APIActor or UserActor or UnauthenticatedUserActor or 9 more`

      - `APIActor object`

        - `type: optional "api_actor"`

          default: api_actor

        - `api_key_id: string`

        - `ip_address: string`

        - `user_agent: string`

      - `UserActor object`

        - `type: optional "user_actor"`

          default: user_actor

        - `email_address: string`

          format: email

        - `ip_address: string`

        - `user_agent: string`

        - `user_id: string`

      - `UnauthenticatedUserActor object`

        - `type: optional "unauthenticated_user_actor"`

          default: unauthenticated_user_actor

        - `ip_address: string`

        - `user_agent: string`

        - `unauthenticated_email_address: optional string or null`

          format: email

      - `AnthropicActor object`

        - `type: optional "anthropic_actor"`

          default: anthropic_actor

        - `email_address: optional string or null`

          format: email

      - `SystemActor object`

        Automated background processing performed by Anthropic systems, acting
        without a user or customer credential.

        - `type: optional "system_actor"`

          default: system_actor

        - `service: optional string or null`

          Name of the automated process that performed the action, when known.

      - `AgentActor object`

        An agent acting under its own identity rather than a user's.

        - `type: optional "agent_actor"`

          default: agent_actor

        - `agent_id: string`

          The agent's ID, such as "cagt_01HX...".

      - `AdminAPIKeyActor object`

        - `type: optional "admin_api_key_actor"`

          default: admin_api_key_actor

        - `admin_api_key_id: string`

        - `ip_address: string`

        - `user_agent: string`

      - `ServiceAccountActor object`

        - `type: optional "service_account_actor"`

          default: service_account_actor

        - `ip_address: string`

        - `service_account_id: string`

        - `user_agent: string`

      - `ScimDirectorySyncActor object`

        - `type: optional "scim_directory_sync_actor"`

          default: scim_directory_sync_actor

        - `directory_id: string`

        - `workos_event_id: string`

        - `idp_connection_type: optional string or null`

      - `FederatedIdentityActor object`

        A federated external workload authenticated via a verified OIDC token.

        Carries the verified issuer, subject, and audience claims from the
        presented JWT.

        - `type: optional "federated_identity_actor"`

          default: federated_identity_actor

        - `issuer: string`

        - `subject: string`

        - `audience: optional array of string`

        - `ip_address: optional string or null`

        - `user_agent: optional string or null`

      - `FederatedActor object`

        An external identity asserted by a trusted provider — a cloud-provider
        gateway or a customer-registered federation issuer — acting without an
        Anthropic-provisioned account or service account.

        - `type: optional "federated_actor"`

          default: federated_actor

        - `provider: Aws or Azure or Gcp or Oidc`

          - `Aws object`

            Asserting party: the AWS account the organization is bound to.

            - `type: optional "aws"`

              default: aws

            - `account_id: string`

            - `signed_principal: string`

              The AWS-signed ARN of the IAM principal that requested the token.

          - `Azure object`

            Asserting party: the Azure subscription the organization is bound to.

            - `type: optional "azure"`

              default: azure

            - `subscription_id: string`

          - `Gcp object`

            Asserting party: the GCP project the organization is bound to.

            - `type: optional "gcp"`

              default: gcp

            - `project_number: string`

          - `Oidc object`

            Asserting party: a customer-registered OIDC federation issuer.

            - `type: optional "oidc"`

              default: oidc

            - `issuer: optional string or null`

              The federation issuer's URL. Null when the presented credential failed verification.

        - `ip_address: optional string or null`

        - `subject: optional string or null`

          The provider's verified identifier for the caller; its form depends on the provider.

        - `user_agent: optional string or null`

      - `AttestedDeviceActor object`

        An attested mobile device authenticated via Apple App Attest.

        - `type: optional "attested_device_actor"`

          default: attested_device_actor

        - `external_client_id: string`

        - `kid_hash: string`

        - `ip_address: optional string or null`

        - `user_agent: optional string or null`

    - `resource_id: string`

      The resource that was attached, e.g. "resource_01HX...".

    - `session_id: string`

      The agent session the resource was attached to, e.g. "session_01HX...".

    - `id: optional string`

      Unique identifier for the activity e.g. 'activity_abcd1234'

    - `created_at: optional string`

      When this activity occurred.

      format: date-time

    - `organization_id: optional string or null`

      Organization ID this activity is associated with

    - `organization_uuid: optional string or null`

      Organization UUID where the activity occurred. Null when the activity is not tied to an organization (for example, login and logout events or calls to the Compliance API).

    - `workspace_id: optional string or null`

      Tagged workspace ID, e.g. "wrkspc_01HX...". Optional because org-scoped credentials may not resolve a workspace at request time.

  - `PlatformAgentSessionResourceDeleted object`

    A resource attached to an agent session was removed.

    - `type: optional "platform_agent_session_resource_deleted"`

      default: platform_agent_session_resource_deleted

    - `actor: APIActor or UserActor or UnauthenticatedUserActor or 9 more`

      - `APIActor object`

        - `type: optional "api_actor"`

          default: api_actor

        - `api_key_id: string`

        - `ip_address: string`

        - `user_agent: string`

      - `UserActor object`

        - `type: optional "user_actor"`

          default: user_actor

        - `email_address: string`

          format: email

        - `ip_address: string`

        - `user_agent: string`

        - `user_id: string`

      - `UnauthenticatedUserActor object`

        - `type: optional "unauthenticated_user_actor"`

          default: unauthenticated_user_actor

        - `ip_address: string`

        - `user_agent: string`

        - `unauthenticated_email_address: optional string or null`

          format: email

      - `AnthropicActor object`

        - `type: optional "anthropic_actor"`

          default: anthropic_actor

        - `email_address: optional string or null`

          format: email

      - `SystemActor object`

        Automated background processing performed by Anthropic systems, acting
        without a user or customer credential.

        - `type: optional "system_actor"`

          default: system_actor

        - `service: optional string or null`

          Name of the automated process that performed the action, when known.

      - `AgentActor object`

        An agent acting under its own identity rather than a user's.

        - `type: optional "agent_actor"`

          default: agent_actor

        - `agent_id: string`

          The agent's ID, such as "cagt_01HX...".

      - `AdminAPIKeyActor object`

        - `type: optional "admin_api_key_actor"`

          default: admin_api_key_actor

        - `admin_api_key_id: string`

        - `ip_address: string`

        - `user_agent: string`

      - `ServiceAccountActor object`

        - `type: optional "service_account_actor"`

          default: service_account_actor

        - `ip_address: string`

        - `service_account_id: string`

        - `user_agent: string`

      - `ScimDirectorySyncActor object`

        - `type: optional "scim_directory_sync_actor"`

          default: scim_directory_sync_actor

        - `directory_id: string`

        - `workos_event_id: string`

        - `idp_connection_type: optional string or null`

      - `FederatedIdentityActor object`

        A federated external workload authenticated via a verified OIDC token.

        Carries the verified issuer, subject, and audience claims from the
        presented JWT.

        - `type: optional "federated_identity_actor"`

          default: federated_identity_actor

        - `issuer: string`

        - `subject: string`

        - `audience: optional array of string`

        - `ip_address: optional string or null`

        - `user_agent: optional string or null`

      - `FederatedActor object`

        An external identity asserted by a trusted provider — a cloud-provider
        gateway or a customer-registered federation issuer — acting without an
        Anthropic-provisioned account or service account.

        - `type: optional "federated_actor"`

          default: federated_actor

        - `provider: Aws or Azure or Gcp or Oidc`

          - `Aws object`

            Asserting party: the AWS account the organization is bound to.

            - `type: optional "aws"`

              default: aws

            - `account_id: string`

            - `signed_principal: string`

              The AWS-signed ARN of the IAM principal that requested the token.

          - `Azure object`

            Asserting party: the Azure subscription the organization is bound to.

            - `type: optional "azure"`

              default: azure

            - `subscription_id: string`

          - `Gcp object`

            Asserting party: the GCP project the organization is bound to.

            - `type: optional "gcp"`

              default: gcp

            - `project_number: string`

          - `Oidc object`

            Asserting party: a customer-registered OIDC federation issuer.

            - `type: optional "oidc"`

              default: oidc

            - `issuer: optional string or null`

              The federation issuer's URL. Null when the presented credential failed verification.

        - `ip_address: optional string or null`

        - `subject: optional string or null`

          The provider's verified identifier for the caller; its form depends on the provider.

        - `user_agent: optional string or null`

      - `AttestedDeviceActor object`

        An attested mobile device authenticated via Apple App Attest.

        - `type: optional "attested_device_actor"`

          default: attested_device_actor

        - `external_client_id: string`

        - `kid_hash: string`

        - `ip_address: optional string or null`

        - `user_agent: optional string or null`

    - `resource_id: string`

      The resource that was removed, e.g. "resource_01HX...".

    - `session_id: string`

      The agent session the resource belonged to, e.g. "session_01HX...".

    - `id: optional string`

      Unique identifier for the activity e.g. 'activity_abcd1234'

    - `created_at: optional string`

      When this activity occurred.

      format: date-time

    - `organization_id: optional string or null`

      Organization ID this activity is associated with

    - `organization_uuid: optional string or null`

      Organization UUID where the activity occurred. Null when the activity is not tied to an organization (for example, login and logout events or calls to the Compliance API).

    - `workspace_id: optional string or null`

      Tagged workspace ID, e.g. "wrkspc_01HX...". Optional because org-scoped credentials may not resolve a workspace at request time.

  - `PlatformAgentSessionResourceUpdated object`

    A resource attached to an agent session was updated.

    - `type: optional "platform_agent_session_resource_updated"`

      default: platform_agent_session_resource_updated

    - `actor: APIActor or UserActor or UnauthenticatedUserActor or 9 more`

      - `APIActor object`

        - `type: optional "api_actor"`

          default: api_actor

        - `api_key_id: string`

        - `ip_address: string`

        - `user_agent: string`

      - `UserActor object`

        - `type: optional "user_actor"`

          default: user_actor

        - `email_address: string`

          format: email

        - `ip_address: string`

        - `user_agent: string`

        - `user_id: string`

      - `UnauthenticatedUserActor object`

        - `type: optional "unauthenticated_user_actor"`

          default: unauthenticated_user_actor

        - `ip_address: string`

        - `user_agent: string`

        - `unauthenticated_email_address: optional string or null`

          format: email

      - `AnthropicActor object`

        - `type: optional "anthropic_actor"`

          default: anthropic_actor

        - `email_address: optional string or null`

          format: email

      - `SystemActor object`

        Automated background processing performed by Anthropic systems, acting
        without a user or customer credential.

        - `type: optional "system_actor"`

          default: system_actor

        - `service: optional string or null`

          Name of the automated process that performed the action, when known.

      - `AgentActor object`

        An agent acting under its own identity rather than a user's.

        - `type: optional "agent_actor"`

          default: agent_actor

        - `agent_id: string`

          The agent's ID, such as "cagt_01HX...".

      - `AdminAPIKeyActor object`

        - `type: optional "admin_api_key_actor"`

          default: admin_api_key_actor

        - `admin_api_key_id: string`

        - `ip_address: string`

        - `user_agent: string`

      - `ServiceAccountActor object`

        - `type: optional "service_account_actor"`

          default: service_account_actor

        - `ip_address: string`

        - `service_account_id: string`

        - `user_agent: string`

      - `ScimDirectorySyncActor object`

        - `type: optional "scim_directory_sync_actor"`

          default: scim_directory_sync_actor

        - `directory_id: string`

        - `workos_event_id: string`

        - `idp_connection_type: optional string or null`

      - `FederatedIdentityActor object`

        A federated external workload authenticated via a verified OIDC token.

        Carries the verified issuer, subject, and audience claims from the
        presented JWT.

        - `type: optional "federated_identity_actor"`

          default: federated_identity_actor

        - `issuer: string`

        - `subject: string`

        - `audience: optional array of string`

        - `ip_address: optional string or null`

        - `user_agent: optional string or null`

      - `FederatedActor object`

        An external identity asserted by a trusted provider — a cloud-provider
        gateway or a customer-registered federation issuer — acting without an
        Anthropic-provisioned account or service account.

        - `type: optional "federated_actor"`

          default: federated_actor

        - `provider: Aws or Azure or Gcp or Oidc`

          - `Aws object`

            Asserting party: the AWS account the organization is bound to.

            - `type: optional "aws"`

              default: aws

            - `account_id: string`

            - `signed_principal: string`

              The AWS-signed ARN of the IAM principal that requested the token.

          - `Azure object`

            Asserting party: the Azure subscription the organization is bound to.

            - `type: optional "azure"`

              default: azure

            - `subscription_id: string`

          - `Gcp object`

            Asserting party: the GCP project the organization is bound to.

            - `type: optional "gcp"`

              default: gcp

            - `project_number: string`

          - `Oidc object`

            Asserting party: a customer-registered OIDC federation issuer.

            - `type: optional "oidc"`

              default: oidc

            - `issuer: optional string or null`

              The federation issuer's URL. Null when the presented credential failed verification.

        - `ip_address: optional string or null`

        - `subject: optional string or null`

          The provider's verified identifier for the caller; its form depends on the provider.

        - `user_agent: optional string or null`

      - `AttestedDeviceActor object`

        An attested mobile device authenticated via Apple App Attest.

        - `type: optional "attested_device_actor"`

          default: attested_device_actor

        - `external_client_id: string`

        - `kid_hash: string`

        - `ip_address: optional string or null`

        - `user_agent: optional string or null`

    - `resource_id: string`

      The resource that was updated, e.g. "resource_01HX...".

    - `session_id: string`

      The agent session the resource belongs to, e.g. "session_01HX...".

    - `id: optional string`

      Unique identifier for the activity e.g. 'activity_abcd1234'

    - `created_at: optional string`

      When this activity occurred.

      format: date-time

    - `organization_id: optional string or null`

      Organization ID this activity is associated with

    - `organization_uuid: optional string or null`

      Organization UUID where the activity occurred. Null when the activity is not tied to an organization (for example, login and logout events or calls to the Compliance API).

    - `workspace_id: optional string or null`

      Tagged workspace ID, e.g. "wrkspc_01HX...". Optional because org-scoped credentials may not resolve a workspace at request time.

  - `PlatformAgentSessionThreadArchived object`

    A thread within an agent session was archived.

    - `type: optional "platform_agent_session_thread_archived"`

      default: platform_agent_session_thread_archived

    - `actor: APIActor or UserActor or UnauthenticatedUserActor or 9 more`

      - `APIActor object`

        - `type: optional "api_actor"`

          default: api_actor

        - `api_key_id: string`

        - `ip_address: string`

        - `user_agent: string`

      - `UserActor object`

        - `type: optional "user_actor"`

          default: user_actor

        - `email_address: string`

          format: email

        - `ip_address: string`

        - `user_agent: string`

        - `user_id: string`

      - `UnauthenticatedUserActor object`

        - `type: optional "unauthenticated_user_actor"`

          default: unauthenticated_user_actor

        - `ip_address: string`

        - `user_agent: string`

        - `unauthenticated_email_address: optional string or null`

          format: email

      - `AnthropicActor object`

        - `type: optional "anthropic_actor"`

          default: anthropic_actor

        - `email_address: optional string or null`

          format: email

      - `SystemActor object`

        Automated background processing performed by Anthropic systems, acting
        without a user or customer credential.

        - `type: optional "system_actor"`

          default: system_actor

        - `service: optional string or null`

          Name of the automated process that performed the action, when known.

      - `AgentActor object`

        An agent acting under its own identity rather than a user's.

        - `type: optional "agent_actor"`

          default: agent_actor

        - `agent_id: string`

          The agent's ID, such as "cagt_01HX...".

      - `AdminAPIKeyActor object`

        - `type: optional "admin_api_key_actor"`

          default: admin_api_key_actor

        - `admin_api_key_id: string`

        - `ip_address: string`

        - `user_agent: string`

      - `ServiceAccountActor object`

        - `type: optional "service_account_actor"`

          default: service_account_actor

        - `ip_address: string`

        - `service_account_id: string`

        - `user_agent: string`

      - `ScimDirectorySyncActor object`

        - `type: optional "scim_directory_sync_actor"`

          default: scim_directory_sync_actor

        - `directory_id: string`

        - `workos_event_id: string`

        - `idp_connection_type: optional string or null`

      - `FederatedIdentityActor object`

        A federated external workload authenticated via a verified OIDC token.

        Carries the verified issuer, subject, and audience claims from the
        presented JWT.

        - `type: optional "federated_identity_actor"`

          default: federated_identity_actor

        - `issuer: string`

        - `subject: string`

        - `audience: optional array of string`

        - `ip_address: optional string or null`

        - `user_agent: optional string or null`

      - `FederatedActor object`

        An external identity asserted by a trusted provider — a cloud-provider
        gateway or a customer-registered federation issuer — acting without an
        Anthropic-provisioned account or service account.

        - `type: optional "federated_actor"`

          default: federated_actor

        - `provider: Aws or Azure or Gcp or Oidc`

          - `Aws object`

            Asserting party: the AWS account the organization is bound to.

            - `type: optional "aws"`

              default: aws

            - `account_id: string`

            - `signed_principal: string`

              The AWS-signed ARN of the IAM principal that requested the token.

          - `Azure object`

            Asserting party: the Azure subscription the organization is bound to.

            - `type: optional "azure"`

              default: azure

            - `subscription_id: string`

          - `Gcp object`

            Asserting party: the GCP project the organization is bound to.

            - `type: optional "gcp"`

              default: gcp

            - `project_number: string`

          - `Oidc object`

            Asserting party: a customer-registered OIDC federation issuer.

            - `type: optional "oidc"`

              default: oidc

            - `issuer: optional string or null`

              The federation issuer's URL. Null when the presented credential failed verification.

        - `ip_address: optional string or null`

        - `subject: optional string or null`

          The provider's verified identifier for the caller; its form depends on the provider.

        - `user_agent: optional string or null`

      - `AttestedDeviceActor object`

        An attested mobile device authenticated via Apple App Attest.

        - `type: optional "attested_device_actor"`

          default: attested_device_actor

        - `external_client_id: string`

        - `kid_hash: string`

        - `ip_address: optional string or null`

        - `user_agent: optional string or null`

    - `session_id: string`

      The agent session the thread belongs to, e.g. "session_01HX...".

    - `thread_id: string`

      The thread that was archived, e.g. "thread_01HX...".

    - `id: optional string`

      Unique identifier for the activity e.g. 'activity_abcd1234'

    - `created_at: optional string`

      When this activity occurred.

      format: date-time

    - `organization_id: optional string or null`

      Organization ID this activity is associated with

    - `organization_uuid: optional string or null`

      Organization UUID where the activity occurred. Null when the activity is not tied to an organization (for example, login and logout events or calls to the Compliance API).

    - `workspace_id: optional string or null`

      Tagged workspace ID, e.g. "wrkspc_01HX...". Optional because org-scoped credentials may not resolve a workspace at request time.

  - `PlatformAgentSessionUpdated object`

    An agent session was updated on the API platform.

    - `type: optional "platform_agent_session_updated"`

      default: platform_agent_session_updated

    - `actor: APIActor or UserActor or UnauthenticatedUserActor or 9 more`

      - `APIActor object`

        - `type: optional "api_actor"`

          default: api_actor

        - `api_key_id: string`

        - `ip_address: string`

        - `user_agent: string`

      - `UserActor object`

        - `type: optional "user_actor"`

          default: user_actor

        - `email_address: string`

          format: email

        - `ip_address: string`

        - `user_agent: string`

        - `user_id: string`

      - `UnauthenticatedUserActor object`

        - `type: optional "unauthenticated_user_actor"`

          default: unauthenticated_user_actor

        - `ip_address: string`

        - `user_agent: string`

        - `unauthenticated_email_address: optional string or null`

          format: email

      - `AnthropicActor object`

        - `type: optional "anthropic_actor"`

          default: anthropic_actor

        - `email_address: optional string or null`

          format: email

      - `SystemActor object`

        Automated background processing performed by Anthropic systems, acting
        without a user or customer credential.

        - `type: optional "system_actor"`

          default: system_actor

        - `service: optional string or null`

          Name of the automated process that performed the action, when known.

      - `AgentActor object`

        An agent acting under its own identity rather than a user's.

        - `type: optional "agent_actor"`

          default: agent_actor

        - `agent_id: string`

          The agent's ID, such as "cagt_01HX...".

      - `AdminAPIKeyActor object`

        - `type: optional "admin_api_key_actor"`

          default: admin_api_key_actor

        - `admin_api_key_id: string`

        - `ip_address: string`

        - `user_agent: string`

      - `ServiceAccountActor object`

        - `type: optional "service_account_actor"`

          default: service_account_actor

        - `ip_address: string`

        - `service_account_id: string`

        - `user_agent: string`

      - `ScimDirectorySyncActor object`

        - `type: optional "scim_directory_sync_actor"`

          default: scim_directory_sync_actor

        - `directory_id: string`

        - `workos_event_id: string`

        - `idp_connection_type: optional string or null`

      - `FederatedIdentityActor object`

        A federated external workload authenticated via a verified OIDC token.

        Carries the verified issuer, subject, and audience claims from the
        presented JWT.

        - `type: optional "federated_identity_actor"`

          default: federated_identity_actor

        - `issuer: string`

        - `subject: string`

        - `audience: optional array of string`

        - `ip_address: optional string or null`

        - `user_agent: optional string or null`

      - `FederatedActor object`

        An external identity asserted by a trusted provider — a cloud-provider
        gateway or a customer-registered federation issuer — acting without an
        Anthropic-provisioned account or service account.

        - `type: optional "federated_actor"`

          default: federated_actor

        - `provider: Aws or Azure or Gcp or Oidc`

          - `Aws object`

            Asserting party: the AWS account the organization is bound to.

            - `type: optional "aws"`

              default: aws

            - `account_id: string`

            - `signed_principal: string`

              The AWS-signed ARN of the IAM principal that requested the token.

          - `Azure object`

            Asserting party: the Azure subscription the organization is bound to.

            - `type: optional "azure"`

              default: azure

            - `subscription_id: string`

          - `Gcp object`

            Asserting party: the GCP project the organization is bound to.

            - `type: optional "gcp"`

              default: gcp

            - `project_number: string`

          - `Oidc object`

            Asserting party: a customer-registered OIDC federation issuer.

            - `type: optional "oidc"`

              default: oidc

            - `issuer: optional string or null`

              The federation issuer's URL. Null when the presented credential failed verification.

        - `ip_address: optional string or null`

        - `subject: optional string or null`

          The provider's verified identifier for the caller; its form depends on the provider.

        - `user_agent: optional string or null`

      - `AttestedDeviceActor object`

        An attested mobile device authenticated via Apple App Attest.

        - `type: optional "attested_device_actor"`

          default: attested_device_actor

        - `external_client_id: string`

        - `kid_hash: string`

        - `ip_address: optional string or null`

        - `user_agent: optional string or null`

    - `session_id: string`

      The agent session that was updated, e.g. "session_01HX...".

    - `id: optional string`

      Unique identifier for the activity e.g. 'activity_abcd1234'

    - `created_at: optional string`

      When this activity occurred.

      format: date-time

    - `organization_id: optional string or null`

      Organization ID this activity is associated with

    - `organization_uuid: optional string or null`

      Organization UUID where the activity occurred. Null when the activity is not tied to an organization (for example, login and logout events or calls to the Compliance API).

    - `workspace_id: optional string or null`

      Tagged workspace ID, e.g. "wrkspc_01HX...". Optional because org-scoped credentials may not resolve a workspace at request time.

  - `PlatformAgentUpdated object`

    An agent was updated on the API platform.

    - `type: optional "platform_agent_updated"`

      default: platform_agent_updated

    - `actor: APIActor or UserActor or UnauthenticatedUserActor or 9 more`

      - `APIActor object`

        - `type: optional "api_actor"`

          default: api_actor

        - `api_key_id: string`

        - `ip_address: string`

        - `user_agent: string`

      - `UserActor object`

        - `type: optional "user_actor"`

          default: user_actor

        - `email_address: string`

          format: email

        - `ip_address: string`

        - `user_agent: string`

        - `user_id: string`

      - `UnauthenticatedUserActor object`

        - `type: optional "unauthenticated_user_actor"`

          default: unauthenticated_user_actor

        - `ip_address: string`

        - `user_agent: string`

        - `unauthenticated_email_address: optional string or null`

          format: email

      - `AnthropicActor object`

        - `type: optional "anthropic_actor"`

          default: anthropic_actor

        - `email_address: optional string or null`

          format: email

      - `SystemActor object`

        Automated background processing performed by Anthropic systems, acting
        without a user or customer credential.

        - `type: optional "system_actor"`

          default: system_actor

        - `service: optional string or null`

          Name of the automated process that performed the action, when known.

      - `AgentActor object`

        An agent acting under its own identity rather than a user's.

        - `type: optional "agent_actor"`

          default: agent_actor

        - `agent_id: string`

          The agent's ID, such as "cagt_01HX...".

      - `AdminAPIKeyActor object`

        - `type: optional "admin_api_key_actor"`

          default: admin_api_key_actor

        - `admin_api_key_id: string`

        - `ip_address: string`

        - `user_agent: string`

      - `ServiceAccountActor object`

        - `type: optional "service_account_actor"`

          default: service_account_actor

        - `ip_address: string`

        - `service_account_id: string`

        - `user_agent: string`

      - `ScimDirectorySyncActor object`

        - `type: optional "scim_directory_sync_actor"`

          default: scim_directory_sync_actor

        - `directory_id: string`

        - `workos_event_id: string`

        - `idp_connection_type: optional string or null`

      - `FederatedIdentityActor object`

        A federated external workload authenticated via a verified OIDC token.

        Carries the verified issuer, subject, and audience claims from the
        presented JWT.

        - `type: optional "federated_identity_actor"`

          default: federated_identity_actor

        - `issuer: string`

        - `subject: string`

        - `audience: optional array of string`

        - `ip_address: optional string or null`

        - `user_agent: optional string or null`

      - `FederatedActor object`

        An external identity asserted by a trusted provider — a cloud-provider
        gateway or a customer-registered federation issuer — acting without an
        Anthropic-provisioned account or service account.

        - `type: optional "federated_actor"`

          default: federated_actor

        - `provider: Aws or Azure or Gcp or Oidc`

          - `Aws object`

            Asserting party: the AWS account the organization is bound to.

            - `type: optional "aws"`

              default: aws

            - `account_id: string`

            - `signed_principal: string`

              The AWS-signed ARN of the IAM principal that requested the token.

          - `Azure object`

            Asserting party: the Azure subscription the organization is bound to.

            - `type: optional "azure"`

              default: azure

            - `subscription_id: string`

          - `Gcp object`

            Asserting party: the GCP project the organization is bound to.

            - `type: optional "gcp"`

              default: gcp

            - `project_number: string`

          - `Oidc object`

            Asserting party: a customer-registered OIDC federation issuer.

            - `type: optional "oidc"`

              default: oidc

            - `issuer: optional string or null`

              The federation issuer's URL. Null when the presented credential failed verification.

        - `ip_address: optional string or null`

        - `subject: optional string or null`

          The provider's verified identifier for the caller; its form depends on the provider.

        - `user_agent: optional string or null`

      - `AttestedDeviceActor object`

        An attested mobile device authenticated via Apple App Attest.

        - `type: optional "attested_device_actor"`

          default: attested_device_actor

        - `external_client_id: string`

        - `kid_hash: string`

        - `ip_address: optional string or null`

        - `user_agent: optional string or null`

    - `agent_id: string`

      The agent that was updated, e.g. "agent_01HX...".

    - `id: optional string`

      Unique identifier for the activity e.g. 'activity_abcd1234'

    - `created_at: optional string`

      When this activity occurred.

      format: date-time

    - `organization_id: optional string or null`

      Organization ID this activity is associated with

    - `organization_uuid: optional string or null`

      Organization UUID where the activity occurred. Null when the activity is not tied to an organization (for example, login and logout events or calls to the Compliance API).

    - `workspace_id: optional string or null`

      Tagged workspace ID, e.g. "wrkspc_01HX...". Optional because org-scoped credentials may not resolve a workspace at request time.

  - `PlatformAPIKeyCreated object`

    An API key was created.

    - `type: optional "platform_api_key_created"`

      default: platform_api_key_created

    - `actor: APIActor or UserActor or UnauthenticatedUserActor or 9 more`

      - `APIActor object`

        - `type: optional "api_actor"`

          default: api_actor

        - `api_key_id: string`

        - `ip_address: string`

        - `user_agent: string`

      - `UserActor object`

        - `type: optional "user_actor"`

          default: user_actor

        - `email_address: string`

          format: email

        - `ip_address: string`

        - `user_agent: string`

        - `user_id: string`

      - `UnauthenticatedUserActor object`

        - `type: optional "unauthenticated_user_actor"`

          default: unauthenticated_user_actor

        - `ip_address: string`

        - `user_agent: string`

        - `unauthenticated_email_address: optional string or null`

          format: email

      - `AnthropicActor object`

        - `type: optional "anthropic_actor"`

          default: anthropic_actor

        - `email_address: optional string or null`

          format: email

      - `SystemActor object`

        Automated background processing performed by Anthropic systems, acting
        without a user or customer credential.

        - `type: optional "system_actor"`

          default: system_actor

        - `service: optional string or null`

          Name of the automated process that performed the action, when known.

      - `AgentActor object`

        An agent acting under its own identity rather than a user's.

        - `type: optional "agent_actor"`

          default: agent_actor

        - `agent_id: string`

          The agent's ID, such as "cagt_01HX...".

      - `AdminAPIKeyActor object`

        - `type: optional "admin_api_key_actor"`

          default: admin_api_key_actor

        - `admin_api_key_id: string`

        - `ip_address: string`

        - `user_agent: string`

      - `ServiceAccountActor object`

        - `type: optional "service_account_actor"`

          default: service_account_actor

        - `ip_address: string`

        - `service_account_id: string`

        - `user_agent: string`

      - `ScimDirectorySyncActor object`

        - `type: optional "scim_directory_sync_actor"`

          default: scim_directory_sync_actor

        - `directory_id: string`

        - `workos_event_id: string`

        - `idp_connection_type: optional string or null`

      - `FederatedIdentityActor object`

        A federated external workload authenticated via a verified OIDC token.

        Carries the verified issuer, subject, and audience claims from the
        presented JWT.

        - `type: optional "federated_identity_actor"`

          default: federated_identity_actor

        - `issuer: string`

        - `subject: string`

        - `audience: optional array of string`

        - `ip_address: optional string or null`

        - `user_agent: optional string or null`

      - `FederatedActor object`

        An external identity asserted by a trusted provider — a cloud-provider
        gateway or a customer-registered federation issuer — acting without an
        Anthropic-provisioned account or service account.

        - `type: optional "federated_actor"`

          default: federated_actor

        - `provider: Aws or Azure or Gcp or Oidc`

          - `Aws object`

            Asserting party: the AWS account the organization is bound to.

            - `type: optional "aws"`

              default: aws

            - `account_id: string`

            - `signed_principal: string`

              The AWS-signed ARN of the IAM principal that requested the token.

          - `Azure object`

            Asserting party: the Azure subscription the organization is bound to.

            - `type: optional "azure"`

              default: azure

            - `subscription_id: string`

          - `Gcp object`

            Asserting party: the GCP project the organization is bound to.

            - `type: optional "gcp"`

              default: gcp

            - `project_number: string`

          - `Oidc object`

            Asserting party: a customer-registered OIDC federation issuer.

            - `type: optional "oidc"`

              default: oidc

            - `issuer: optional string or null`

              The federation issuer's URL. Null when the presented credential failed verification.

        - `ip_address: optional string or null`

        - `subject: optional string or null`

          The provider's verified identifier for the caller; its form depends on the provider.

        - `user_agent: optional string or null`

      - `AttestedDeviceActor object`

        An attested mobile device authenticated via Apple App Attest.

        - `type: optional "attested_device_actor"`

          default: attested_device_actor

        - `external_client_id: string`

        - `kid_hash: string`

        - `ip_address: optional string or null`

        - `user_agent: optional string or null`

    - `api_key_id: string`

      Tagged ID of the created API key

    - `id: optional string`

      Unique identifier for the activity e.g. 'activity_abcd1234'

    - `created_at: optional string`

      When this activity occurred.

      format: date-time

    - `organization_id: optional string or null`

      Organization ID this activity is associated with

    - `organization_uuid: optional string or null`

      Organization UUID where the activity occurred. Null when the activity is not tied to an organization (for example, login and logout events or calls to the Compliance API).

    - `principal_id: optional string or null`

      For an identity-linked API key, the tagged ID of the user (e.g. "user_01HX...") or service account (e.g. "svac_01HX...") the key acts as. Absent for keys not linked to an identity.

    - `principal_type: optional "service_account" or "unspecified" or "user" or null`

      For an identity-linked API key, the kind of identity the key acts as: "user" or "service_account". Absent for keys not linked to an identity.

      - `"service_account"`

      - `"unspecified"`

      - `"user"`

    - `scope: optional Organization or Workspace or null`

      Where the API key belongs: one workspace (`{"type": "workspace", "workspace_id": "wrkspc_..."}`, with the workspace's ID even when it is the organization's default workspace), or the whole organization (`{"type": "organization"}`) for an identity-linked API key that has no workspace. May be absent on activities recorded before this field was introduced.

      - `Organization object`

        The API key belongs to the whole organization and has no workspace.

        - `type: optional "organization"`

          default: organization

      - `Workspace object`

        The API key belongs to one workspace.

        - `type: optional "workspace"`

          default: workspace

        - `workspace_id: string`

          Tagged ID of the workspace the API key belongs to, including when that is the organization's default workspace.

  - `PlatformAPIKeyUpdated object`

    An API key was updated.

    - `type: optional "platform_api_key_updated"`

      default: platform_api_key_updated

    - `actor: APIActor or UserActor or UnauthenticatedUserActor or 9 more`

      - `APIActor object`

        - `type: optional "api_actor"`

          default: api_actor

        - `api_key_id: string`

        - `ip_address: string`

        - `user_agent: string`

      - `UserActor object`

        - `type: optional "user_actor"`

          default: user_actor

        - `email_address: string`

          format: email

        - `ip_address: string`

        - `user_agent: string`

        - `user_id: string`

      - `UnauthenticatedUserActor object`

        - `type: optional "unauthenticated_user_actor"`

          default: unauthenticated_user_actor

        - `ip_address: string`

        - `user_agent: string`

        - `unauthenticated_email_address: optional string or null`

          format: email

      - `AnthropicActor object`

        - `type: optional "anthropic_actor"`

          default: anthropic_actor

        - `email_address: optional string or null`

          format: email

      - `SystemActor object`

        Automated background processing performed by Anthropic systems, acting
        without a user or customer credential.

        - `type: optional "system_actor"`

          default: system_actor

        - `service: optional string or null`

          Name of the automated process that performed the action, when known.

      - `AgentActor object`

        An agent acting under its own identity rather than a user's.

        - `type: optional "agent_actor"`

          default: agent_actor

        - `agent_id: string`

          The agent's ID, such as "cagt_01HX...".

      - `AdminAPIKeyActor object`

        - `type: optional "admin_api_key_actor"`

          default: admin_api_key_actor

        - `admin_api_key_id: string`

        - `ip_address: string`

        - `user_agent: string`

      - `ServiceAccountActor object`

        - `type: optional "service_account_actor"`

          default: service_account_actor

        - `ip_address: string`

        - `service_account_id: string`

        - `user_agent: string`

      - `ScimDirectorySyncActor object`

        - `type: optional "scim_directory_sync_actor"`

          default: scim_directory_sync_actor

        - `directory_id: string`

        - `workos_event_id: string`

        - `idp_connection_type: optional string or null`

      - `FederatedIdentityActor object`

        A federated external workload authenticated via a verified OIDC token.

        Carries the verified issuer, subject, and audience claims from the
        presented JWT.

        - `type: optional "federated_identity_actor"`

          default: federated_identity_actor

        - `issuer: string`

        - `subject: string`

        - `audience: optional array of string`

        - `ip_address: optional string or null`

        - `user_agent: optional string or null`

      - `FederatedActor object`

        An external identity asserted by a trusted provider — a cloud-provider
        gateway or a customer-registered federation issuer — acting without an
        Anthropic-provisioned account or service account.

        - `type: optional "federated_actor"`

          default: federated_actor

        - `provider: Aws or Azure or Gcp or Oidc`

          - `Aws object`

            Asserting party: the AWS account the organization is bound to.

            - `type: optional "aws"`

              default: aws

            - `account_id: string`

            - `signed_principal: string`

              The AWS-signed ARN of the IAM principal that requested the token.

          - `Azure object`

            Asserting party: the Azure subscription the organization is bound to.

            - `type: optional "azure"`

              default: azure

            - `subscription_id: string`

          - `Gcp object`

            Asserting party: the GCP project the organization is bound to.

            - `type: optional "gcp"`

              default: gcp

            - `project_number: string`

          - `Oidc object`

            Asserting party: a customer-registered OIDC federation issuer.

            - `type: optional "oidc"`

              default: oidc

            - `issuer: optional string or null`

              The federation issuer's URL. Null when the presented credential failed verification.

        - `ip_address: optional string or null`

        - `subject: optional string or null`

          The provider's verified identifier for the caller; its form depends on the provider.

        - `user_agent: optional string or null`

      - `AttestedDeviceActor object`

        An attested mobile device authenticated via Apple App Attest.

        - `type: optional "attested_device_actor"`

          default: attested_device_actor

        - `external_client_id: string`

        - `kid_hash: string`

        - `ip_address: optional string or null`

        - `user_agent: optional string or null`

    - `api_key_id: string`

      Tagged ID of the updated API key

    - `id: optional string`

      Unique identifier for the activity e.g. 'activity_abcd1234'

    - `created_at: optional string`

      When this activity occurred.

      format: date-time

    - `organization_id: optional string or null`

      Organization ID this activity is associated with

    - `organization_uuid: optional string or null`

      Organization UUID where the activity occurred. Null when the activity is not tied to an organization (for example, login and logout events or calls to the Compliance API).

    - `updates: optional array of object`

      The field-level changes applied in this update

      - `type: "name" or "status" or "unspecified" or "workspace"`

        The API key field that changed

        - `"name"`

        - `"status"`

        - `"unspecified"`

        - `"workspace"`

      - `current_value: string`

        Field value immediately after this change

      - `previous_value: string`

        Field value immediately before this change

  - `PlatformAppAttestAuthentication object`

    An attested mobile device attempted to exchange an Apple App Attest assertion for Anthropic API credentials.

    - `type: optional "platform_app_attest_authentication"`

      default: platform_app_attest_authentication

    - `actor: APIActor or UserActor or UnauthenticatedUserActor or 9 more`

      - `APIActor object`

        - `type: optional "api_actor"`

          default: api_actor

        - `api_key_id: string`

        - `ip_address: string`

        - `user_agent: string`

      - `UserActor object`

        - `type: optional "user_actor"`

          default: user_actor

        - `email_address: string`

          format: email

        - `ip_address: string`

        - `user_agent: string`

        - `user_id: string`

      - `UnauthenticatedUserActor object`

        - `type: optional "unauthenticated_user_actor"`

          default: unauthenticated_user_actor

        - `ip_address: string`

        - `user_agent: string`

        - `unauthenticated_email_address: optional string or null`

          format: email

      - `AnthropicActor object`

        - `type: optional "anthropic_actor"`

          default: anthropic_actor

        - `email_address: optional string or null`

          format: email

      - `SystemActor object`

        Automated background processing performed by Anthropic systems, acting
        without a user or customer credential.

        - `type: optional "system_actor"`

          default: system_actor

        - `service: optional string or null`

          Name of the automated process that performed the action, when known.

      - `AgentActor object`

        An agent acting under its own identity rather than a user's.

        - `type: optional "agent_actor"`

          default: agent_actor

        - `agent_id: string`

          The agent's ID, such as "cagt_01HX...".

      - `AdminAPIKeyActor object`

        - `type: optional "admin_api_key_actor"`

          default: admin_api_key_actor

        - `admin_api_key_id: string`

        - `ip_address: string`

        - `user_agent: string`

      - `ServiceAccountActor object`

        - `type: optional "service_account_actor"`

          default: service_account_actor

        - `ip_address: string`

        - `service_account_id: string`

        - `user_agent: string`

      - `ScimDirectorySyncActor object`

        - `type: optional "scim_directory_sync_actor"`

          default: scim_directory_sync_actor

        - `directory_id: string`

        - `workos_event_id: string`

        - `idp_connection_type: optional string or null`

      - `FederatedIdentityActor object`

        A federated external workload authenticated via a verified OIDC token.

        Carries the verified issuer, subject, and audience claims from the
        presented JWT.

        - `type: optional "federated_identity_actor"`

          default: federated_identity_actor

        - `issuer: string`

        - `subject: string`

        - `audience: optional array of string`

        - `ip_address: optional string or null`

        - `user_agent: optional string or null`

      - `FederatedActor object`

        An external identity asserted by a trusted provider — a cloud-provider
        gateway or a customer-registered federation issuer — acting without an
        Anthropic-provisioned account or service account.

        - `type: optional "federated_actor"`

          default: federated_actor

        - `provider: Aws or Azure or Gcp or Oidc`

          - `Aws object`

            Asserting party: the AWS account the organization is bound to.

            - `type: optional "aws"`

              default: aws

            - `account_id: string`

            - `signed_principal: string`

              The AWS-signed ARN of the IAM principal that requested the token.

          - `Azure object`

            Asserting party: the Azure subscription the organization is bound to.

            - `type: optional "azure"`

              default: azure

            - `subscription_id: string`

          - `Gcp object`

            Asserting party: the GCP project the organization is bound to.

            - `type: optional "gcp"`

              default: gcp

            - `project_number: string`

          - `Oidc object`

            Asserting party: a customer-registered OIDC federation issuer.

            - `type: optional "oidc"`

              default: oidc

            - `issuer: optional string or null`

              The federation issuer's URL. Null when the presented credential failed verification.

        - `ip_address: optional string or null`

        - `subject: optional string or null`

          The provider's verified identifier for the caller; its form depends on the provider.

        - `user_agent: optional string or null`

      - `AttestedDeviceActor object`

        An attested mobile device authenticated via Apple App Attest.

        - `type: optional "attested_device_actor"`

          default: attested_device_actor

        - `external_client_id: string`

        - `kid_hash: string`

        - `ip_address: optional string or null`

        - `user_agent: optional string or null`

    - `id: optional string`

      Unique identifier for the activity e.g. 'activity_abcd1234'

    - `created_at: optional string`

      When this activity occurred.

      format: date-time

    - `event_data: optional object or null`

      Details of the authentication attempt.

      - `external_client_id: optional string or null`

        The registered external client the device presented, e.g. "clid_01HXZ4J2N8K5P7R9T3V6W1Y4M0".

      - `kid_hash: optional string or null`

        A truncated hash of the device's attested key identifier.

      - `workspace_id: optional string or null`

        The tagged ID of the workspace the minted token is bound to.

    - `organization_id: optional string or null`

      Organization ID this activity is associated with

    - `organization_uuid: optional string or null`

      Organization UUID where the activity occurred. Null when the activity is not tied to an organization (for example, login and logout events or calls to the Compliance API).

    - `request_id: optional string or null`

      The Anthropic API request identifier for correlation.

    - `status: optional object or null`

      The outcome of the token exchange.

      - `outcome: string`

        Whether the token exchange succeeded or was denied.

      - `reason: optional string or null`

        A short reason code when the exchange did not succeed.

  - `PlatformBillingUpgradedToPrepaid object`

    The organization's API billing was upgraded to the prepaid plan.

    - `type: optional "platform_billing_upgraded_to_prepaid"`

      default: platform_billing_upgraded_to_prepaid

    - `actor: APIActor or UserActor or UnauthenticatedUserActor or 9 more`

      - `APIActor object`

        - `type: optional "api_actor"`

          default: api_actor

        - `api_key_id: string`

        - `ip_address: string`

        - `user_agent: string`

      - `UserActor object`

        - `type: optional "user_actor"`

          default: user_actor

        - `email_address: string`

          format: email

        - `ip_address: string`

        - `user_agent: string`

        - `user_id: string`

      - `UnauthenticatedUserActor object`

        - `type: optional "unauthenticated_user_actor"`

          default: unauthenticated_user_actor

        - `ip_address: string`

        - `user_agent: string`

        - `unauthenticated_email_address: optional string or null`

          format: email

      - `AnthropicActor object`

        - `type: optional "anthropic_actor"`

          default: anthropic_actor

        - `email_address: optional string or null`

          format: email

      - `SystemActor object`

        Automated background processing performed by Anthropic systems, acting
        without a user or customer credential.

        - `type: optional "system_actor"`

          default: system_actor

        - `service: optional string or null`

          Name of the automated process that performed the action, when known.

      - `AgentActor object`

        An agent acting under its own identity rather than a user's.

        - `type: optional "agent_actor"`

          default: agent_actor

        - `agent_id: string`

          The agent's ID, such as "cagt_01HX...".

      - `AdminAPIKeyActor object`

        - `type: optional "admin_api_key_actor"`

          default: admin_api_key_actor

        - `admin_api_key_id: string`

        - `ip_address: string`

        - `user_agent: string`

      - `ServiceAccountActor object`

        - `type: optional "service_account_actor"`

          default: service_account_actor

        - `ip_address: string`

        - `service_account_id: string`

        - `user_agent: string`

      - `ScimDirectorySyncActor object`

        - `type: optional "scim_directory_sync_actor"`

          default: scim_directory_sync_actor

        - `directory_id: string`

        - `workos_event_id: string`

        - `idp_connection_type: optional string or null`

      - `FederatedIdentityActor object`

        A federated external workload authenticated via a verified OIDC token.

        Carries the verified issuer, subject, and audience claims from the
        presented JWT.

        - `type: optional "federated_identity_actor"`

          default: federated_identity_actor

        - `issuer: string`

        - `subject: string`

        - `audience: optional array of string`

        - `ip_address: optional string or null`

        - `user_agent: optional string or null`

      - `FederatedActor object`

        An external identity asserted by a trusted provider — a cloud-provider
        gateway or a customer-registered federation issuer — acting without an
        Anthropic-provisioned account or service account.

        - `type: optional "federated_actor"`

          default: federated_actor

        - `provider: Aws or Azure or Gcp or Oidc`

          - `Aws object`

            Asserting party: the AWS account the organization is bound to.

            - `type: optional "aws"`

              default: aws

            - `account_id: string`

            - `signed_principal: string`

              The AWS-signed ARN of the IAM principal that requested the token.

          - `Azure object`

            Asserting party: the Azure subscription the organization is bound to.

            - `type: optional "azure"`

              default: azure

            - `subscription_id: string`

          - `Gcp object`

            Asserting party: the GCP project the organization is bound to.

            - `type: optional "gcp"`

              default: gcp

            - `project_number: string`

          - `Oidc object`

            Asserting party: a customer-registered OIDC federation issuer.

            - `type: optional "oidc"`

              default: oidc

            - `issuer: optional string or null`

              The federation issuer's URL. Null when the presented credential failed verification.

        - `ip_address: optional string or null`

        - `subject: optional string or null`

          The provider's verified identifier for the caller; its form depends on the provider.

        - `user_agent: optional string or null`

      - `AttestedDeviceActor object`

        An attested mobile device authenticated via Apple App Attest.

        - `type: optional "attested_device_actor"`

          default: attested_device_actor

        - `external_client_id: string`

        - `kid_hash: string`

        - `ip_address: optional string or null`

        - `user_agent: optional string or null`

    - `previous_billing_type: string`

      The organization's billing type before this upgrade, for example "api_evaluation".

    - `id: optional string`

      Unique identifier for the activity e.g. 'activity_abcd1234'

    - `created_at: optional string`

      When this activity occurred.

      format: date-time

    - `organization_id: optional string or null`

      Organization ID this activity is associated with

    - `organization_uuid: optional string or null`

      Organization UUID where the activity occurred. Null when the activity is not tied to an organization (for example, login and logout events or calls to the Compliance API).

  - `PlatformClearanceWorkspaceGrantRequestCleared object`

    A workspace's clearance grant request was removed.

    - `type: optional "platform_clearance_workspace_grant_request_cleared"`

      default: platform_clearance_workspace_grant_request_cleared

    - `actor: APIActor or UserActor or UnauthenticatedUserActor or 9 more`

      - `APIActor object`

        - `type: optional "api_actor"`

          default: api_actor

        - `api_key_id: string`

        - `ip_address: string`

        - `user_agent: string`

      - `UserActor object`

        - `type: optional "user_actor"`

          default: user_actor

        - `email_address: string`

          format: email

        - `ip_address: string`

        - `user_agent: string`

        - `user_id: string`

      - `UnauthenticatedUserActor object`

        - `type: optional "unauthenticated_user_actor"`

          default: unauthenticated_user_actor

        - `ip_address: string`

        - `user_agent: string`

        - `unauthenticated_email_address: optional string or null`

          format: email

      - `AnthropicActor object`

        - `type: optional "anthropic_actor"`

          default: anthropic_actor

        - `email_address: optional string or null`

          format: email

      - `SystemActor object`

        Automated background processing performed by Anthropic systems, acting
        without a user or customer credential.

        - `type: optional "system_actor"`

          default: system_actor

        - `service: optional string or null`

          Name of the automated process that performed the action, when known.

      - `AgentActor object`

        An agent acting under its own identity rather than a user's.

        - `type: optional "agent_actor"`

          default: agent_actor

        - `agent_id: string`

          The agent's ID, such as "cagt_01HX...".

      - `AdminAPIKeyActor object`

        - `type: optional "admin_api_key_actor"`

          default: admin_api_key_actor

        - `admin_api_key_id: string`

        - `ip_address: string`

        - `user_agent: string`

      - `ServiceAccountActor object`

        - `type: optional "service_account_actor"`

          default: service_account_actor

        - `ip_address: string`

        - `service_account_id: string`

        - `user_agent: string`

      - `ScimDirectorySyncActor object`

        - `type: optional "scim_directory_sync_actor"`

          default: scim_directory_sync_actor

        - `directory_id: string`

        - `workos_event_id: string`

        - `idp_connection_type: optional string or null`

      - `FederatedIdentityActor object`

        A federated external workload authenticated via a verified OIDC token.

        Carries the verified issuer, subject, and audience claims from the
        presented JWT.

        - `type: optional "federated_identity_actor"`

          default: federated_identity_actor

        - `issuer: string`

        - `subject: string`

        - `audience: optional array of string`

        - `ip_address: optional string or null`

        - `user_agent: optional string or null`

      - `FederatedActor object`

        An external identity asserted by a trusted provider — a cloud-provider
        gateway or a customer-registered federation issuer — acting without an
        Anthropic-provisioned account or service account.

        - `type: optional "federated_actor"`

          default: federated_actor

        - `provider: Aws or Azure or Gcp or Oidc`

          - `Aws object`

            Asserting party: the AWS account the organization is bound to.

            - `type: optional "aws"`

              default: aws

            - `account_id: string`

            - `signed_principal: string`

              The AWS-signed ARN of the IAM principal that requested the token.

          - `Azure object`

            Asserting party: the Azure subscription the organization is bound to.

            - `type: optional "azure"`

              default: azure

            - `subscription_id: string`

          - `Gcp object`

            Asserting party: the GCP project the organization is bound to.

            - `type: optional "gcp"`

              default: gcp

            - `project_number: string`

          - `Oidc object`

            Asserting party: a customer-registered OIDC federation issuer.

            - `type: optional "oidc"`

              default: oidc

            - `issuer: optional string or null`

              The federation issuer's URL. Null when the presented credential failed verification.

        - `ip_address: optional string or null`

        - `subject: optional string or null`

          The provider's verified identifier for the caller; its form depends on the provider.

        - `user_agent: optional string or null`

      - `AttestedDeviceActor object`

        An attested mobile device authenticated via Apple App Attest.

        - `type: optional "attested_device_actor"`

          default: attested_device_actor

        - `external_client_id: string`

        - `kid_hash: string`

        - `ip_address: optional string or null`

        - `user_agent: optional string or null`

    - `grant_type: string`

      The clearance grant type

    - `workspace_id: string`

      Tagged ID of the workspace

    - `id: optional string`

      Unique identifier for the activity e.g. 'activity_abcd1234'

    - `created_at: optional string`

      When this activity occurred.

      format: date-time

    - `organization_id: optional string or null`

      Organization ID this activity is associated with

    - `organization_uuid: optional string or null`

      Organization UUID where the activity occurred. Null when the activity is not tied to an organization (for example, login and logout events or calls to the Compliance API).

  - `PlatformClearanceWorkspaceGrantRequestSet object`

    A workspace's clearance grant request was created or updated.

    - `type: optional "platform_clearance_workspace_grant_request_set"`

      default: platform_clearance_workspace_grant_request_set

    - `actor: APIActor or UserActor or UnauthenticatedUserActor or 9 more`

      - `APIActor object`

        - `type: optional "api_actor"`

          default: api_actor

        - `api_key_id: string`

        - `ip_address: string`

        - `user_agent: string`

      - `UserActor object`

        - `type: optional "user_actor"`

          default: user_actor

        - `email_address: string`

          format: email

        - `ip_address: string`

        - `user_agent: string`

        - `user_id: string`

      - `UnauthenticatedUserActor object`

        - `type: optional "unauthenticated_user_actor"`

          default: unauthenticated_user_actor

        - `ip_address: string`

        - `user_agent: string`

        - `unauthenticated_email_address: optional string or null`

          format: email

      - `AnthropicActor object`

        - `type: optional "anthropic_actor"`

          default: anthropic_actor

        - `email_address: optional string or null`

          format: email

      - `SystemActor object`

        Automated background processing performed by Anthropic systems, acting
        without a user or customer credential.

        - `type: optional "system_actor"`

          default: system_actor

        - `service: optional string or null`

          Name of the automated process that performed the action, when known.

      - `AgentActor object`

        An agent acting under its own identity rather than a user's.

        - `type: optional "agent_actor"`

          default: agent_actor

        - `agent_id: string`

          The agent's ID, such as "cagt_01HX...".

      - `AdminAPIKeyActor object`

        - `type: optional "admin_api_key_actor"`

          default: admin_api_key_actor

        - `admin_api_key_id: string`

        - `ip_address: string`

        - `user_agent: string`

      - `ServiceAccountActor object`

        - `type: optional "service_account_actor"`

          default: service_account_actor

        - `ip_address: string`

        - `service_account_id: string`

        - `user_agent: string`

      - `ScimDirectorySyncActor object`

        - `type: optional "scim_directory_sync_actor"`

          default: scim_directory_sync_actor

        - `directory_id: string`

        - `workos_event_id: string`

        - `idp_connection_type: optional string or null`

      - `FederatedIdentityActor object`

        A federated external workload authenticated via a verified OIDC token.

        Carries the verified issuer, subject, and audience claims from the
        presented JWT.

        - `type: optional "federated_identity_actor"`

          default: federated_identity_actor

        - `issuer: string`

        - `subject: string`

        - `audience: optional array of string`

        - `ip_address: optional string or null`

        - `user_agent: optional string or null`

      - `FederatedActor object`

        An external identity asserted by a trusted provider — a cloud-provider
        gateway or a customer-registered federation issuer — acting without an
        Anthropic-provisioned account or service account.

        - `type: optional "federated_actor"`

          default: federated_actor

        - `provider: Aws or Azure or Gcp or Oidc`

          - `Aws object`

            Asserting party: the AWS account the organization is bound to.

            - `type: optional "aws"`

              default: aws

            - `account_id: string`

            - `signed_principal: string`

              The AWS-signed ARN of the IAM principal that requested the token.

          - `Azure object`

            Asserting party: the Azure subscription the organization is bound to.

            - `type: optional "azure"`

              default: azure

            - `subscription_id: string`

          - `Gcp object`

            Asserting party: the GCP project the organization is bound to.

            - `type: optional "gcp"`

              default: gcp

            - `project_number: string`

          - `Oidc object`

            Asserting party: a customer-registered OIDC federation issuer.

            - `type: optional "oidc"`

              default: oidc

            - `issuer: optional string or null`

              The federation issuer's URL. Null when the presented credential failed verification.

        - `ip_address: optional string or null`

        - `subject: optional string or null`

          The provider's verified identifier for the caller; its form depends on the provider.

        - `user_agent: optional string or null`

      - `AttestedDeviceActor object`

        An attested mobile device authenticated via Apple App Attest.

        - `type: optional "attested_device_actor"`

          default: attested_device_actor

        - `external_client_id: string`

        - `kid_hash: string`

        - `ip_address: optional string or null`

        - `user_agent: optional string or null`

    - `grant_type: string`

      The clearance grant type

    - `opt_decision: "opt_in" or "opt_out" or "unspecified"`

      Whether the workspace is opted in or out of the grant

      - `"opt_in"`

      - `"opt_out"`

      - `"unspecified"`

    - `workspace_id: string`

      Tagged ID of the workspace

    - `id: optional string`

      Unique identifier for the activity e.g. 'activity_abcd1234'

    - `created_at: optional string`

      When this activity occurred.

      format: date-time

    - `organization_id: optional string or null`

      Organization ID this activity is associated with

    - `organization_uuid: optional string or null`

      Organization UUID where the activity occurred. Null when the activity is not tied to an organization (for example, login and logout events or calls to the Compliance API).

  - `PlatformClearanceWorkspaceProgramRequestCleared object`

    A workspace's clearance program assignment was removed.

    - `type: optional "platform_clearance_workspace_program_request_cleared"`

      default: platform_clearance_workspace_program_request_cleared

    - `actor: APIActor or UserActor or UnauthenticatedUserActor or 9 more`

      - `APIActor object`

        - `type: optional "api_actor"`

          default: api_actor

        - `api_key_id: string`

        - `ip_address: string`

        - `user_agent: string`

      - `UserActor object`

        - `type: optional "user_actor"`

          default: user_actor

        - `email_address: string`

          format: email

        - `ip_address: string`

        - `user_agent: string`

        - `user_id: string`

      - `UnauthenticatedUserActor object`

        - `type: optional "unauthenticated_user_actor"`

          default: unauthenticated_user_actor

        - `ip_address: string`

        - `user_agent: string`

        - `unauthenticated_email_address: optional string or null`

          format: email

      - `AnthropicActor object`

        - `type: optional "anthropic_actor"`

          default: anthropic_actor

        - `email_address: optional string or null`

          format: email

      - `SystemActor object`

        Automated background processing performed by Anthropic systems, acting
        without a user or customer credential.

        - `type: optional "system_actor"`

          default: system_actor

        - `service: optional string or null`

          Name of the automated process that performed the action, when known.

      - `AgentActor object`

        An agent acting under its own identity rather than a user's.

        - `type: optional "agent_actor"`

          default: agent_actor

        - `agent_id: string`

          The agent's ID, such as "cagt_01HX...".

      - `AdminAPIKeyActor object`

        - `type: optional "admin_api_key_actor"`

          default: admin_api_key_actor

        - `admin_api_key_id: string`

        - `ip_address: string`

        - `user_agent: string`

      - `ServiceAccountActor object`

        - `type: optional "service_account_actor"`

          default: service_account_actor

        - `ip_address: string`

        - `service_account_id: string`

        - `user_agent: string`

      - `ScimDirectorySyncActor object`

        - `type: optional "scim_directory_sync_actor"`

          default: scim_directory_sync_actor

        - `directory_id: string`

        - `workos_event_id: string`

        - `idp_connection_type: optional string or null`

      - `FederatedIdentityActor object`

        A federated external workload authenticated via a verified OIDC token.

        Carries the verified issuer, subject, and audience claims from the
        presented JWT.

        - `type: optional "federated_identity_actor"`

          default: federated_identity_actor

        - `issuer: string`

        - `subject: string`

        - `audience: optional array of string`

        - `ip_address: optional string or null`

        - `user_agent: optional string or null`

      - `FederatedActor object`

        An external identity asserted by a trusted provider — a cloud-provider
        gateway or a customer-registered federation issuer — acting without an
        Anthropic-provisioned account or service account.

        - `type: optional "federated_actor"`

          default: federated_actor

        - `provider: Aws or Azure or Gcp or Oidc`

          - `Aws object`

            Asserting party: the AWS account the organization is bound to.

            - `type: optional "aws"`

              default: aws

            - `account_id: string`

            - `signed_principal: string`

              The AWS-signed ARN of the IAM principal that requested the token.

          - `Azure object`

            Asserting party: the Azure subscription the organization is bound to.

            - `type: optional "azure"`

              default: azure

            - `subscription_id: string`

          - `Gcp object`

            Asserting party: the GCP project the organization is bound to.

            - `type: optional "gcp"`

              default: gcp

            - `project_number: string`

          - `Oidc object`

            Asserting party: a customer-registered OIDC federation issuer.

            - `type: optional "oidc"`

              default: oidc

            - `issuer: optional string or null`

              The federation issuer's URL. Null when the presented credential failed verification.

        - `ip_address: optional string or null`

        - `subject: optional string or null`

          The provider's verified identifier for the caller; its form depends on the provider.

        - `user_agent: optional string or null`

      - `AttestedDeviceActor object`

        An attested mobile device authenticated via Apple App Attest.

        - `type: optional "attested_device_actor"`

          default: attested_device_actor

        - `external_client_id: string`

        - `kid_hash: string`

        - `ip_address: optional string or null`

        - `user_agent: optional string or null`

    - `program_slug: string`

      The clearance program's identifier

    - `workspace_id: string`

      Tagged ID of the workspace

    - `id: optional string`

      Unique identifier for the activity e.g. 'activity_abcd1234'

    - `created_at: optional string`

      When this activity occurred.

      format: date-time

    - `organization_id: optional string or null`

      Organization ID this activity is associated with

    - `organization_uuid: optional string or null`

      Organization UUID where the activity occurred. Null when the activity is not tied to an organization (for example, login and logout events or calls to the Compliance API).

  - `PlatformClearanceWorkspaceProgramRequestSet object`

    A workspace's clearance program assignment was created or updated.

    - `type: optional "platform_clearance_workspace_program_request_set"`

      default: platform_clearance_workspace_program_request_set

    - `actor: APIActor or UserActor or UnauthenticatedUserActor or 9 more`

      - `APIActor object`

        - `type: optional "api_actor"`

          default: api_actor

        - `api_key_id: string`

        - `ip_address: string`

        - `user_agent: string`

      - `UserActor object`

        - `type: optional "user_actor"`

          default: user_actor

        - `email_address: string`

          format: email

        - `ip_address: string`

        - `user_agent: string`

        - `user_id: string`

      - `UnauthenticatedUserActor object`

        - `type: optional "unauthenticated_user_actor"`

          default: unauthenticated_user_actor

        - `ip_address: string`

        - `user_agent: string`

        - `unauthenticated_email_address: optional string or null`

          format: email

      - `AnthropicActor object`

        - `type: optional "anthropic_actor"`

          default: anthropic_actor

        - `email_address: optional string or null`

          format: email

      - `SystemActor object`

        Automated background processing performed by Anthropic systems, acting
        without a user or customer credential.

        - `type: optional "system_actor"`

          default: system_actor

        - `service: optional string or null`

          Name of the automated process that performed the action, when known.

      - `AgentActor object`

        An agent acting under its own identity rather than a user's.

        - `type: optional "agent_actor"`

          default: agent_actor

        - `agent_id: string`

          The agent's ID, such as "cagt_01HX...".

      - `AdminAPIKeyActor object`

        - `type: optional "admin_api_key_actor"`

          default: admin_api_key_actor

        - `admin_api_key_id: string`

        - `ip_address: string`

        - `user_agent: string`

      - `ServiceAccountActor object`

        - `type: optional "service_account_actor"`

          default: service_account_actor

        - `ip_address: string`

        - `service_account_id: string`

        - `user_agent: string`

      - `ScimDirectorySyncActor object`

        - `type: optional "scim_directory_sync_actor"`

          default: scim_directory_sync_actor

        - `directory_id: string`

        - `workos_event_id: string`

        - `idp_connection_type: optional string or null`

      - `FederatedIdentityActor object`

        A federated external workload authenticated via a verified OIDC token.

        Carries the verified issuer, subject, and audience claims from the
        presented JWT.

        - `type: optional "federated_identity_actor"`

          default: federated_identity_actor

        - `issuer: string`

        - `subject: string`

        - `audience: optional array of string`

        - `ip_address: optional string or null`

        - `user_agent: optional string or null`

      - `FederatedActor object`

        An external identity asserted by a trusted provider — a cloud-provider
        gateway or a customer-registered federation issuer — acting without an
        Anthropic-provisioned account or service account.

        - `type: optional "federated_actor"`

          default: federated_actor

        - `provider: Aws or Azure or Gcp or Oidc`

          - `Aws object`

            Asserting party: the AWS account the organization is bound to.

            - `type: optional "aws"`

              default: aws

            - `account_id: string`

            - `signed_principal: string`

              The AWS-signed ARN of the IAM principal that requested the token.

          - `Azure object`

            Asserting party: the Azure subscription the organization is bound to.

            - `type: optional "azure"`

              default: azure

            - `subscription_id: string`

          - `Gcp object`

            Asserting party: the GCP project the organization is bound to.

            - `type: optional "gcp"`

              default: gcp

            - `project_number: string`

          - `Oidc object`

            Asserting party: a customer-registered OIDC federation issuer.

            - `type: optional "oidc"`

              default: oidc

            - `issuer: optional string or null`

              The federation issuer's URL. Null when the presented credential failed verification.

        - `ip_address: optional string or null`

        - `subject: optional string or null`

          The provider's verified identifier for the caller; its form depends on the provider.

        - `user_agent: optional string or null`

      - `AttestedDeviceActor object`

        An attested mobile device authenticated via Apple App Attest.

        - `type: optional "attested_device_actor"`

          default: attested_device_actor

        - `external_client_id: string`

        - `kid_hash: string`

        - `ip_address: optional string or null`

        - `user_agent: optional string or null`

    - `opt_decision: "opt_in" or "opt_out" or "unspecified"`

      Whether the workspace is opted in or out of the program

      - `"opt_in"`

      - `"opt_out"`

      - `"unspecified"`

    - `program_slug: string`

      The clearance program's identifier

    - `workspace_id: string`

      Tagged ID of the workspace

    - `id: optional string`

      Unique identifier for the activity e.g. 'activity_abcd1234'

    - `created_at: optional string`

      When this activity occurred.

      format: date-time

    - `organization_id: optional string or null`

      Organization ID this activity is associated with

    - `organization_uuid: optional string or null`

      Organization UUID where the activity occurred. Null when the activity is not tied to an organization (for example, login and logout events or calls to the Compliance API).

  - `PlatformCostReportViewed object`

    The cost report was viewed.

    - `type: optional "platform_cost_report_viewed"`

      default: platform_cost_report_viewed

    - `actor: APIActor or UserActor or UnauthenticatedUserActor or 9 more`

      - `APIActor object`

        - `type: optional "api_actor"`

          default: api_actor

        - `api_key_id: string`

        - `ip_address: string`

        - `user_agent: string`

      - `UserActor object`

        - `type: optional "user_actor"`

          default: user_actor

        - `email_address: string`

          format: email

        - `ip_address: string`

        - `user_agent: string`

        - `user_id: string`

      - `UnauthenticatedUserActor object`

        - `type: optional "unauthenticated_user_actor"`

          default: unauthenticated_user_actor

        - `ip_address: string`

        - `user_agent: string`

        - `unauthenticated_email_address: optional string or null`

          format: email

      - `AnthropicActor object`

        - `type: optional "anthropic_actor"`

          default: anthropic_actor

        - `email_address: optional string or null`

          format: email

      - `SystemActor object`

        Automated background processing performed by Anthropic systems, acting
        without a user or customer credential.

        - `type: optional "system_actor"`

          default: system_actor

        - `service: optional string or null`

          Name of the automated process that performed the action, when known.

      - `AgentActor object`

        An agent acting under its own identity rather than a user's.

        - `type: optional "agent_actor"`

          default: agent_actor

        - `agent_id: string`

          The agent's ID, such as "cagt_01HX...".

      - `AdminAPIKeyActor object`

        - `type: optional "admin_api_key_actor"`

          default: admin_api_key_actor

        - `admin_api_key_id: string`

        - `ip_address: string`

        - `user_agent: string`

      - `ServiceAccountActor object`

        - `type: optional "service_account_actor"`

          default: service_account_actor

        - `ip_address: string`

        - `service_account_id: string`

        - `user_agent: string`

      - `ScimDirectorySyncActor object`

        - `type: optional "scim_directory_sync_actor"`

          default: scim_directory_sync_actor

        - `directory_id: string`

        - `workos_event_id: string`

        - `idp_connection_type: optional string or null`

      - `FederatedIdentityActor object`

        A federated external workload authenticated via a verified OIDC token.

        Carries the verified issuer, subject, and audience claims from the
        presented JWT.

        - `type: optional "federated_identity_actor"`

          default: federated_identity_actor

        - `issuer: string`

        - `subject: string`

        - `audience: optional array of string`

        - `ip_address: optional string or null`

        - `user_agent: optional string or null`

      - `FederatedActor object`

        An external identity asserted by a trusted provider — a cloud-provider
        gateway or a customer-registered federation issuer — acting without an
        Anthropic-provisioned account or service account.

        - `type: optional "federated_actor"`

          default: federated_actor

        - `provider: Aws or Azure or Gcp or Oidc`

          - `Aws object`

            Asserting party: the AWS account the organization is bound to.

            - `type: optional "aws"`

              default: aws

            - `account_id: string`

            - `signed_principal: string`

              The AWS-signed ARN of the IAM principal that requested the token.

          - `Azure object`

            Asserting party: the Azure subscription the organization is bound to.

            - `type: optional "azure"`

              default: azure

            - `subscription_id: string`

          - `Gcp object`

            Asserting party: the GCP project the organization is bound to.

            - `type: optional "gcp"`

              default: gcp

            - `project_number: string`

          - `Oidc object`

            Asserting party: a customer-registered OIDC federation issuer.

            - `type: optional "oidc"`

              default: oidc

            - `issuer: optional string or null`

              The federation issuer's URL. Null when the presented credential failed verification.

        - `ip_address: optional string or null`

        - `subject: optional string or null`

          The provider's verified identifier for the caller; its form depends on the provider.

        - `user_agent: optional string or null`

      - `AttestedDeviceActor object`

        An attested mobile device authenticated via Apple App Attest.

        - `type: optional "attested_device_actor"`

          default: attested_device_actor

        - `external_client_id: string`

        - `kid_hash: string`

        - `ip_address: optional string or null`

        - `user_agent: optional string or null`

    - `id: optional string`

      Unique identifier for the activity e.g. 'activity_abcd1234'

    - `created_at: optional string`

      When this activity occurred.

      format: date-time

    - `organization_id: optional string or null`

      Organization ID this activity is associated with

    - `organization_uuid: optional string or null`

      Organization UUID where the activity occurred. Null when the activity is not tied to an organization (for example, login and logout events or calls to the Compliance API).

  - `PlatformDreamArchived object`

    A Dream (asynchronous memory-consolidation job) was archived.

    - `type: optional "platform_dream_archived"`

      default: platform_dream_archived

    - `actor: APIActor or UserActor or UnauthenticatedUserActor or 9 more`

      - `APIActor object`

        - `type: optional "api_actor"`

          default: api_actor

        - `api_key_id: string`

        - `ip_address: string`

        - `user_agent: string`

      - `UserActor object`

        - `type: optional "user_actor"`

          default: user_actor

        - `email_address: string`

          format: email

        - `ip_address: string`

        - `user_agent: string`

        - `user_id: string`

      - `UnauthenticatedUserActor object`

        - `type: optional "unauthenticated_user_actor"`

          default: unauthenticated_user_actor

        - `ip_address: string`

        - `user_agent: string`

        - `unauthenticated_email_address: optional string or null`

          format: email

      - `AnthropicActor object`

        - `type: optional "anthropic_actor"`

          default: anthropic_actor

        - `email_address: optional string or null`

          format: email

      - `SystemActor object`

        Automated background processing performed by Anthropic systems, acting
        without a user or customer credential.

        - `type: optional "system_actor"`

          default: system_actor

        - `service: optional string or null`

          Name of the automated process that performed the action, when known.

      - `AgentActor object`

        An agent acting under its own identity rather than a user's.

        - `type: optional "agent_actor"`

          default: agent_actor

        - `agent_id: string`

          The agent's ID, such as "cagt_01HX...".

      - `AdminAPIKeyActor object`

        - `type: optional "admin_api_key_actor"`

          default: admin_api_key_actor

        - `admin_api_key_id: string`

        - `ip_address: string`

        - `user_agent: string`

      - `ServiceAccountActor object`

        - `type: optional "service_account_actor"`

          default: service_account_actor

        - `ip_address: string`

        - `service_account_id: string`

        - `user_agent: string`

      - `ScimDirectorySyncActor object`

        - `type: optional "scim_directory_sync_actor"`

          default: scim_directory_sync_actor

        - `directory_id: string`

        - `workos_event_id: string`

        - `idp_connection_type: optional string or null`

      - `FederatedIdentityActor object`

        A federated external workload authenticated via a verified OIDC token.

        Carries the verified issuer, subject, and audience claims from the
        presented JWT.

        - `type: optional "federated_identity_actor"`

          default: federated_identity_actor

        - `issuer: string`

        - `subject: string`

        - `audience: optional array of string`

        - `ip_address: optional string or null`

        - `user_agent: optional string or null`

      - `FederatedActor object`

        An external identity asserted by a trusted provider — a cloud-provider
        gateway or a customer-registered federation issuer — acting without an
        Anthropic-provisioned account or service account.

        - `type: optional "federated_actor"`

          default: federated_actor

        - `provider: Aws or Azure or Gcp or Oidc`

          - `Aws object`

            Asserting party: the AWS account the organization is bound to.

            - `type: optional "aws"`

              default: aws

            - `account_id: string`

            - `signed_principal: string`

              The AWS-signed ARN of the IAM principal that requested the token.

          - `Azure object`

            Asserting party: the Azure subscription the organization is bound to.

            - `type: optional "azure"`

              default: azure

            - `subscription_id: string`

          - `Gcp object`

            Asserting party: the GCP project the organization is bound to.

            - `type: optional "gcp"`

              default: gcp

            - `project_number: string`

          - `Oidc object`

            Asserting party: a customer-registered OIDC federation issuer.

            - `type: optional "oidc"`

              default: oidc

            - `issuer: optional string or null`

              The federation issuer's URL. Null when the presented credential failed verification.

        - `ip_address: optional string or null`

        - `subject: optional string or null`

          The provider's verified identifier for the caller; its form depends on the provider.

        - `user_agent: optional string or null`

      - `AttestedDeviceActor object`

        An attested mobile device authenticated via Apple App Attest.

        - `type: optional "attested_device_actor"`

          default: attested_device_actor

        - `external_client_id: string`

        - `kid_hash: string`

        - `ip_address: optional string or null`

        - `user_agent: optional string or null`

    - `dream_id: string`

      Tagged dream ID, e.g. "drm_01HX...".

    - `id: optional string`

      Unique identifier for the activity e.g. 'activity_abcd1234'

    - `created_at: optional string`

      When this activity occurred.

      format: date-time

    - `organization_id: optional string or null`

      Organization ID this activity is associated with

    - `organization_uuid: optional string or null`

      Organization UUID where the activity occurred. Null when the activity is not tied to an organization (for example, login and logout events or calls to the Compliance API).

    - `workspace_id: optional string or null`

      Tagged ID of the workspace the dream belongs to, e.g. "wrkspc_01HX...". For organization-scoped credentials this is the organization's default workspace.

  - `PlatformDreamCancelled object`

    A Dream (asynchronous memory-consolidation job) was cancelled before it completed.

    - `type: optional "platform_dream_cancelled"`

      default: platform_dream_cancelled

    - `actor: APIActor or UserActor or UnauthenticatedUserActor or 9 more`

      - `APIActor object`

        - `type: optional "api_actor"`

          default: api_actor

        - `api_key_id: string`

        - `ip_address: string`

        - `user_agent: string`

      - `UserActor object`

        - `type: optional "user_actor"`

          default: user_actor

        - `email_address: string`

          format: email

        - `ip_address: string`

        - `user_agent: string`

        - `user_id: string`

      - `UnauthenticatedUserActor object`

        - `type: optional "unauthenticated_user_actor"`

          default: unauthenticated_user_actor

        - `ip_address: string`

        - `user_agent: string`

        - `unauthenticated_email_address: optional string or null`

          format: email

      - `AnthropicActor object`

        - `type: optional "anthropic_actor"`

          default: anthropic_actor

        - `email_address: optional string or null`

          format: email

      - `SystemActor object`

        Automated background processing performed by Anthropic systems, acting
        without a user or customer credential.

        - `type: optional "system_actor"`

          default: system_actor

        - `service: optional string or null`

          Name of the automated process that performed the action, when known.

      - `AgentActor object`

        An agent acting under its own identity rather than a user's.

        - `type: optional "agent_actor"`

          default: agent_actor

        - `agent_id: string`

          The agent's ID, such as "cagt_01HX...".

      - `AdminAPIKeyActor object`

        - `type: optional "admin_api_key_actor"`

          default: admin_api_key_actor

        - `admin_api_key_id: string`

        - `ip_address: string`

        - `user_agent: string`

      - `ServiceAccountActor object`

        - `type: optional "service_account_actor"`

          default: service_account_actor

        - `ip_address: string`

        - `service_account_id: string`

        - `user_agent: string`

      - `ScimDirectorySyncActor object`

        - `type: optional "scim_directory_sync_actor"`

          default: scim_directory_sync_actor

        - `directory_id: string`

        - `workos_event_id: string`

        - `idp_connection_type: optional string or null`

      - `FederatedIdentityActor object`

        A federated external workload authenticated via a verified OIDC token.

        Carries the verified issuer, subject, and audience claims from the
        presented JWT.

        - `type: optional "federated_identity_actor"`

          default: federated_identity_actor

        - `issuer: string`

        - `subject: string`

        - `audience: optional array of string`

        - `ip_address: optional string or null`

        - `user_agent: optional string or null`

      - `FederatedActor object`

        An external identity asserted by a trusted provider — a cloud-provider
        gateway or a customer-registered federation issuer — acting without an
        Anthropic-provisioned account or service account.

        - `type: optional "federated_actor"`

          default: federated_actor

        - `provider: Aws or Azure or Gcp or Oidc`

          - `Aws object`

            Asserting party: the AWS account the organization is bound to.

            - `type: optional "aws"`

              default: aws

            - `account_id: string`

            - `signed_principal: string`

              The AWS-signed ARN of the IAM principal that requested the token.

          - `Azure object`

            Asserting party: the Azure subscription the organization is bound to.

            - `type: optional "azure"`

              default: azure

            - `subscription_id: string`

          - `Gcp object`

            Asserting party: the GCP project the organization is bound to.

            - `type: optional "gcp"`

              default: gcp

            - `project_number: string`

          - `Oidc object`

            Asserting party: a customer-registered OIDC federation issuer.

            - `type: optional "oidc"`

              default: oidc

            - `issuer: optional string or null`

              The federation issuer's URL. Null when the presented credential failed verification.

        - `ip_address: optional string or null`

        - `subject: optional string or null`

          The provider's verified identifier for the caller; its form depends on the provider.

        - `user_agent: optional string or null`

      - `AttestedDeviceActor object`

        An attested mobile device authenticated via Apple App Attest.

        - `type: optional "attested_device_actor"`

          default: attested_device_actor

        - `external_client_id: string`

        - `kid_hash: string`

        - `ip_address: optional string or null`

        - `user_agent: optional string or null`

    - `dream_id: string`

      Tagged dream ID, e.g. "drm_01HX...".

    - `id: optional string`

      Unique identifier for the activity e.g. 'activity_abcd1234'

    - `created_at: optional string`

      When this activity occurred.

      format: date-time

    - `organization_id: optional string or null`

      Organization ID this activity is associated with

    - `organization_uuid: optional string or null`

      Organization UUID where the activity occurred. Null when the activity is not tied to an organization (for example, login and logout events or calls to the Compliance API).

    - `workspace_id: optional string or null`

      Tagged ID of the workspace the dream belongs to, e.g. "wrkspc_01HX...". For organization-scoped credentials this is the organization's default workspace.

  - `PlatformDreamCreated object`

    A Dream (asynchronous memory-consolidation job) was created.

    - `type: optional "platform_dream_created"`

      default: platform_dream_created

    - `actor: APIActor or UserActor or UnauthenticatedUserActor or 9 more`

      - `APIActor object`

        - `type: optional "api_actor"`

          default: api_actor

        - `api_key_id: string`

        - `ip_address: string`

        - `user_agent: string`

      - `UserActor object`

        - `type: optional "user_actor"`

          default: user_actor

        - `email_address: string`

          format: email

        - `ip_address: string`

        - `user_agent: string`

        - `user_id: string`

      - `UnauthenticatedUserActor object`

        - `type: optional "unauthenticated_user_actor"`

          default: unauthenticated_user_actor

        - `ip_address: string`

        - `user_agent: string`

        - `unauthenticated_email_address: optional string or null`

          format: email

      - `AnthropicActor object`

        - `type: optional "anthropic_actor"`

          default: anthropic_actor

        - `email_address: optional string or null`

          format: email

      - `SystemActor object`

        Automated background processing performed by Anthropic systems, acting
        without a user or customer credential.

        - `type: optional "system_actor"`

          default: system_actor

        - `service: optional string or null`

          Name of the automated process that performed the action, when known.

      - `AgentActor object`

        An agent acting under its own identity rather than a user's.

        - `type: optional "agent_actor"`

          default: agent_actor

        - `agent_id: string`

          The agent's ID, such as "cagt_01HX...".

      - `AdminAPIKeyActor object`

        - `type: optional "admin_api_key_actor"`

          default: admin_api_key_actor

        - `admin_api_key_id: string`

        - `ip_address: string`

        - `user_agent: string`

      - `ServiceAccountActor object`

        - `type: optional "service_account_actor"`

          default: service_account_actor

        - `ip_address: string`

        - `service_account_id: string`

        - `user_agent: string`

      - `ScimDirectorySyncActor object`

        - `type: optional "scim_directory_sync_actor"`

          default: scim_directory_sync_actor

        - `directory_id: string`

        - `workos_event_id: string`

        - `idp_connection_type: optional string or null`

      - `FederatedIdentityActor object`

        A federated external workload authenticated via a verified OIDC token.

        Carries the verified issuer, subject, and audience claims from the
        presented JWT.

        - `type: optional "federated_identity_actor"`

          default: federated_identity_actor

        - `issuer: string`

        - `subject: string`

        - `audience: optional array of string`

        - `ip_address: optional string or null`

        - `user_agent: optional string or null`

      - `FederatedActor object`

        An external identity asserted by a trusted provider — a cloud-provider
        gateway or a customer-registered federation issuer — acting without an
        Anthropic-provisioned account or service account.

        - `type: optional "federated_actor"`

          default: federated_actor

        - `provider: Aws or Azure or Gcp or Oidc`

          - `Aws object`

            Asserting party: the AWS account the organization is bound to.

            - `type: optional "aws"`

              default: aws

            - `account_id: string`

            - `signed_principal: string`

              The AWS-signed ARN of the IAM principal that requested the token.

          - `Azure object`

            Asserting party: the Azure subscription the organization is bound to.

            - `type: optional "azure"`

              default: azure

            - `subscription_id: string`

          - `Gcp object`

            Asserting party: the GCP project the organization is bound to.

            - `type: optional "gcp"`

              default: gcp

            - `project_number: string`

          - `Oidc object`

            Asserting party: a customer-registered OIDC federation issuer.

            - `type: optional "oidc"`

              default: oidc

            - `issuer: optional string or null`

              The federation issuer's URL. Null when the presented credential failed verification.

        - `ip_address: optional string or null`

        - `subject: optional string or null`

          The provider's verified identifier for the caller; its form depends on the provider.

        - `user_agent: optional string or null`

      - `AttestedDeviceActor object`

        An attested mobile device authenticated via Apple App Attest.

        - `type: optional "attested_device_actor"`

          default: attested_device_actor

        - `external_client_id: string`

        - `kid_hash: string`

        - `ip_address: optional string or null`

        - `user_agent: optional string or null`

    - `dream_id: string`

      Tagged dream ID, e.g. "drm_01HX...".

    - `id: optional string`

      Unique identifier for the activity e.g. 'activity_abcd1234'

    - `created_at: optional string`

      When this activity occurred.

      format: date-time

    - `organization_id: optional string or null`

      Organization ID this activity is associated with

    - `organization_uuid: optional string or null`

      Organization UUID where the activity occurred. Null when the activity is not tied to an organization (for example, login and logout events or calls to the Compliance API).

    - `workspace_id: optional string or null`

      Tagged ID of the workspace the dream belongs to, e.g. "wrkspc_01HX...". For organization-scoped credentials this is the organization's default workspace.

  - `PlatformFederatedAuthentication object`

    A federated workload identity attempted to exchange an OIDC token for Anthropic API credentials, or an OAuth app attempted to authenticate with a token from its identity provider.

    - `type: optional "platform_federated_authentication"`

      default: platform_federated_authentication

    - `actor: APIActor or UserActor or UnauthenticatedUserActor or 9 more`

      - `APIActor object`

        - `type: optional "api_actor"`

          default: api_actor

        - `api_key_id: string`

        - `ip_address: string`

        - `user_agent: string`

      - `UserActor object`

        - `type: optional "user_actor"`

          default: user_actor

        - `email_address: string`

          format: email

        - `ip_address: string`

        - `user_agent: string`

        - `user_id: string`

      - `UnauthenticatedUserActor object`

        - `type: optional "unauthenticated_user_actor"`

          default: unauthenticated_user_actor

        - `ip_address: string`

        - `user_agent: string`

        - `unauthenticated_email_address: optional string or null`

          format: email

      - `AnthropicActor object`

        - `type: optional "anthropic_actor"`

          default: anthropic_actor

        - `email_address: optional string or null`

          format: email

      - `SystemActor object`

        Automated background processing performed by Anthropic systems, acting
        without a user or customer credential.

        - `type: optional "system_actor"`

          default: system_actor

        - `service: optional string or null`

          Name of the automated process that performed the action, when known.

      - `AgentActor object`

        An agent acting under its own identity rather than a user's.

        - `type: optional "agent_actor"`

          default: agent_actor

        - `agent_id: string`

          The agent's ID, such as "cagt_01HX...".

      - `AdminAPIKeyActor object`

        - `type: optional "admin_api_key_actor"`

          default: admin_api_key_actor

        - `admin_api_key_id: string`

        - `ip_address: string`

        - `user_agent: string`

      - `ServiceAccountActor object`

        - `type: optional "service_account_actor"`

          default: service_account_actor

        - `ip_address: string`

        - `service_account_id: string`

        - `user_agent: string`

      - `ScimDirectorySyncActor object`

        - `type: optional "scim_directory_sync_actor"`

          default: scim_directory_sync_actor

        - `directory_id: string`

        - `workos_event_id: string`

        - `idp_connection_type: optional string or null`

      - `FederatedIdentityActor object`

        A federated external workload authenticated via a verified OIDC token.

        Carries the verified issuer, subject, and audience claims from the
        presented JWT.

        - `type: optional "federated_identity_actor"`

          default: federated_identity_actor

        - `issuer: string`

        - `subject: string`

        - `audience: optional array of string`

        - `ip_address: optional string or null`

        - `user_agent: optional string or null`

      - `FederatedActor object`

        An external identity asserted by a trusted provider — a cloud-provider
        gateway or a customer-registered federation issuer — acting without an
        Anthropic-provisioned account or service account.

        - `type: optional "federated_actor"`

          default: federated_actor

        - `provider: Aws or Azure or Gcp or Oidc`

          - `Aws object`

            Asserting party: the AWS account the organization is bound to.

            - `type: optional "aws"`

              default: aws

            - `account_id: string`

            - `signed_principal: string`

              The AWS-signed ARN of the IAM principal that requested the token.

          - `Azure object`

            Asserting party: the Azure subscription the organization is bound to.

            - `type: optional "azure"`

              default: azure

            - `subscription_id: string`

          - `Gcp object`

            Asserting party: the GCP project the organization is bound to.

            - `type: optional "gcp"`

              default: gcp

            - `project_number: string`

          - `Oidc object`

            Asserting party: a customer-registered OIDC federation issuer.

            - `type: optional "oidc"`

              default: oidc

            - `issuer: optional string or null`

              The federation issuer's URL. Null when the presented credential failed verification.

        - `ip_address: optional string or null`

        - `subject: optional string or null`

          The provider's verified identifier for the caller; its form depends on the provider.

        - `user_agent: optional string or null`

      - `AttestedDeviceActor object`

        An attested mobile device authenticated via Apple App Attest.

        - `type: optional "attested_device_actor"`

          default: attested_device_actor

        - `external_client_id: string`

        - `kid_hash: string`

        - `ip_address: optional string or null`

        - `user_agent: optional string or null`

    - `id: optional string`

      Unique identifier for the activity e.g. 'activity_abcd1234'

    - `created_at: optional string`

      When this activity occurred.

      format: date-time

    - `event_data: optional object or null`

      Details of the authentication attempt.

      - `federation_rule_id: optional string or null`

        The federation rule that matched the request, e.g. "fdrl_01HXZ4J2N8K5P7R9T3V6W1Y4M0".

      - `issuer_id: optional string or null`

        The registered identity issuer for the request, e.g. "fdis_01HXZ4H5M3K8P1R7T9V2W6Y4N0".

      - `oauth_app_id: optional string or null`

        The OAuth app the caller requested to authenticate as, e.g. "clid_01HXZ4...". Absent when the caller was not authenticating as an OAuth app.

      - `oidc_token: optional object or null`

        Details of the presented OIDC token.

        - `claims: optional map[unknown] or null`

          The verified claims from the presented OIDC token.

        - `jti: optional string or null`

          The presented token's unique identifier (its `jti` claim).

      - `requested_service_account_id: optional string or null`

        The service account the caller requested to authenticate as, e.g. "svac_01HXZ4...".

    - `organization_id: optional string or null`

      Organization ID this activity is associated with

    - `organization_uuid: optional string or null`

      Organization UUID where the activity occurred. Null when the activity is not tied to an organization (for example, login and logout events or calls to the Compliance API).

    - `request_id: optional string or null`

      The Anthropic API request identifier for correlation, e.g. "req_01HXZ4K7M9P2QR5T8V6W3Y1N0B".

    - `resources: optional array of object`

      The resources involved in the exchange.

      - `type: string`

        The kind of resource involved in the exchange.

      - `id: string`

        The identifier of the resource involved in the exchange.

    - `status: optional object or null`

      The outcome of the token exchange.

      - `outcome: string`

        Whether the token exchange succeeded or was denied. For an OAuth app's attempt, "success" means that the app authenticated, not that credentials were issued.

      - `detail: optional string or null`

        A human-readable explanation when the exchange did not succeed. May contain values copied verbatim from the presented token's header (e.g. kid, alg) and error text; treat as caller-supplied free text.

      - `reason: optional string or null`

        A short reason code when the exchange did not succeed.

  - `PlatformFederationIssuerArchived object`

    An OIDC federation issuer was archived.

    - `type: optional "platform_federation_issuer_archived"`

      default: platform_federation_issuer_archived

    - `actor: APIActor or UserActor or UnauthenticatedUserActor or 9 more`

      - `APIActor object`

        - `type: optional "api_actor"`

          default: api_actor

        - `api_key_id: string`

        - `ip_address: string`

        - `user_agent: string`

      - `UserActor object`

        - `type: optional "user_actor"`

          default: user_actor

        - `email_address: string`

          format: email

        - `ip_address: string`

        - `user_agent: string`

        - `user_id: string`

      - `UnauthenticatedUserActor object`

        - `type: optional "unauthenticated_user_actor"`

          default: unauthenticated_user_actor

        - `ip_address: string`

        - `user_agent: string`

        - `unauthenticated_email_address: optional string or null`

          format: email

      - `AnthropicActor object`

        - `type: optional "anthropic_actor"`

          default: anthropic_actor

        - `email_address: optional string or null`

          format: email

      - `SystemActor object`

        Automated background processing performed by Anthropic systems, acting
        without a user or customer credential.

        - `type: optional "system_actor"`

          default: system_actor

        - `service: optional string or null`

          Name of the automated process that performed the action, when known.

      - `AgentActor object`

        An agent acting under its own identity rather than a user's.

        - `type: optional "agent_actor"`

          default: agent_actor

        - `agent_id: string`

          The agent's ID, such as "cagt_01HX...".

      - `AdminAPIKeyActor object`

        - `type: optional "admin_api_key_actor"`

          default: admin_api_key_actor

        - `admin_api_key_id: string`

        - `ip_address: string`

        - `user_agent: string`

      - `ServiceAccountActor object`

        - `type: optional "service_account_actor"`

          default: service_account_actor

        - `ip_address: string`

        - `service_account_id: string`

        - `user_agent: string`

      - `ScimDirectorySyncActor object`

        - `type: optional "scim_directory_sync_actor"`

          default: scim_directory_sync_actor

        - `directory_id: string`

        - `workos_event_id: string`

        - `idp_connection_type: optional string or null`

      - `FederatedIdentityActor object`

        A federated external workload authenticated via a verified OIDC token.

        Carries the verified issuer, subject, and audience claims from the
        presented JWT.

        - `type: optional "federated_identity_actor"`

          default: federated_identity_actor

        - `issuer: string`

        - `subject: string`

        - `audience: optional array of string`

        - `ip_address: optional string or null`

        - `user_agent: optional string or null`

      - `FederatedActor object`

        An external identity asserted by a trusted provider — a cloud-provider
        gateway or a customer-registered federation issuer — acting without an
        Anthropic-provisioned account or service account.

        - `type: optional "federated_actor"`

          default: federated_actor

        - `provider: Aws or Azure or Gcp or Oidc`

          - `Aws object`

            Asserting party: the AWS account the organization is bound to.

            - `type: optional "aws"`

              default: aws

            - `account_id: string`

            - `signed_principal: string`

              The AWS-signed ARN of the IAM principal that requested the token.

          - `Azure object`

            Asserting party: the Azure subscription the organization is bound to.

            - `type: optional "azure"`

              default: azure

            - `subscription_id: string`

          - `Gcp object`

            Asserting party: the GCP project the organization is bound to.

            - `type: optional "gcp"`

              default: gcp

            - `project_number: string`

          - `Oidc object`

            Asserting party: a customer-registered OIDC federation issuer.

            - `type: optional "oidc"`

              default: oidc

            - `issuer: optional string or null`

              The federation issuer's URL. Null when the presented credential failed verification.

        - `ip_address: optional string or null`

        - `subject: optional string or null`

          The provider's verified identifier for the caller; its form depends on the provider.

        - `user_agent: optional string or null`

      - `AttestedDeviceActor object`

        An attested mobile device authenticated via Apple App Attest.

        - `type: optional "attested_device_actor"`

          default: attested_device_actor

        - `external_client_id: string`

        - `kid_hash: string`

        - `ip_address: optional string or null`

        - `user_agent: optional string or null`

    - `federation_issuer_id: string`

      Tagged ID of the archived issuer

    - `id: optional string`

      Unique identifier for the activity e.g. 'activity_abcd1234'

    - `created_at: optional string`

      When this activity occurred.

      format: date-time

    - `organization_id: optional string or null`

      Organization ID this activity is associated with

    - `organization_uuid: optional string or null`

      Organization UUID where the activity occurred. Null when the activity is not tied to an organization (for example, login and logout events or calls to the Compliance API).

  - `PlatformFederationIssuerCreated object`

    An OIDC federation issuer was created, registering an external identity provider that federation rules can trust for workload authentication.

    - `type: optional "platform_federation_issuer_created"`

      default: platform_federation_issuer_created

    - `actor: APIActor or UserActor or UnauthenticatedUserActor or 9 more`

      - `APIActor object`

        - `type: optional "api_actor"`

          default: api_actor

        - `api_key_id: string`

        - `ip_address: string`

        - `user_agent: string`

      - `UserActor object`

        - `type: optional "user_actor"`

          default: user_actor

        - `email_address: string`

          format: email

        - `ip_address: string`

        - `user_agent: string`

        - `user_id: string`

      - `UnauthenticatedUserActor object`

        - `type: optional "unauthenticated_user_actor"`

          default: unauthenticated_user_actor

        - `ip_address: string`

        - `user_agent: string`

        - `unauthenticated_email_address: optional string or null`

          format: email

      - `AnthropicActor object`

        - `type: optional "anthropic_actor"`

          default: anthropic_actor

        - `email_address: optional string or null`

          format: email

      - `SystemActor object`

        Automated background processing performed by Anthropic systems, acting
        without a user or customer credential.

        - `type: optional "system_actor"`

          default: system_actor

        - `service: optional string or null`

          Name of the automated process that performed the action, when known.

      - `AgentActor object`

        An agent acting under its own identity rather than a user's.

        - `type: optional "agent_actor"`

          default: agent_actor

        - `agent_id: string`

          The agent's ID, such as "cagt_01HX...".

      - `AdminAPIKeyActor object`

        - `type: optional "admin_api_key_actor"`

          default: admin_api_key_actor

        - `admin_api_key_id: string`

        - `ip_address: string`

        - `user_agent: string`

      - `ServiceAccountActor object`

        - `type: optional "service_account_actor"`

          default: service_account_actor

        - `ip_address: string`

        - `service_account_id: string`

        - `user_agent: string`

      - `ScimDirectorySyncActor object`

        - `type: optional "scim_directory_sync_actor"`

          default: scim_directory_sync_actor

        - `directory_id: string`

        - `workos_event_id: string`

        - `idp_connection_type: optional string or null`

      - `FederatedIdentityActor object`

        A federated external workload authenticated via a verified OIDC token.

        Carries the verified issuer, subject, and audience claims from the
        presented JWT.

        - `type: optional "federated_identity_actor"`

          default: federated_identity_actor

        - `issuer: string`

        - `subject: string`

        - `audience: optional array of string`

        - `ip_address: optional string or null`

        - `user_agent: optional string or null`

      - `FederatedActor object`

        An external identity asserted by a trusted provider — a cloud-provider
        gateway or a customer-registered federation issuer — acting without an
        Anthropic-provisioned account or service account.

        - `type: optional "federated_actor"`

          default: federated_actor

        - `provider: Aws or Azure or Gcp or Oidc`

          - `Aws object`

            Asserting party: the AWS account the organization is bound to.

            - `type: optional "aws"`

              default: aws

            - `account_id: string`

            - `signed_principal: string`

              The AWS-signed ARN of the IAM principal that requested the token.

          - `Azure object`

            Asserting party: the Azure subscription the organization is bound to.

            - `type: optional "azure"`

              default: azure

            - `subscription_id: string`

          - `Gcp object`

            Asserting party: the GCP project the organization is bound to.

            - `type: optional "gcp"`

              default: gcp

            - `project_number: string`

          - `Oidc object`

            Asserting party: a customer-registered OIDC federation issuer.

            - `type: optional "oidc"`

              default: oidc

            - `issuer: optional string or null`

              The federation issuer's URL. Null when the presented credential failed verification.

        - `ip_address: optional string or null`

        - `subject: optional string or null`

          The provider's verified identifier for the caller; its form depends on the provider.

        - `user_agent: optional string or null`

      - `AttestedDeviceActor object`

        An attested mobile device authenticated via Apple App Attest.

        - `type: optional "attested_device_actor"`

          default: attested_device_actor

        - `external_client_id: string`

        - `kid_hash: string`

        - `ip_address: optional string or null`

        - `user_agent: optional string or null`

    - `federation_issuer_id: string`

      Tagged ID of the created issuer, e.g. "fdis_..."

    - `issuer_url: string`

      URL of the external OIDC identity provider that was registered

    - `jwks_source: string`

      How the issuer's token-signing keys are obtained — typically "discovery" (the issuer's OIDC discovery document), "explicit_url" (a fixed JWKS URL), or "inline" (keys supplied directly at registration). An unrecognized source is recorded verbatim.

    - `id: optional string`

      Unique identifier for the activity e.g. 'activity_abcd1234'

    - `created_at: optional string`

      When this activity occurred.

      format: date-time

    - `discovery_base: optional string or null`

      Base URL for the OIDC discovery document, if a custom base was registered. Only present when jwks_source is "discovery".

    - `jwks_url: optional string or null`

      The fixed URL where the issuer publishes its token-signing keys. Only present when jwks_source is "explicit_url".

    - `organization_id: optional string or null`

      Organization ID this activity is associated with

    - `organization_uuid: optional string or null`

      Organization UUID where the activity occurred. Null when the activity is not tied to an organization (for example, login and logout events or calls to the Compliance API).

  - `PlatformFederationIssuerUpdated object`

    An OIDC federation issuer was updated.

    - `type: optional "platform_federation_issuer_updated"`

      default: platform_federation_issuer_updated

    - `actor: APIActor or UserActor or UnauthenticatedUserActor or 9 more`

      - `APIActor object`

        - `type: optional "api_actor"`

          default: api_actor

        - `api_key_id: string`

        - `ip_address: string`

        - `user_agent: string`

      - `UserActor object`

        - `type: optional "user_actor"`

          default: user_actor

        - `email_address: string`

          format: email

        - `ip_address: string`

        - `user_agent: string`

        - `user_id: string`

      - `UnauthenticatedUserActor object`

        - `type: optional "unauthenticated_user_actor"`

          default: unauthenticated_user_actor

        - `ip_address: string`

        - `user_agent: string`

        - `unauthenticated_email_address: optional string or null`

          format: email

      - `AnthropicActor object`

        - `type: optional "anthropic_actor"`

          default: anthropic_actor

        - `email_address: optional string or null`

          format: email

      - `SystemActor object`

        Automated background processing performed by Anthropic systems, acting
        without a user or customer credential.

        - `type: optional "system_actor"`

          default: system_actor

        - `service: optional string or null`

          Name of the automated process that performed the action, when known.

      - `AgentActor object`

        An agent acting under its own identity rather than a user's.

        - `type: optional "agent_actor"`

          default: agent_actor

        - `agent_id: string`

          The agent's ID, such as "cagt_01HX...".

      - `AdminAPIKeyActor object`

        - `type: optional "admin_api_key_actor"`

          default: admin_api_key_actor

        - `admin_api_key_id: string`

        - `ip_address: string`

        - `user_agent: string`

      - `ServiceAccountActor object`

        - `type: optional "service_account_actor"`

          default: service_account_actor

        - `ip_address: string`

        - `service_account_id: string`

        - `user_agent: string`

      - `ScimDirectorySyncActor object`

        - `type: optional "scim_directory_sync_actor"`

          default: scim_directory_sync_actor

        - `directory_id: string`

        - `workos_event_id: string`

        - `idp_connection_type: optional string or null`

      - `FederatedIdentityActor object`

        A federated external workload authenticated via a verified OIDC token.

        Carries the verified issuer, subject, and audience claims from the
        presented JWT.

        - `type: optional "federated_identity_actor"`

          default: federated_identity_actor

        - `issuer: string`

        - `subject: string`

        - `audience: optional array of string`

        - `ip_address: optional string or null`

        - `user_agent: optional string or null`

      - `FederatedActor object`

        An external identity asserted by a trusted provider — a cloud-provider
        gateway or a customer-registered federation issuer — acting without an
        Anthropic-provisioned account or service account.

        - `type: optional "federated_actor"`

          default: federated_actor

        - `provider: Aws or Azure or Gcp or Oidc`

          - `Aws object`

            Asserting party: the AWS account the organization is bound to.

            - `type: optional "aws"`

              default: aws

            - `account_id: string`

            - `signed_principal: string`

              The AWS-signed ARN of the IAM principal that requested the token.

          - `Azure object`

            Asserting party: the Azure subscription the organization is bound to.

            - `type: optional "azure"`

              default: azure

            - `subscription_id: string`

          - `Gcp object`

            Asserting party: the GCP project the organization is bound to.

            - `type: optional "gcp"`

              default: gcp

            - `project_number: string`

          - `Oidc object`

            Asserting party: a customer-registered OIDC federation issuer.

            - `type: optional "oidc"`

              default: oidc

            - `issuer: optional string or null`

              The federation issuer's URL. Null when the presented credential failed verification.

        - `ip_address: optional string or null`

        - `subject: optional string or null`

          The provider's verified identifier for the caller; its form depends on the provider.

        - `user_agent: optional string or null`

      - `AttestedDeviceActor object`

        An attested mobile device authenticated via Apple App Attest.

        - `type: optional "attested_device_actor"`

          default: attested_device_actor

        - `external_client_id: string`

        - `kid_hash: string`

        - `ip_address: optional string or null`

        - `user_agent: optional string or null`

    - `federation_issuer_id: string`

      Tagged ID of the updated issuer

    - `id: optional string`

      Unique identifier for the activity e.g. 'activity_abcd1234'

    - `created_at: optional string`

      When this activity occurred.

      format: date-time

    - `organization_id: optional string or null`

      Organization ID this activity is associated with

    - `organization_uuid: optional string or null`

      Organization UUID where the activity occurred. Null when the activity is not tied to an organization (for example, login and logout events or calls to the Compliance API).

    - `updates: optional array of object`

      The field-level changes applied in this update

      - `type: "ca_cert_pem_sha256" or "check_jti" or "discovery_base" or 8 more`

        The OIDC federation issuer field that changed

        - `"ca_cert_pem_sha256"`

        - `"check_jti"`

        - `"discovery_base"`

        - `"issuer_url"`

        - `"jwks_keys_sha256"`

        - `"jwks_polling_disabled_at"`

        - `"jwks_source"`

        - `"jwks_url"`

        - `"max_jwt_lifetime_seconds"`

        - `"name"`

        - `"unspecified"`

      - `current_value: string`

        Field value immediately after this change

      - `previous_value: string`

        Field value immediately before this change

  - `PlatformFederationRuleArchived object`

    An OIDC federation rule was archived.

    - `type: optional "platform_federation_rule_archived"`

      default: platform_federation_rule_archived

    - `actor: APIActor or UserActor or UnauthenticatedUserActor or 9 more`

      - `APIActor object`

        - `type: optional "api_actor"`

          default: api_actor

        - `api_key_id: string`

        - `ip_address: string`

        - `user_agent: string`

      - `UserActor object`

        - `type: optional "user_actor"`

          default: user_actor

        - `email_address: string`

          format: email

        - `ip_address: string`

        - `user_agent: string`

        - `user_id: string`

      - `UnauthenticatedUserActor object`

        - `type: optional "unauthenticated_user_actor"`

          default: unauthenticated_user_actor

        - `ip_address: string`

        - `user_agent: string`

        - `unauthenticated_email_address: optional string or null`

          format: email

      - `AnthropicActor object`

        - `type: optional "anthropic_actor"`

          default: anthropic_actor

        - `email_address: optional string or null`

          format: email

      - `SystemActor object`

        Automated background processing performed by Anthropic systems, acting
        without a user or customer credential.

        - `type: optional "system_actor"`

          default: system_actor

        - `service: optional string or null`

          Name of the automated process that performed the action, when known.

      - `AgentActor object`

        An agent acting under its own identity rather than a user's.

        - `type: optional "agent_actor"`

          default: agent_actor

        - `agent_id: string`

          The agent's ID, such as "cagt_01HX...".

      - `AdminAPIKeyActor object`

        - `type: optional "admin_api_key_actor"`

          default: admin_api_key_actor

        - `admin_api_key_id: string`

        - `ip_address: string`

        - `user_agent: string`

      - `ServiceAccountActor object`

        - `type: optional "service_account_actor"`

          default: service_account_actor

        - `ip_address: string`

        - `service_account_id: string`

        - `user_agent: string`

      - `ScimDirectorySyncActor object`

        - `type: optional "scim_directory_sync_actor"`

          default: scim_directory_sync_actor

        - `directory_id: string`

        - `workos_event_id: string`

        - `idp_connection_type: optional string or null`

      - `FederatedIdentityActor object`

        A federated external workload authenticated via a verified OIDC token.

        Carries the verified issuer, subject, and audience claims from the
        presented JWT.

        - `type: optional "federated_identity_actor"`

          default: federated_identity_actor

        - `issuer: string`

        - `subject: string`

        - `audience: optional array of string`

        - `ip_address: optional string or null`

        - `user_agent: optional string or null`

      - `FederatedActor object`

        An external identity asserted by a trusted provider — a cloud-provider
        gateway or a customer-registered federation issuer — acting without an
        Anthropic-provisioned account or service account.

        - `type: optional "federated_actor"`

          default: federated_actor

        - `provider: Aws or Azure or Gcp or Oidc`

          - `Aws object`

            Asserting party: the AWS account the organization is bound to.

            - `type: optional "aws"`

              default: aws

            - `account_id: string`

            - `signed_principal: string`

              The AWS-signed ARN of the IAM principal that requested the token.

          - `Azure object`

            Asserting party: the Azure subscription the organization is bound to.

            - `type: optional "azure"`

              default: azure

            - `subscription_id: string`

          - `Gcp object`

            Asserting party: the GCP project the organization is bound to.

            - `type: optional "gcp"`

              default: gcp

            - `project_number: string`

          - `Oidc object`

            Asserting party: a customer-registered OIDC federation issuer.

            - `type: optional "oidc"`

              default: oidc

            - `issuer: optional string or null`

              The federation issuer's URL. Null when the presented credential failed verification.

        - `ip_address: optional string or null`

        - `subject: optional string or null`

          The provider's verified identifier for the caller; its form depends on the provider.

        - `user_agent: optional string or null`

      - `AttestedDeviceActor object`

        An attested mobile device authenticated via Apple App Attest.

        - `type: optional "attested_device_actor"`

          default: attested_device_actor

        - `external_client_id: string`

        - `kid_hash: string`

        - `ip_address: optional string or null`

        - `user_agent: optional string or null`

    - `federation_rule_id: string`

      Tagged ID of the archived rule

    - `id: optional string`

      Unique identifier for the activity e.g. 'activity_abcd1234'

    - `created_at: optional string`

      When this activity occurred.

      format: date-time

    - `organization_id: optional string or null`

      Organization ID this activity is associated with

    - `organization_uuid: optional string or null`

      Organization UUID where the activity occurred. Null when the activity is not tied to an organization (for example, login and logout events or calls to the Compliance API).

  - `PlatformFederationRuleCreated object`

    An OIDC federation rule was created, allowing tokens from a federation issuer to authenticate as a service account, a user or an OAuth app. Rules may additionally match on token claims or a condition expression, which are not included in this event.

    - `type: optional "platform_federation_rule_created"`

      default: platform_federation_rule_created

    - `actor: APIActor or UserActor or UnauthenticatedUserActor or 9 more`

      - `APIActor object`

        - `type: optional "api_actor"`

          default: api_actor

        - `api_key_id: string`

        - `ip_address: string`

        - `user_agent: string`

      - `UserActor object`

        - `type: optional "user_actor"`

          default: user_actor

        - `email_address: string`

          format: email

        - `ip_address: string`

        - `user_agent: string`

        - `user_id: string`

      - `UnauthenticatedUserActor object`

        - `type: optional "unauthenticated_user_actor"`

          default: unauthenticated_user_actor

        - `ip_address: string`

        - `user_agent: string`

        - `unauthenticated_email_address: optional string or null`

          format: email

      - `AnthropicActor object`

        - `type: optional "anthropic_actor"`

          default: anthropic_actor

        - `email_address: optional string or null`

          format: email

      - `SystemActor object`

        Automated background processing performed by Anthropic systems, acting
        without a user or customer credential.

        - `type: optional "system_actor"`

          default: system_actor

        - `service: optional string or null`

          Name of the automated process that performed the action, when known.

      - `AgentActor object`

        An agent acting under its own identity rather than a user's.

        - `type: optional "agent_actor"`

          default: agent_actor

        - `agent_id: string`

          The agent's ID, such as "cagt_01HX...".

      - `AdminAPIKeyActor object`

        - `type: optional "admin_api_key_actor"`

          default: admin_api_key_actor

        - `admin_api_key_id: string`

        - `ip_address: string`

        - `user_agent: string`

      - `ServiceAccountActor object`

        - `type: optional "service_account_actor"`

          default: service_account_actor

        - `ip_address: string`

        - `service_account_id: string`

        - `user_agent: string`

      - `ScimDirectorySyncActor object`

        - `type: optional "scim_directory_sync_actor"`

          default: scim_directory_sync_actor

        - `directory_id: string`

        - `workos_event_id: string`

        - `idp_connection_type: optional string or null`

      - `FederatedIdentityActor object`

        A federated external workload authenticated via a verified OIDC token.

        Carries the verified issuer, subject, and audience claims from the
        presented JWT.

        - `type: optional "federated_identity_actor"`

          default: federated_identity_actor

        - `issuer: string`

        - `subject: string`

        - `audience: optional array of string`

        - `ip_address: optional string or null`

        - `user_agent: optional string or null`

      - `FederatedActor object`

        An external identity asserted by a trusted provider — a cloud-provider
        gateway or a customer-registered federation issuer — acting without an
        Anthropic-provisioned account or service account.

        - `type: optional "federated_actor"`

          default: federated_actor

        - `provider: Aws or Azure or Gcp or Oidc`

          - `Aws object`

            Asserting party: the AWS account the organization is bound to.

            - `type: optional "aws"`

              default: aws

            - `account_id: string`

            - `signed_principal: string`

              The AWS-signed ARN of the IAM principal that requested the token.

          - `Azure object`

            Asserting party: the Azure subscription the organization is bound to.

            - `type: optional "azure"`

              default: azure

            - `subscription_id: string`

          - `Gcp object`

            Asserting party: the GCP project the organization is bound to.

            - `type: optional "gcp"`

              default: gcp

            - `project_number: string`

          - `Oidc object`

            Asserting party: a customer-registered OIDC federation issuer.

            - `type: optional "oidc"`

              default: oidc

            - `issuer: optional string or null`

              The federation issuer's URL. Null when the presented credential failed verification.

        - `ip_address: optional string or null`

        - `subject: optional string or null`

          The provider's verified identifier for the caller; its form depends on the provider.

        - `user_agent: optional string or null`

      - `AttestedDeviceActor object`

        An attested mobile device authenticated via Apple App Attest.

        - `type: optional "attested_device_actor"`

          default: attested_device_actor

        - `external_client_id: string`

        - `kid_hash: string`

        - `ip_address: optional string or null`

        - `user_agent: optional string or null`

    - `applies_to_all_workspaces: boolean`

      Whether the rule applies to all workspaces in the organization.

    - `federation_issuer_id: string`

      Tagged ID of the federation issuer the rule trusts

    - `federation_rule_id: string`

      Tagged ID of the created rule, e.g. "fdrl_..."

    - `oauth_scope: string`

      Space-separated OAuth scopes that tokens minted through the rule carry, e.g. "workspace:inference" or "org:admin". Empty when target_type is "oauth_app": such a rule issues no tokens.

    - `target_type: string`

      What the rule authenticates as — typically "service_account", "user" or "oauth_app". An unrecognized kind is recorded verbatim.

    - `id: optional string`

      Unique identifier for the activity e.g. 'activity_abcd1234'

    - `created_at: optional string`

      When this activity occurred.

      format: date-time

    - `match_audience: optional string or null`

      Token audience the rule matches, if one was set.

    - `match_subject_prefix: optional string or null`

      Matcher for the token's `sub` claim, if one was set: exact match unless the value ends with `*`, which makes it a prefix match. An empty value matches any subject. Example: "repo:acme/*".

    - `oauth_app_id: optional string or null`

      Tagged ID of the OAuth app the rule targets, e.g. "clid_...". Only present when target_type is "oauth_app".

    - `organization_id: optional string or null`

      Organization ID this activity is associated with

    - `organization_uuid: optional string or null`

      Organization UUID where the activity occurred. Null when the activity is not tied to an organization (for example, login and logout events or calls to the Compliance API).

    - `target_id: optional string or null`

      Tagged ID of the service account the rule authenticates as, e.g. "svac_...". Absent when target_type is "user": user rules identify the target by token-claim lookup rather than a fixed ID. Also absent when target_type is "oauth_app": oauth_app_id names the app.

    - `target_lookup_attr: optional string or null`

      Name of the rule attribute whose value resolves the target user. Only present when target_type is "user".

    - `workspace_id: optional string or null`

      Tagged ID of the workspace the rule references, if one was set. May be set alongside applies_to_all_workspaces, which takes precedence: the rule then covers every workspace in the organization.

  - `PlatformFederationRuleUpdated object`

    An OIDC federation rule was updated.

    - `type: optional "platform_federation_rule_updated"`

      default: platform_federation_rule_updated

    - `actor: APIActor or UserActor or UnauthenticatedUserActor or 9 more`

      - `APIActor object`

        - `type: optional "api_actor"`

          default: api_actor

        - `api_key_id: string`

        - `ip_address: string`

        - `user_agent: string`

      - `UserActor object`

        - `type: optional "user_actor"`

          default: user_actor

        - `email_address: string`

          format: email

        - `ip_address: string`

        - `user_agent: string`

        - `user_id: string`

      - `UnauthenticatedUserActor object`

        - `type: optional "unauthenticated_user_actor"`

          default: unauthenticated_user_actor

        - `ip_address: string`

        - `user_agent: string`

        - `unauthenticated_email_address: optional string or null`

          format: email

      - `AnthropicActor object`

        - `type: optional "anthropic_actor"`

          default: anthropic_actor

        - `email_address: optional string or null`

          format: email

      - `SystemActor object`

        Automated background processing performed by Anthropic systems, acting
        without a user or customer credential.

        - `type: optional "system_actor"`

          default: system_actor

        - `service: optional string or null`

          Name of the automated process that performed the action, when known.

      - `AgentActor object`

        An agent acting under its own identity rather than a user's.

        - `type: optional "agent_actor"`

          default: agent_actor

        - `agent_id: string`

          The agent's ID, such as "cagt_01HX...".

      - `AdminAPIKeyActor object`

        - `type: optional "admin_api_key_actor"`

          default: admin_api_key_actor

        - `admin_api_key_id: string`

        - `ip_address: string`

        - `user_agent: string`

      - `ServiceAccountActor object`

        - `type: optional "service_account_actor"`

          default: service_account_actor

        - `ip_address: string`

        - `service_account_id: string`

        - `user_agent: string`

      - `ScimDirectorySyncActor object`

        - `type: optional "scim_directory_sync_actor"`

          default: scim_directory_sync_actor

        - `directory_id: string`

        - `workos_event_id: string`

        - `idp_connection_type: optional string or null`

      - `FederatedIdentityActor object`

        A federated external workload authenticated via a verified OIDC token.

        Carries the verified issuer, subject, and audience claims from the
        presented JWT.

        - `type: optional "federated_identity_actor"`

          default: federated_identity_actor

        - `issuer: string`

        - `subject: string`

        - `audience: optional array of string`

        - `ip_address: optional string or null`

        - `user_agent: optional string or null`

      - `FederatedActor object`

        An external identity asserted by a trusted provider — a cloud-provider
        gateway or a customer-registered federation issuer — acting without an
        Anthropic-provisioned account or service account.

        - `type: optional "federated_actor"`

          default: federated_actor

        - `provider: Aws or Azure or Gcp or Oidc`

          - `Aws object`

            Asserting party: the AWS account the organization is bound to.

            - `type: optional "aws"`

              default: aws

            - `account_id: string`

            - `signed_principal: string`

              The AWS-signed ARN of the IAM principal that requested the token.

          - `Azure object`

            Asserting party: the Azure subscription the organization is bound to.

            - `type: optional "azure"`

              default: azure

            - `subscription_id: string`

          - `Gcp object`

            Asserting party: the GCP project the organization is bound to.

            - `type: optional "gcp"`

              default: gcp

            - `project_number: string`

          - `Oidc object`

            Asserting party: a customer-registered OIDC federation issuer.

            - `type: optional "oidc"`

              default: oidc

            - `issuer: optional string or null`

              The federation issuer's URL. Null when the presented credential failed verification.

        - `ip_address: optional string or null`

        - `subject: optional string or null`

          The provider's verified identifier for the caller; its form depends on the provider.

        - `user_agent: optional string or null`

      - `AttestedDeviceActor object`

        An attested mobile device authenticated via Apple App Attest.

        - `type: optional "attested_device_actor"`

          default: attested_device_actor

        - `external_client_id: string`

        - `kid_hash: string`

        - `ip_address: optional string or null`

        - `user_agent: optional string or null`

    - `federation_rule_id: string`

      Tagged ID of the updated rule

    - `id: optional string`

      Unique identifier for the activity e.g. 'activity_abcd1234'

    - `created_at: optional string`

      When this activity occurred.

      format: date-time

    - `organization_id: optional string or null`

      Organization ID this activity is associated with

    - `organization_uuid: optional string or null`

      Organization UUID where the activity occurred. Null when the activity is not tied to an organization (for example, login and logout events or calls to the Compliance API).

    - `updates: optional array of object`

      The field-level changes applied in this update

      - `type: "applies_to_all_workspaces" or "attributes" or "description" or 12 more`

        The OIDC federation rule field that changed

        - `"applies_to_all_workspaces"`

        - `"attributes"`

        - `"description"`

        - `"match_audience"`

        - `"match_claims"`

        - `"match_condition"`

        - `"match_subject_prefix"`

        - `"name"`

        - `"oauth_scope"`

        - `"target_id"`

        - `"target_lookup_attr"`

        - `"target_type"`

        - `"token_lifetime_seconds"`

        - `"unspecified"`

        - `"workspace_id"`

      - `current_value: string`

        Field value immediately after this change

      - `previous_value: string`

        Field value immediately before this change

  - `PlatformFederationRuleWorkspaceAdded object`

    A federation rule was enabled for a workspace.

    - `type: optional "platform_federation_rule_workspace_added"`

      default: platform_federation_rule_workspace_added

    - `actor: APIActor or UserActor or UnauthenticatedUserActor or 9 more`

      - `APIActor object`

        - `type: optional "api_actor"`

          default: api_actor

        - `api_key_id: string`

        - `ip_address: string`

        - `user_agent: string`

      - `UserActor object`

        - `type: optional "user_actor"`

          default: user_actor

        - `email_address: string`

          format: email

        - `ip_address: string`

        - `user_agent: string`

        - `user_id: string`

      - `UnauthenticatedUserActor object`

        - `type: optional "unauthenticated_user_actor"`

          default: unauthenticated_user_actor

        - `ip_address: string`

        - `user_agent: string`

        - `unauthenticated_email_address: optional string or null`

          format: email

      - `AnthropicActor object`

        - `type: optional "anthropic_actor"`

          default: anthropic_actor

        - `email_address: optional string or null`

          format: email

      - `SystemActor object`

        Automated background processing performed by Anthropic systems, acting
        without a user or customer credential.

        - `type: optional "system_actor"`

          default: system_actor

        - `service: optional string or null`

          Name of the automated process that performed the action, when known.

      - `AgentActor object`

        An agent acting under its own identity rather than a user's.

        - `type: optional "agent_actor"`

          default: agent_actor

        - `agent_id: string`

          The agent's ID, such as "cagt_01HX...".

      - `AdminAPIKeyActor object`

        - `type: optional "admin_api_key_actor"`

          default: admin_api_key_actor

        - `admin_api_key_id: string`

        - `ip_address: string`

        - `user_agent: string`

      - `ServiceAccountActor object`

        - `type: optional "service_account_actor"`

          default: service_account_actor

        - `ip_address: string`

        - `service_account_id: string`

        - `user_agent: string`

      - `ScimDirectorySyncActor object`

        - `type: optional "scim_directory_sync_actor"`

          default: scim_directory_sync_actor

        - `directory_id: string`

        - `workos_event_id: string`

        - `idp_connection_type: optional string or null`

      - `FederatedIdentityActor object`

        A federated external workload authenticated via a verified OIDC token.

        Carries the verified issuer, subject, and audience claims from the
        presented JWT.

        - `type: optional "federated_identity_actor"`

          default: federated_identity_actor

        - `issuer: string`

        - `subject: string`

        - `audience: optional array of string`

        - `ip_address: optional string or null`

        - `user_agent: optional string or null`

      - `FederatedActor object`

        An external identity asserted by a trusted provider — a cloud-provider
        gateway or a customer-registered federation issuer — acting without an
        Anthropic-provisioned account or service account.

        - `type: optional "federated_actor"`

          default: federated_actor

        - `provider: Aws or Azure or Gcp or Oidc`

          - `Aws object`

            Asserting party: the AWS account the organization is bound to.

            - `type: optional "aws"`

              default: aws

            - `account_id: string`

            - `signed_principal: string`

              The AWS-signed ARN of the IAM principal that requested the token.

          - `Azure object`

            Asserting party: the Azure subscription the organization is bound to.

            - `type: optional "azure"`

              default: azure

            - `subscription_id: string`

          - `Gcp object`

            Asserting party: the GCP project the organization is bound to.

            - `type: optional "gcp"`

              default: gcp

            - `project_number: string`

          - `Oidc object`

            Asserting party: a customer-registered OIDC federation issuer.

            - `type: optional "oidc"`

              default: oidc

            - `issuer: optional string or null`

              The federation issuer's URL. Null when the presented credential failed verification.

        - `ip_address: optional string or null`

        - `subject: optional string or null`

          The provider's verified identifier for the caller; its form depends on the provider.

        - `user_agent: optional string or null`

      - `AttestedDeviceActor object`

        An attested mobile device authenticated via Apple App Attest.

        - `type: optional "attested_device_actor"`

          default: attested_device_actor

        - `external_client_id: string`

        - `kid_hash: string`

        - `ip_address: optional string or null`

        - `user_agent: optional string or null`

    - `federation_rule_id: string`

      Tagged ID of the federation rule

    - `workspace_id: string`

      Tagged ID of the workspace the rule was enabled for

    - `id: optional string`

      Unique identifier for the activity e.g. 'activity_abcd1234'

    - `created_at: optional string`

      When this activity occurred.

      format: date-time

    - `organization_id: optional string or null`

      Organization ID this activity is associated with

    - `organization_uuid: optional string or null`

      Organization UUID where the activity occurred. Null when the activity is not tied to an organization (for example, login and logout events or calls to the Compliance API).

  - `PlatformFederationRuleWorkspaceRemoved object`

    A federation rule was disabled for a workspace.

    - `type: optional "platform_federation_rule_workspace_removed"`

      default: platform_federation_rule_workspace_removed

    - `actor: APIActor or UserActor or UnauthenticatedUserActor or 9 more`

      - `APIActor object`

        - `type: optional "api_actor"`

          default: api_actor

        - `api_key_id: string`

        - `ip_address: string`

        - `user_agent: string`

      - `UserActor object`

        - `type: optional "user_actor"`

          default: user_actor

        - `email_address: string`

          format: email

        - `ip_address: string`

        - `user_agent: string`

        - `user_id: string`

      - `UnauthenticatedUserActor object`

        - `type: optional "unauthenticated_user_actor"`

          default: unauthenticated_user_actor

        - `ip_address: string`

        - `user_agent: string`

        - `unauthenticated_email_address: optional string or null`

          format: email

      - `AnthropicActor object`

        - `type: optional "anthropic_actor"`

          default: anthropic_actor

        - `email_address: optional string or null`

          format: email

      - `SystemActor object`

        Automated background processing performed by Anthropic systems, acting
        without a user or customer credential.

        - `type: optional "system_actor"`

          default: system_actor

        - `service: optional string or null`

          Name of the automated process that performed the action, when known.

      - `AgentActor object`

        An agent acting under its own identity rather than a user's.

        - `type: optional "agent_actor"`

          default: agent_actor

        - `agent_id: string`

          The agent's ID, such as "cagt_01HX...".

      - `AdminAPIKeyActor object`

        - `type: optional "admin_api_key_actor"`

          default: admin_api_key_actor

        - `admin_api_key_id: string`

        - `ip_address: string`

        - `user_agent: string`

      - `ServiceAccountActor object`

        - `type: optional "service_account_actor"`

          default: service_account_actor

        - `ip_address: string`

        - `service_account_id: string`

        - `user_agent: string`

      - `ScimDirectorySyncActor object`

        - `type: optional "scim_directory_sync_actor"`

          default: scim_directory_sync_actor

        - `directory_id: string`

        - `workos_event_id: string`

        - `idp_connection_type: optional string or null`

      - `FederatedIdentityActor object`

        A federated external workload authenticated via a verified OIDC token.

        Carries the verified issuer, subject, and audience claims from the
        presented JWT.

        - `type: optional "federated_identity_actor"`

          default: federated_identity_actor

        - `issuer: string`

        - `subject: string`

        - `audience: optional array of string`

        - `ip_address: optional string or null`

        - `user_agent: optional string or null`

      - `FederatedActor object`

        An external identity asserted by a trusted provider — a cloud-provider
        gateway or a customer-registered federation issuer — acting without an
        Anthropic-provisioned account or service account.

        - `type: optional "federated_actor"`

          default: federated_actor

        - `provider: Aws or Azure or Gcp or Oidc`

          - `Aws object`

            Asserting party: the AWS account the organization is bound to.

            - `type: optional "aws"`

              default: aws

            - `account_id: string`

            - `signed_principal: string`

              The AWS-signed ARN of the IAM principal that requested the token.

          - `Azure object`

            Asserting party: the Azure subscription the organization is bound to.

            - `type: optional "azure"`

              default: azure

            - `subscription_id: string`

          - `Gcp object`

            Asserting party: the GCP project the organization is bound to.

            - `type: optional "gcp"`

              default: gcp

            - `project_number: string`

          - `Oidc object`

            Asserting party: a customer-registered OIDC federation issuer.

            - `type: optional "oidc"`

              default: oidc

            - `issuer: optional string or null`

              The federation issuer's URL. Null when the presented credential failed verification.

        - `ip_address: optional string or null`

        - `subject: optional string or null`

          The provider's verified identifier for the caller; its form depends on the provider.

        - `user_agent: optional string or null`

      - `AttestedDeviceActor object`

        An attested mobile device authenticated via Apple App Attest.

        - `type: optional "attested_device_actor"`

          default: attested_device_actor

        - `external_client_id: string`

        - `kid_hash: string`

        - `ip_address: optional string or null`

        - `user_agent: optional string or null`

    - `federation_rule_id: string`

      Tagged ID of the federation rule

    - `workspace_id: string`

      Tagged ID of the workspace the rule was disabled for

    - `id: optional string`

      Unique identifier for the activity e.g. 'activity_abcd1234'

    - `created_at: optional string`

      When this activity occurred.

      format: date-time

    - `organization_id: optional string or null`

      Organization ID this activity is associated with

    - `organization_uuid: optional string or null`

      Organization UUID where the activity occurred. Null when the activity is not tied to an organization (for example, login and logout events or calls to the Compliance API).

  - `PlatformFileContentDownloaded object`

    Activity logged when file content is downloaded via GET /v1/files/{file_id}/content.

    - `type: optional "platform_file_content_downloaded"`

      default: platform_file_content_downloaded

    - `actor: APIActor or UserActor or UnauthenticatedUserActor or 9 more`

      - `APIActor object`

        - `type: optional "api_actor"`

          default: api_actor

        - `api_key_id: string`

        - `ip_address: string`

        - `user_agent: string`

      - `UserActor object`

        - `type: optional "user_actor"`

          default: user_actor

        - `email_address: string`

          format: email

        - `ip_address: string`

        - `user_agent: string`

        - `user_id: string`

      - `UnauthenticatedUserActor object`

        - `type: optional "unauthenticated_user_actor"`

          default: unauthenticated_user_actor

        - `ip_address: string`

        - `user_agent: string`

        - `unauthenticated_email_address: optional string or null`

          format: email

      - `AnthropicActor object`

        - `type: optional "anthropic_actor"`

          default: anthropic_actor

        - `email_address: optional string or null`

          format: email

      - `SystemActor object`

        Automated background processing performed by Anthropic systems, acting
        without a user or customer credential.

        - `type: optional "system_actor"`

          default: system_actor

        - `service: optional string or null`

          Name of the automated process that performed the action, when known.

      - `AgentActor object`

        An agent acting under its own identity rather than a user's.

        - `type: optional "agent_actor"`

          default: agent_actor

        - `agent_id: string`

          The agent's ID, such as "cagt_01HX...".

      - `AdminAPIKeyActor object`

        - `type: optional "admin_api_key_actor"`

          default: admin_api_key_actor

        - `admin_api_key_id: string`

        - `ip_address: string`

        - `user_agent: string`

      - `ServiceAccountActor object`

        - `type: optional "service_account_actor"`

          default: service_account_actor

        - `ip_address: string`

        - `service_account_id: string`

        - `user_agent: string`

      - `ScimDirectorySyncActor object`

        - `type: optional "scim_directory_sync_actor"`

          default: scim_directory_sync_actor

        - `directory_id: string`

        - `workos_event_id: string`

        - `idp_connection_type: optional string or null`

      - `FederatedIdentityActor object`

        A federated external workload authenticated via a verified OIDC token.

        Carries the verified issuer, subject, and audience claims from the
        presented JWT.

        - `type: optional "federated_identity_actor"`

          default: federated_identity_actor

        - `issuer: string`

        - `subject: string`

        - `audience: optional array of string`

        - `ip_address: optional string or null`

        - `user_agent: optional string or null`

      - `FederatedActor object`

        An external identity asserted by a trusted provider — a cloud-provider
        gateway or a customer-registered federation issuer — acting without an
        Anthropic-provisioned account or service account.

        - `type: optional "federated_actor"`

          default: federated_actor

        - `provider: Aws or Azure or Gcp or Oidc`

          - `Aws object`

            Asserting party: the AWS account the organization is bound to.

            - `type: optional "aws"`

              default: aws

            - `account_id: string`

            - `signed_principal: string`

              The AWS-signed ARN of the IAM principal that requested the token.

          - `Azure object`

            Asserting party: the Azure subscription the organization is bound to.

            - `type: optional "azure"`

              default: azure

            - `subscription_id: string`

          - `Gcp object`

            Asserting party: the GCP project the organization is bound to.

            - `type: optional "gcp"`

              default: gcp

            - `project_number: string`

          - `Oidc object`

            Asserting party: a customer-registered OIDC federation issuer.

            - `type: optional "oidc"`

              default: oidc

            - `issuer: optional string or null`

              The federation issuer's URL. Null when the presented credential failed verification.

        - `ip_address: optional string or null`

        - `subject: optional string or null`

          The provider's verified identifier for the caller; its form depends on the provider.

        - `user_agent: optional string or null`

      - `AttestedDeviceActor object`

        An attested mobile device authenticated via Apple App Attest.

        - `type: optional "attested_device_actor"`

          default: attested_device_actor

        - `external_client_id: string`

        - `kid_hash: string`

        - `ip_address: optional string or null`

        - `user_agent: optional string or null`

    - `file_id: string`

      The tagged ID of the downloaded file

    - `id: optional string`

      Unique identifier for the activity e.g. 'activity_abcd1234'

    - `created_at: optional string`

      When this activity occurred.

      format: date-time

    - `organization_id: optional string or null`

      Organization ID this activity is associated with

    - `organization_uuid: optional string or null`

      Organization UUID where the activity occurred. Null when the activity is not tied to an organization (for example, login and logout events or calls to the Compliance API).

  - `PlatformFileDeleted object`

    Activity logged when a file is deleted via DELETE /v1/files/{file_id}.

    - `type: optional "platform_file_deleted"`

      default: platform_file_deleted

    - `actor: APIActor or UserActor or UnauthenticatedUserActor or 9 more`

      - `APIActor object`

        - `type: optional "api_actor"`

          default: api_actor

        - `api_key_id: string`

        - `ip_address: string`

        - `user_agent: string`

      - `UserActor object`

        - `type: optional "user_actor"`

          default: user_actor

        - `email_address: string`

          format: email

        - `ip_address: string`

        - `user_agent: string`

        - `user_id: string`

      - `UnauthenticatedUserActor object`

        - `type: optional "unauthenticated_user_actor"`

          default: unauthenticated_user_actor

        - `ip_address: string`

        - `user_agent: string`

        - `unauthenticated_email_address: optional string or null`

          format: email

      - `AnthropicActor object`

        - `type: optional "anthropic_actor"`

          default: anthropic_actor

        - `email_address: optional string or null`

          format: email

      - `SystemActor object`

        Automated background processing performed by Anthropic systems, acting
        without a user or customer credential.

        - `type: optional "system_actor"`

          default: system_actor

        - `service: optional string or null`

          Name of the automated process that performed the action, when known.

      - `AgentActor object`

        An agent acting under its own identity rather than a user's.

        - `type: optional "agent_actor"`

          default: agent_actor

        - `agent_id: string`

          The agent's ID, such as "cagt_01HX...".

      - `AdminAPIKeyActor object`

        - `type: optional "admin_api_key_actor"`

          default: admin_api_key_actor

        - `admin_api_key_id: string`

        - `ip_address: string`

        - `user_agent: string`

      - `ServiceAccountActor object`

        - `type: optional "service_account_actor"`

          default: service_account_actor

        - `ip_address: string`

        - `service_account_id: string`

        - `user_agent: string`

      - `ScimDirectorySyncActor object`

        - `type: optional "scim_directory_sync_actor"`

          default: scim_directory_sync_actor

        - `directory_id: string`

        - `workos_event_id: string`

        - `idp_connection_type: optional string or null`

      - `FederatedIdentityActor object`

        A federated external workload authenticated via a verified OIDC token.

        Carries the verified issuer, subject, and audience claims from the
        presented JWT.

        - `type: optional "federated_identity_actor"`

          default: federated_identity_actor

        - `issuer: string`

        - `subject: string`

        - `audience: optional array of string`

        - `ip_address: optional string or null`

        - `user_agent: optional string or null`

      - `FederatedActor object`

        An external identity asserted by a trusted provider — a cloud-provider
        gateway or a customer-registered federation issuer — acting without an
        Anthropic-provisioned account or service account.

        - `type: optional "federated_actor"`

          default: federated_actor

        - `provider: Aws or Azure or Gcp or Oidc`

          - `Aws object`

            Asserting party: the AWS account the organization is bound to.

            - `type: optional "aws"`

              default: aws

            - `account_id: string`

            - `signed_principal: string`

              The AWS-signed ARN of the IAM principal that requested the token.

          - `Azure object`

            Asserting party: the Azure subscription the organization is bound to.

            - `type: optional "azure"`

              default: azure

            - `subscription_id: string`

          - `Gcp object`

            Asserting party: the GCP project the organization is bound to.

            - `type: optional "gcp"`

              default: gcp

            - `project_number: string`

          - `Oidc object`

            Asserting party: a customer-registered OIDC federation issuer.

            - `type: optional "oidc"`

              default: oidc

            - `issuer: optional string or null`

              The federation issuer's URL. Null when the presented credential failed verification.

        - `ip_address: optional string or null`

        - `subject: optional string or null`

          The provider's verified identifier for the caller; its form depends on the provider.

        - `user_agent: optional string or null`

      - `AttestedDeviceActor object`

        An attested mobile device authenticated via Apple App Attest.

        - `type: optional "attested_device_actor"`

          default: attested_device_actor

        - `external_client_id: string`

        - `kid_hash: string`

        - `ip_address: optional string or null`

        - `user_agent: optional string or null`

    - `file_id: string`

      The tagged ID of the deleted file

    - `id: optional string`

      Unique identifier for the activity e.g. 'activity_abcd1234'

    - `created_at: optional string`

      When this activity occurred.

      format: date-time

    - `organization_id: optional string or null`

      Organization ID this activity is associated with

    - `organization_uuid: optional string or null`

      Organization UUID where the activity occurred. Null when the activity is not tied to an organization (for example, login and logout events or calls to the Compliance API).

  - `PlatformFileUploaded object`

    Activity logged when a file is uploaded via POST /v1/files.

    - `type: optional "platform_file_uploaded"`

      default: platform_file_uploaded

    - `actor: APIActor or UserActor or UnauthenticatedUserActor or 9 more`

      - `APIActor object`

        - `type: optional "api_actor"`

          default: api_actor

        - `api_key_id: string`

        - `ip_address: string`

        - `user_agent: string`

      - `UserActor object`

        - `type: optional "user_actor"`

          default: user_actor

        - `email_address: string`

          format: email

        - `ip_address: string`

        - `user_agent: string`

        - `user_id: string`

      - `UnauthenticatedUserActor object`

        - `type: optional "unauthenticated_user_actor"`

          default: unauthenticated_user_actor

        - `ip_address: string`

        - `user_agent: string`

        - `unauthenticated_email_address: optional string or null`

          format: email

      - `AnthropicActor object`

        - `type: optional "anthropic_actor"`

          default: anthropic_actor

        - `email_address: optional string or null`

          format: email

      - `SystemActor object`

        Automated background processing performed by Anthropic systems, acting
        without a user or customer credential.

        - `type: optional "system_actor"`

          default: system_actor

        - `service: optional string or null`

          Name of the automated process that performed the action, when known.

      - `AgentActor object`

        An agent acting under its own identity rather than a user's.

        - `type: optional "agent_actor"`

          default: agent_actor

        - `agent_id: string`

          The agent's ID, such as "cagt_01HX...".

      - `AdminAPIKeyActor object`

        - `type: optional "admin_api_key_actor"`

          default: admin_api_key_actor

        - `admin_api_key_id: string`

        - `ip_address: string`

        - `user_agent: string`

      - `ServiceAccountActor object`

        - `type: optional "service_account_actor"`

          default: service_account_actor

        - `ip_address: string`

        - `service_account_id: string`

        - `user_agent: string`

      - `ScimDirectorySyncActor object`

        - `type: optional "scim_directory_sync_actor"`

          default: scim_directory_sync_actor

        - `directory_id: string`

        - `workos_event_id: string`

        - `idp_connection_type: optional string or null`

      - `FederatedIdentityActor object`

        A federated external workload authenticated via a verified OIDC token.

        Carries the verified issuer, subject, and audience claims from the
        presented JWT.

        - `type: optional "federated_identity_actor"`

          default: federated_identity_actor

        - `issuer: string`

        - `subject: string`

        - `audience: optional array of string`

        - `ip_address: optional string or null`

        - `user_agent: optional string or null`

      - `FederatedActor object`

        An external identity asserted by a trusted provider — a cloud-provider
        gateway or a customer-registered federation issuer — acting without an
        Anthropic-provisioned account or service account.

        - `type: optional "federated_actor"`

          default: federated_actor

        - `provider: Aws or Azure or Gcp or Oidc`

          - `Aws object`

            Asserting party: the AWS account the organization is bound to.

            - `type: optional "aws"`

              default: aws

            - `account_id: string`

            - `signed_principal: string`

              The AWS-signed ARN of the IAM principal that requested the token.

          - `Azure object`

            Asserting party: the Azure subscription the organization is bound to.

            - `type: optional "azure"`

              default: azure

            - `subscription_id: string`

          - `Gcp object`

            Asserting party: the GCP project the organization is bound to.

            - `type: optional "gcp"`

              default: gcp

            - `project_number: string`

          - `Oidc object`

            Asserting party: a customer-registered OIDC federation issuer.

            - `type: optional "oidc"`

              default: oidc

            - `issuer: optional string or null`

              The federation issuer's URL. Null when the presented credential failed verification.

        - `ip_address: optional string or null`

        - `subject: optional string or null`

          The provider's verified identifier for the caller; its form depends on the provider.

        - `user_agent: optional string or null`

      - `AttestedDeviceActor object`

        An attested mobile device authenticated via Apple App Attest.

        - `type: optional "attested_device_actor"`

          default: attested_device_actor

        - `external_client_id: string`

        - `kid_hash: string`

        - `ip_address: optional string or null`

        - `user_agent: optional string or null`

    - `file_id: string`

      The tagged ID of the uploaded file

    - `id: optional string`

      Unique identifier for the activity e.g. 'activity_abcd1234'

    - `created_at: optional string`

      When this activity occurred.

      format: date-time

    - `organization_id: optional string or null`

      Organization ID this activity is associated with

    - `organization_uuid: optional string or null`

      Organization UUID where the activity occurred. Null when the activity is not tied to an organization (for example, login and logout events or calls to the Compliance API).

    - `session_id: optional string or null`

      The tagged session ID (agent-api only)

  - `PlatformGoogleManagedProjectDataControlsUpdated object`

    The Google-managed data controls of a Google Cloud project were updated.

    - `type: optional "platform_google_managed_project_data_controls_updated"`

      default: platform_google_managed_project_data_controls_updated

    - `actor: APIActor or UserActor or UnauthenticatedUserActor or 9 more`

      - `APIActor object`

        - `type: optional "api_actor"`

          default: api_actor

        - `api_key_id: string`

        - `ip_address: string`

        - `user_agent: string`

      - `UserActor object`

        - `type: optional "user_actor"`

          default: user_actor

        - `email_address: string`

          format: email

        - `ip_address: string`

        - `user_agent: string`

        - `user_id: string`

      - `UnauthenticatedUserActor object`

        - `type: optional "unauthenticated_user_actor"`

          default: unauthenticated_user_actor

        - `ip_address: string`

        - `user_agent: string`

        - `unauthenticated_email_address: optional string or null`

          format: email

      - `AnthropicActor object`

        - `type: optional "anthropic_actor"`

          default: anthropic_actor

        - `email_address: optional string or null`

          format: email

      - `SystemActor object`

        Automated background processing performed by Anthropic systems, acting
        without a user or customer credential.

        - `type: optional "system_actor"`

          default: system_actor

        - `service: optional string or null`

          Name of the automated process that performed the action, when known.

      - `AgentActor object`

        An agent acting under its own identity rather than a user's.

        - `type: optional "agent_actor"`

          default: agent_actor

        - `agent_id: string`

          The agent's ID, such as "cagt_01HX...".

      - `AdminAPIKeyActor object`

        - `type: optional "admin_api_key_actor"`

          default: admin_api_key_actor

        - `admin_api_key_id: string`

        - `ip_address: string`

        - `user_agent: string`

      - `ServiceAccountActor object`

        - `type: optional "service_account_actor"`

          default: service_account_actor

        - `ip_address: string`

        - `service_account_id: string`

        - `user_agent: string`

      - `ScimDirectorySyncActor object`

        - `type: optional "scim_directory_sync_actor"`

          default: scim_directory_sync_actor

        - `directory_id: string`

        - `workos_event_id: string`

        - `idp_connection_type: optional string or null`

      - `FederatedIdentityActor object`

        A federated external workload authenticated via a verified OIDC token.

        Carries the verified issuer, subject, and audience claims from the
        presented JWT.

        - `type: optional "federated_identity_actor"`

          default: federated_identity_actor

        - `issuer: string`

        - `subject: string`

        - `audience: optional array of string`

        - `ip_address: optional string or null`

        - `user_agent: optional string or null`

      - `FederatedActor object`

        An external identity asserted by a trusted provider — a cloud-provider
        gateway or a customer-registered federation issuer — acting without an
        Anthropic-provisioned account or service account.

        - `type: optional "federated_actor"`

          default: federated_actor

        - `provider: Aws or Azure or Gcp or Oidc`

          - `Aws object`

            Asserting party: the AWS account the organization is bound to.

            - `type: optional "aws"`

              default: aws

            - `account_id: string`

            - `signed_principal: string`

              The AWS-signed ARN of the IAM principal that requested the token.

          - `Azure object`

            Asserting party: the Azure subscription the organization is bound to.

            - `type: optional "azure"`

              default: azure

            - `subscription_id: string`

          - `Gcp object`

            Asserting party: the GCP project the organization is bound to.

            - `type: optional "gcp"`

              default: gcp

            - `project_number: string`

          - `Oidc object`

            Asserting party: a customer-registered OIDC federation issuer.

            - `type: optional "oidc"`

              default: oidc

            - `issuer: optional string or null`

              The federation issuer's URL. Null when the presented credential failed verification.

        - `ip_address: optional string or null`

        - `subject: optional string or null`

          The provider's verified identifier for the caller; its form depends on the provider.

        - `user_agent: optional string or null`

      - `AttestedDeviceActor object`

        An attested mobile device authenticated via Apple App Attest.

        - `type: optional "attested_device_actor"`

          default: attested_device_actor

        - `external_client_id: string`

        - `kid_hash: string`

        - `ip_address: optional string or null`

        - `user_agent: optional string or null`

    - `gcp_project_number: string`

      Number of the Google Cloud project whose data controls were updated

    - `id: optional string`

      Unique identifier for the activity e.g. 'activity_abcd1234'

    - `created_at: optional string`

      When this activity occurred.

      format: date-time

    - `organization_id: optional string or null`

      Organization ID this activity is associated with

    - `organization_uuid: optional string or null`

      Organization UUID where the activity occurred. Null when the activity is not tied to an organization (for example, login and logout events or calls to the Compliance API).

    - `updates: optional array of object`

      The changes applied in this update

      - `type: "cmek_external_key_id" or "storage_bucket" or "unspecified"`

        The setting that changed

        - `"cmek_external_key_id"`

          The customer-managed encryption key configured for the region changed. `previous_value` and `current_value` are the IDs of the old and new External Keys.

        - `"storage_bucket"`

          The Cloud Storage bucket configured for the region changed. `previous_value` and `current_value` are the numbers of the Google Cloud projects that hold the old and new buckets, and are equal when both buckets are in one project.

        - `"unspecified"`

          Not used. No activity is recorded with this value.

      - `region: string`

        Region code the setting applies to, for example `us`

      - `current_value: optional string or null`

        Setting value immediately after this change; absent when the region has no value

      - `previous_value: optional string or null`

        Setting value immediately before this change; absent when the region had no value

  - `PlatformMemoryCreated object`

    An agent memory document was created.

    - `type: optional "platform_memory_created"`

      default: platform_memory_created

    - `actor: APIActor or UserActor or UnauthenticatedUserActor or 9 more`

      - `APIActor object`

        - `type: optional "api_actor"`

          default: api_actor

        - `api_key_id: string`

        - `ip_address: string`

        - `user_agent: string`

      - `UserActor object`

        - `type: optional "user_actor"`

          default: user_actor

        - `email_address: string`

          format: email

        - `ip_address: string`

        - `user_agent: string`

        - `user_id: string`

      - `UnauthenticatedUserActor object`

        - `type: optional "unauthenticated_user_actor"`

          default: unauthenticated_user_actor

        - `ip_address: string`

        - `user_agent: string`

        - `unauthenticated_email_address: optional string or null`

          format: email

      - `AnthropicActor object`

        - `type: optional "anthropic_actor"`

          default: anthropic_actor

        - `email_address: optional string or null`

          format: email

      - `SystemActor object`

        Automated background processing performed by Anthropic systems, acting
        without a user or customer credential.

        - `type: optional "system_actor"`

          default: system_actor

        - `service: optional string or null`

          Name of the automated process that performed the action, when known.

      - `AgentActor object`

        An agent acting under its own identity rather than a user's.

        - `type: optional "agent_actor"`

          default: agent_actor

        - `agent_id: string`

          The agent's ID, such as "cagt_01HX...".

      - `AdminAPIKeyActor object`

        - `type: optional "admin_api_key_actor"`

          default: admin_api_key_actor

        - `admin_api_key_id: string`

        - `ip_address: string`

        - `user_agent: string`

      - `ServiceAccountActor object`

        - `type: optional "service_account_actor"`

          default: service_account_actor

        - `ip_address: string`

        - `service_account_id: string`

        - `user_agent: string`

      - `ScimDirectorySyncActor object`

        - `type: optional "scim_directory_sync_actor"`

          default: scim_directory_sync_actor

        - `directory_id: string`

        - `workos_event_id: string`

        - `idp_connection_type: optional string or null`

      - `FederatedIdentityActor object`

        A federated external workload authenticated via a verified OIDC token.

        Carries the verified issuer, subject, and audience claims from the
        presented JWT.

        - `type: optional "federated_identity_actor"`

          default: federated_identity_actor

        - `issuer: string`

        - `subject: string`

        - `audience: optional array of string`

        - `ip_address: optional string or null`

        - `user_agent: optional string or null`

      - `FederatedActor object`

        An external identity asserted by a trusted provider — a cloud-provider
        gateway or a customer-registered federation issuer — acting without an
        Anthropic-provisioned account or service account.

        - `type: optional "federated_actor"`

          default: federated_actor

        - `provider: Aws or Azure or Gcp or Oidc`

          - `Aws object`

            Asserting party: the AWS account the organization is bound to.

            - `type: optional "aws"`

              default: aws

            - `account_id: string`

            - `signed_principal: string`

              The AWS-signed ARN of the IAM principal that requested the token.

          - `Azure object`

            Asserting party: the Azure subscription the organization is bound to.

            - `type: optional "azure"`

              default: azure

            - `subscription_id: string`

          - `Gcp object`

            Asserting party: the GCP project the organization is bound to.

            - `type: optional "gcp"`

              default: gcp

            - `project_number: string`

          - `Oidc object`

            Asserting party: a customer-registered OIDC federation issuer.

            - `type: optional "oidc"`

              default: oidc

            - `issuer: optional string or null`

              The federation issuer's URL. Null when the presented credential failed verification.

        - `ip_address: optional string or null`

        - `subject: optional string or null`

          The provider's verified identifier for the caller; its form depends on the provider.

        - `user_agent: optional string or null`

      - `AttestedDeviceActor object`

        An attested mobile device authenticated via Apple App Attest.

        - `type: optional "attested_device_actor"`

          default: attested_device_actor

        - `external_client_id: string`

        - `kid_hash: string`

        - `ip_address: optional string or null`

        - `user_agent: optional string or null`

    - `memory_id: string`

      Tagged memory ID, e.g. "mem_01HX...".

    - `memory_store_id: string`

      Tagged ID of the memory store the memory belongs to, e.g. "memstore_01HX...".

    - `id: optional string`

      Unique identifier for the activity e.g. 'activity_abcd1234'

    - `created_at: optional string`

      When this activity occurred.

      format: date-time

    - `memory_version_id: optional string or null`

      Tagged ID of the memory version produced by this change, e.g. "memver_01HX...". Links this event to the version history.

    - `organization_id: optional string or null`

      Organization ID this activity is associated with

    - `organization_uuid: optional string or null`

      Organization UUID where the activity occurred. Null when the activity is not tied to an organization (for example, login and logout events or calls to the Compliance API).

    - `workspace_id: optional string or null`

      Tagged ID of the workspace the request was scoped to, e.g. "wrkspc_01HX...". For organization-scoped credentials this is the organization's default workspace. May differ from the workspace the store was created in when the store is account-scoped.

  - `PlatformMemoryDeleted object`

    An agent memory document was deleted.

    - `type: optional "platform_memory_deleted"`

      default: platform_memory_deleted

    - `actor: APIActor or UserActor or UnauthenticatedUserActor or 9 more`

      - `APIActor object`

        - `type: optional "api_actor"`

          default: api_actor

        - `api_key_id: string`

        - `ip_address: string`

        - `user_agent: string`

      - `UserActor object`

        - `type: optional "user_actor"`

          default: user_actor

        - `email_address: string`

          format: email

        - `ip_address: string`

        - `user_agent: string`

        - `user_id: string`

      - `UnauthenticatedUserActor object`

        - `type: optional "unauthenticated_user_actor"`

          default: unauthenticated_user_actor

        - `ip_address: string`

        - `user_agent: string`

        - `unauthenticated_email_address: optional string or null`

          format: email

      - `AnthropicActor object`

        - `type: optional "anthropic_actor"`

          default: anthropic_actor

        - `email_address: optional string or null`

          format: email

      - `SystemActor object`

        Automated background processing performed by Anthropic systems, acting
        without a user or customer credential.

        - `type: optional "system_actor"`

          default: system_actor

        - `service: optional string or null`

          Name of the automated process that performed the action, when known.

      - `AgentActor object`

        An agent acting under its own identity rather than a user's.

        - `type: optional "agent_actor"`

          default: agent_actor

        - `agent_id: string`

          The agent's ID, such as "cagt_01HX...".

      - `AdminAPIKeyActor object`

        - `type: optional "admin_api_key_actor"`

          default: admin_api_key_actor

        - `admin_api_key_id: string`

        - `ip_address: string`

        - `user_agent: string`

      - `ServiceAccountActor object`

        - `type: optional "service_account_actor"`

          default: service_account_actor

        - `ip_address: string`

        - `service_account_id: string`

        - `user_agent: string`

      - `ScimDirectorySyncActor object`

        - `type: optional "scim_directory_sync_actor"`

          default: scim_directory_sync_actor

        - `directory_id: string`

        - `workos_event_id: string`

        - `idp_connection_type: optional string or null`

      - `FederatedIdentityActor object`

        A federated external workload authenticated via a verified OIDC token.

        Carries the verified issuer, subject, and audience claims from the
        presented JWT.

        - `type: optional "federated_identity_actor"`

          default: federated_identity_actor

        - `issuer: string`

        - `subject: string`

        - `audience: optional array of string`

        - `ip_address: optional string or null`

        - `user_agent: optional string or null`

      - `FederatedActor object`

        An external identity asserted by a trusted provider — a cloud-provider
        gateway or a customer-registered federation issuer — acting without an
        Anthropic-provisioned account or service account.

        - `type: optional "federated_actor"`

          default: federated_actor

        - `provider: Aws or Azure or Gcp or Oidc`

          - `Aws object`

            Asserting party: the AWS account the organization is bound to.

            - `type: optional "aws"`

              default: aws

            - `account_id: string`

            - `signed_principal: string`

              The AWS-signed ARN of the IAM principal that requested the token.

          - `Azure object`

            Asserting party: the Azure subscription the organization is bound to.

            - `type: optional "azure"`

              default: azure

            - `subscription_id: string`

          - `Gcp object`

            Asserting party: the GCP project the organization is bound to.

            - `type: optional "gcp"`

              default: gcp

            - `project_number: string`

          - `Oidc object`

            Asserting party: a customer-registered OIDC federation issuer.

            - `type: optional "oidc"`

              default: oidc

            - `issuer: optional string or null`

              The federation issuer's URL. Null when the presented credential failed verification.

        - `ip_address: optional string or null`

        - `subject: optional string or null`

          The provider's verified identifier for the caller; its form depends on the provider.

        - `user_agent: optional string or null`

      - `AttestedDeviceActor object`

        An attested mobile device authenticated via Apple App Attest.

        - `type: optional "attested_device_actor"`

          default: attested_device_actor

        - `external_client_id: string`

        - `kid_hash: string`

        - `ip_address: optional string or null`

        - `user_agent: optional string or null`

    - `memory_id: string`

      Tagged memory ID, e.g. "mem_01HX...".

    - `memory_store_id: string`

      Tagged ID of the memory store the memory belongs to, e.g. "memstore_01HX...".

    - `id: optional string`

      Unique identifier for the activity e.g. 'activity_abcd1234'

    - `created_at: optional string`

      When this activity occurred.

      format: date-time

    - `memory_version_id: optional string or null`

      Tagged ID of the memory version produced by this change — the deletion tombstone, e.g. "memver_01HX...". Links this event to the version history.

    - `organization_id: optional string or null`

      Organization ID this activity is associated with

    - `organization_uuid: optional string or null`

      Organization UUID where the activity occurred. Null when the activity is not tied to an organization (for example, login and logout events or calls to the Compliance API).

    - `workspace_id: optional string or null`

      Tagged ID of the workspace the request was scoped to, e.g. "wrkspc_01HX...". For organization-scoped credentials this is the organization's default workspace. May differ from the workspace the store was created in when the store is account-scoped.

  - `PlatformMemoryStoreArchived object`

    An agent memory store was archived. Archived stores reject new memory writes and cannot be attached to new sessions; deletion and redaction remain permitted for privacy scrubbing.

    - `type: optional "platform_memory_store_archived"`

      default: platform_memory_store_archived

    - `actor: APIActor or UserActor or UnauthenticatedUserActor or 9 more`

      - `APIActor object`

        - `type: optional "api_actor"`

          default: api_actor

        - `api_key_id: string`

        - `ip_address: string`

        - `user_agent: string`

      - `UserActor object`

        - `type: optional "user_actor"`

          default: user_actor

        - `email_address: string`

          format: email

        - `ip_address: string`

        - `user_agent: string`

        - `user_id: string`

      - `UnauthenticatedUserActor object`

        - `type: optional "unauthenticated_user_actor"`

          default: unauthenticated_user_actor

        - `ip_address: string`

        - `user_agent: string`

        - `unauthenticated_email_address: optional string or null`

          format: email

      - `AnthropicActor object`

        - `type: optional "anthropic_actor"`

          default: anthropic_actor

        - `email_address: optional string or null`

          format: email

      - `SystemActor object`

        Automated background processing performed by Anthropic systems, acting
        without a user or customer credential.

        - `type: optional "system_actor"`

          default: system_actor

        - `service: optional string or null`

          Name of the automated process that performed the action, when known.

      - `AgentActor object`

        An agent acting under its own identity rather than a user's.

        - `type: optional "agent_actor"`

          default: agent_actor

        - `agent_id: string`

          The agent's ID, such as "cagt_01HX...".

      - `AdminAPIKeyActor object`

        - `type: optional "admin_api_key_actor"`

          default: admin_api_key_actor

        - `admin_api_key_id: string`

        - `ip_address: string`

        - `user_agent: string`

      - `ServiceAccountActor object`

        - `type: optional "service_account_actor"`

          default: service_account_actor

        - `ip_address: string`

        - `service_account_id: string`

        - `user_agent: string`

      - `ScimDirectorySyncActor object`

        - `type: optional "scim_directory_sync_actor"`

          default: scim_directory_sync_actor

        - `directory_id: string`

        - `workos_event_id: string`

        - `idp_connection_type: optional string or null`

      - `FederatedIdentityActor object`

        A federated external workload authenticated via a verified OIDC token.

        Carries the verified issuer, subject, and audience claims from the
        presented JWT.

        - `type: optional "federated_identity_actor"`

          default: federated_identity_actor

        - `issuer: string`

        - `subject: string`

        - `audience: optional array of string`

        - `ip_address: optional string or null`

        - `user_agent: optional string or null`

      - `FederatedActor object`

        An external identity asserted by a trusted provider — a cloud-provider
        gateway or a customer-registered federation issuer — acting without an
        Anthropic-provisioned account or service account.

        - `type: optional "federated_actor"`

          default: federated_actor

        - `provider: Aws or Azure or Gcp or Oidc`

          - `Aws object`

            Asserting party: the AWS account the organization is bound to.

            - `type: optional "aws"`

              default: aws

            - `account_id: string`

            - `signed_principal: string`

              The AWS-signed ARN of the IAM principal that requested the token.

          - `Azure object`

            Asserting party: the Azure subscription the organization is bound to.

            - `type: optional "azure"`

              default: azure

            - `subscription_id: string`

          - `Gcp object`

            Asserting party: the GCP project the organization is bound to.

            - `type: optional "gcp"`

              default: gcp

            - `project_number: string`

          - `Oidc object`

            Asserting party: a customer-registered OIDC federation issuer.

            - `type: optional "oidc"`

              default: oidc

            - `issuer: optional string or null`

              The federation issuer's URL. Null when the presented credential failed verification.

        - `ip_address: optional string or null`

        - `subject: optional string or null`

          The provider's verified identifier for the caller; its form depends on the provider.

        - `user_agent: optional string or null`

      - `AttestedDeviceActor object`

        An attested mobile device authenticated via Apple App Attest.

        - `type: optional "attested_device_actor"`

          default: attested_device_actor

        - `external_client_id: string`

        - `kid_hash: string`

        - `ip_address: optional string or null`

        - `user_agent: optional string or null`

    - `memory_store_id: string`

      Tagged memory store ID, e.g. "memstore_01HX...".

    - `id: optional string`

      Unique identifier for the activity e.g. 'activity_abcd1234'

    - `created_at: optional string`

      When this activity occurred.

      format: date-time

    - `organization_id: optional string or null`

      Organization ID this activity is associated with

    - `organization_uuid: optional string or null`

      Organization UUID where the activity occurred. Null when the activity is not tied to an organization (for example, login and logout events or calls to the Compliance API).

    - `workspace_id: optional string or null`

      Tagged ID of the workspace the request was scoped to, e.g. "wrkspc_01HX...". For organization-scoped credentials this is the organization's default workspace. May differ from the workspace the store was created in when the store is account-scoped.

  - `PlatformMemoryStoreCreated object`

    An agent memory store was created.

    - `type: optional "platform_memory_store_created"`

      default: platform_memory_store_created

    - `actor: APIActor or UserActor or UnauthenticatedUserActor or 9 more`

      - `APIActor object`

        - `type: optional "api_actor"`

          default: api_actor

        - `api_key_id: string`

        - `ip_address: string`

        - `user_agent: string`

      - `UserActor object`

        - `type: optional "user_actor"`

          default: user_actor

        - `email_address: string`

          format: email

        - `ip_address: string`

        - `user_agent: string`

        - `user_id: string`

      - `UnauthenticatedUserActor object`

        - `type: optional "unauthenticated_user_actor"`

          default: unauthenticated_user_actor

        - `ip_address: string`

        - `user_agent: string`

        - `unauthenticated_email_address: optional string or null`

          format: email

      - `AnthropicActor object`

        - `type: optional "anthropic_actor"`

          default: anthropic_actor

        - `email_address: optional string or null`

          format: email

      - `SystemActor object`

        Automated background processing performed by Anthropic systems, acting
        without a user or customer credential.

        - `type: optional "system_actor"`

          default: system_actor

        - `service: optional string or null`

          Name of the automated process that performed the action, when known.

      - `AgentActor object`

        An agent acting under its own identity rather than a user's.

        - `type: optional "agent_actor"`

          default: agent_actor

        - `agent_id: string`

          The agent's ID, such as "cagt_01HX...".

      - `AdminAPIKeyActor object`

        - `type: optional "admin_api_key_actor"`

          default: admin_api_key_actor

        - `admin_api_key_id: string`

        - `ip_address: string`

        - `user_agent: string`

      - `ServiceAccountActor object`

        - `type: optional "service_account_actor"`

          default: service_account_actor

        - `ip_address: string`

        - `service_account_id: string`

        - `user_agent: string`

      - `ScimDirectorySyncActor object`

        - `type: optional "scim_directory_sync_actor"`

          default: scim_directory_sync_actor

        - `directory_id: string`

        - `workos_event_id: string`

        - `idp_connection_type: optional string or null`

      - `FederatedIdentityActor object`

        A federated external workload authenticated via a verified OIDC token.

        Carries the verified issuer, subject, and audience claims from the
        presented JWT.

        - `type: optional "federated_identity_actor"`

          default: federated_identity_actor

        - `issuer: string`

        - `subject: string`

        - `audience: optional array of string`

        - `ip_address: optional string or null`

        - `user_agent: optional string or null`

      - `FederatedActor object`

        An external identity asserted by a trusted provider — a cloud-provider
        gateway or a customer-registered federation issuer — acting without an
        Anthropic-provisioned account or service account.

        - `type: optional "federated_actor"`

          default: federated_actor

        - `provider: Aws or Azure or Gcp or Oidc`

          - `Aws object`

            Asserting party: the AWS account the organization is bound to.

            - `type: optional "aws"`

              default: aws

            - `account_id: string`

            - `signed_principal: string`

              The AWS-signed ARN of the IAM principal that requested the token.

          - `Azure object`

            Asserting party: the Azure subscription the organization is bound to.

            - `type: optional "azure"`

              default: azure

            - `subscription_id: string`

          - `Gcp object`

            Asserting party: the GCP project the organization is bound to.

            - `type: optional "gcp"`

              default: gcp

            - `project_number: string`

          - `Oidc object`

            Asserting party: a customer-registered OIDC federation issuer.

            - `type: optional "oidc"`

              default: oidc

            - `issuer: optional string or null`

              The federation issuer's URL. Null when the presented credential failed verification.

        - `ip_address: optional string or null`

        - `subject: optional string or null`

          The provider's verified identifier for the caller; its form depends on the provider.

        - `user_agent: optional string or null`

      - `AttestedDeviceActor object`

        An attested mobile device authenticated via Apple App Attest.

        - `type: optional "attested_device_actor"`

          default: attested_device_actor

        - `external_client_id: string`

        - `kid_hash: string`

        - `ip_address: optional string or null`

        - `user_agent: optional string or null`

    - `memory_store_id: string`

      Tagged memory store ID, e.g. "memstore_01HX...".

    - `id: optional string`

      Unique identifier for the activity e.g. 'activity_abcd1234'

    - `created_at: optional string`

      When this activity occurred.

      format: date-time

    - `organization_id: optional string or null`

      Organization ID this activity is associated with

    - `organization_uuid: optional string or null`

      Organization UUID where the activity occurred. Null when the activity is not tied to an organization (for example, login and logout events or calls to the Compliance API).

    - `workspace_id: optional string or null`

      Tagged ID of the workspace the request was scoped to, e.g. "wrkspc_01HX...". For organization-scoped credentials this is the organization's default workspace. May differ from the workspace the store was created in when the store is account-scoped.

  - `PlatformMemoryStoreDeleted object`

    An agent memory store was deleted. Memory content removal may complete asynchronously for very large stores.

    - `type: optional "platform_memory_store_deleted"`

      default: platform_memory_store_deleted

    - `actor: APIActor or UserActor or UnauthenticatedUserActor or 9 more`

      - `APIActor object`

        - `type: optional "api_actor"`

          default: api_actor

        - `api_key_id: string`

        - `ip_address: string`

        - `user_agent: string`

      - `UserActor object`

        - `type: optional "user_actor"`

          default: user_actor

        - `email_address: string`

          format: email

        - `ip_address: string`

        - `user_agent: string`

        - `user_id: string`

      - `UnauthenticatedUserActor object`

        - `type: optional "unauthenticated_user_actor"`

          default: unauthenticated_user_actor

        - `ip_address: string`

        - `user_agent: string`

        - `unauthenticated_email_address: optional string or null`

          format: email

      - `AnthropicActor object`

        - `type: optional "anthropic_actor"`

          default: anthropic_actor

        - `email_address: optional string or null`

          format: email

      - `SystemActor object`

        Automated background processing performed by Anthropic systems, acting
        without a user or customer credential.

        - `type: optional "system_actor"`

          default: system_actor

        - `service: optional string or null`

          Name of the automated process that performed the action, when known.

      - `AgentActor object`

        An agent acting under its own identity rather than a user's.

        - `type: optional "agent_actor"`

          default: agent_actor

        - `agent_id: string`

          The agent's ID, such as "cagt_01HX...".

      - `AdminAPIKeyActor object`

        - `type: optional "admin_api_key_actor"`

          default: admin_api_key_actor

        - `admin_api_key_id: string`

        - `ip_address: string`

        - `user_agent: string`

      - `ServiceAccountActor object`

        - `type: optional "service_account_actor"`

          default: service_account_actor

        - `ip_address: string`

        - `service_account_id: string`

        - `user_agent: string`

      - `ScimDirectorySyncActor object`

        - `type: optional "scim_directory_sync_actor"`

          default: scim_directory_sync_actor

        - `directory_id: string`

        - `workos_event_id: string`

        - `idp_connection_type: optional string or null`

      - `FederatedIdentityActor object`

        A federated external workload authenticated via a verified OIDC token.

        Carries the verified issuer, subject, and audience claims from the
        presented JWT.

        - `type: optional "federated_identity_actor"`

          default: federated_identity_actor

        - `issuer: string`

        - `subject: string`

        - `audience: optional array of string`

        - `ip_address: optional string or null`

        - `user_agent: optional string or null`

      - `FederatedActor object`

        An external identity asserted by a trusted provider — a cloud-provider
        gateway or a customer-registered federation issuer — acting without an
        Anthropic-provisioned account or service account.

        - `type: optional "federated_actor"`

          default: federated_actor

        - `provider: Aws or Azure or Gcp or Oidc`

          - `Aws object`

            Asserting party: the AWS account the organization is bound to.

            - `type: optional "aws"`

              default: aws

            - `account_id: string`

            - `signed_principal: string`

              The AWS-signed ARN of the IAM principal that requested the token.

          - `Azure object`

            Asserting party: the Azure subscription the organization is bound to.

            - `type: optional "azure"`

              default: azure

            - `subscription_id: string`

          - `Gcp object`

            Asserting party: the GCP project the organization is bound to.

            - `type: optional "gcp"`

              default: gcp

            - `project_number: string`

          - `Oidc object`

            Asserting party: a customer-registered OIDC federation issuer.

            - `type: optional "oidc"`

              default: oidc

            - `issuer: optional string or null`

              The federation issuer's URL. Null when the presented credential failed verification.

        - `ip_address: optional string or null`

        - `subject: optional string or null`

          The provider's verified identifier for the caller; its form depends on the provider.

        - `user_agent: optional string or null`

      - `AttestedDeviceActor object`

        An attested mobile device authenticated via Apple App Attest.

        - `type: optional "attested_device_actor"`

          default: attested_device_actor

        - `external_client_id: string`

        - `kid_hash: string`

        - `ip_address: optional string or null`

        - `user_agent: optional string or null`

    - `memory_store_id: string`

      Tagged memory store ID, e.g. "memstore_01HX...".

    - `id: optional string`

      Unique identifier for the activity e.g. 'activity_abcd1234'

    - `created_at: optional string`

      When this activity occurred.

      format: date-time

    - `organization_id: optional string or null`

      Organization ID this activity is associated with

    - `organization_uuid: optional string or null`

      Organization UUID where the activity occurred. Null when the activity is not tied to an organization (for example, login and logout events or calls to the Compliance API).

    - `workspace_id: optional string or null`

      Tagged ID of the workspace the request was scoped to, e.g. "wrkspc_01HX...". For organization-scoped credentials this is the organization's default workspace. May differ from the workspace the store was created in when the store is account-scoped.

  - `PlatformMemoryStoreUpdated object`

    An agent memory store's name, description, or metadata was updated.

    - `type: optional "platform_memory_store_updated"`

      default: platform_memory_store_updated

    - `actor: APIActor or UserActor or UnauthenticatedUserActor or 9 more`

      - `APIActor object`

        - `type: optional "api_actor"`

          default: api_actor

        - `api_key_id: string`

        - `ip_address: string`

        - `user_agent: string`

      - `UserActor object`

        - `type: optional "user_actor"`

          default: user_actor

        - `email_address: string`

          format: email

        - `ip_address: string`

        - `user_agent: string`

        - `user_id: string`

      - `UnauthenticatedUserActor object`

        - `type: optional "unauthenticated_user_actor"`

          default: unauthenticated_user_actor

        - `ip_address: string`

        - `user_agent: string`

        - `unauthenticated_email_address: optional string or null`

          format: email

      - `AnthropicActor object`

        - `type: optional "anthropic_actor"`

          default: anthropic_actor

        - `email_address: optional string or null`

          format: email

      - `SystemActor object`

        Automated background processing performed by Anthropic systems, acting
        without a user or customer credential.

        - `type: optional "system_actor"`

          default: system_actor

        - `service: optional string or null`

          Name of the automated process that performed the action, when known.

      - `AgentActor object`

        An agent acting under its own identity rather than a user's.

        - `type: optional "agent_actor"`

          default: agent_actor

        - `agent_id: string`

          The agent's ID, such as "cagt_01HX...".

      - `AdminAPIKeyActor object`

        - `type: optional "admin_api_key_actor"`

          default: admin_api_key_actor

        - `admin_api_key_id: string`

        - `ip_address: string`

        - `user_agent: string`

      - `ServiceAccountActor object`

        - `type: optional "service_account_actor"`

          default: service_account_actor

        - `ip_address: string`

        - `service_account_id: string`

        - `user_agent: string`

      - `ScimDirectorySyncActor object`

        - `type: optional "scim_directory_sync_actor"`

          default: scim_directory_sync_actor

        - `directory_id: string`

        - `workos_event_id: string`

        - `idp_connection_type: optional string or null`

      - `FederatedIdentityActor object`

        A federated external workload authenticated via a verified OIDC token.

        Carries the verified issuer, subject, and audience claims from the
        presented JWT.

        - `type: optional "federated_identity_actor"`

          default: federated_identity_actor

        - `issuer: string`

        - `subject: string`

        - `audience: optional array of string`

        - `ip_address: optional string or null`

        - `user_agent: optional string or null`

      - `FederatedActor object`

        An external identity asserted by a trusted provider — a cloud-provider
        gateway or a customer-registered federation issuer — acting without an
        Anthropic-provisioned account or service account.

        - `type: optional "federated_actor"`

          default: federated_actor

        - `provider: Aws or Azure or Gcp or Oidc`

          - `Aws object`

            Asserting party: the AWS account the organization is bound to.

            - `type: optional "aws"`

              default: aws

            - `account_id: string`

            - `signed_principal: string`

              The AWS-signed ARN of the IAM principal that requested the token.

          - `Azure object`

            Asserting party: the Azure subscription the organization is bound to.

            - `type: optional "azure"`

              default: azure

            - `subscription_id: string`

          - `Gcp object`

            Asserting party: the GCP project the organization is bound to.

            - `type: optional "gcp"`

              default: gcp

            - `project_number: string`

          - `Oidc object`

            Asserting party: a customer-registered OIDC federation issuer.

            - `type: optional "oidc"`

              default: oidc

            - `issuer: optional string or null`

              The federation issuer's URL. Null when the presented credential failed verification.

        - `ip_address: optional string or null`

        - `subject: optional string or null`

          The provider's verified identifier for the caller; its form depends on the provider.

        - `user_agent: optional string or null`

      - `AttestedDeviceActor object`

        An attested mobile device authenticated via Apple App Attest.

        - `type: optional "attested_device_actor"`

          default: attested_device_actor

        - `external_client_id: string`

        - `kid_hash: string`

        - `ip_address: optional string or null`

        - `user_agent: optional string or null`

    - `memory_store_id: string`

      Tagged memory store ID, e.g. "memstore_01HX...".

    - `id: optional string`

      Unique identifier for the activity e.g. 'activity_abcd1234'

    - `created_at: optional string`

      When this activity occurred.

      format: date-time

    - `organization_id: optional string or null`

      Organization ID this activity is associated with

    - `organization_uuid: optional string or null`

      Organization UUID where the activity occurred. Null when the activity is not tied to an organization (for example, login and logout events or calls to the Compliance API).

    - `workspace_id: optional string or null`

      Tagged ID of the workspace the request was scoped to, e.g. "wrkspc_01HX...". For organization-scoped credentials this is the organization's default workspace. May differ from the workspace the store was created in when the store is account-scoped.

  - `PlatformMemoryUpdated object`

    An agent memory document's content or path was updated.

    - `type: optional "platform_memory_updated"`

      default: platform_memory_updated

    - `actor: APIActor or UserActor or UnauthenticatedUserActor or 9 more`

      - `APIActor object`

        - `type: optional "api_actor"`

          default: api_actor

        - `api_key_id: string`

        - `ip_address: string`

        - `user_agent: string`

      - `UserActor object`

        - `type: optional "user_actor"`

          default: user_actor

        - `email_address: string`

          format: email

        - `ip_address: string`

        - `user_agent: string`

        - `user_id: string`

      - `UnauthenticatedUserActor object`

        - `type: optional "unauthenticated_user_actor"`

          default: unauthenticated_user_actor

        - `ip_address: string`

        - `user_agent: string`

        - `unauthenticated_email_address: optional string or null`

          format: email

      - `AnthropicActor object`

        - `type: optional "anthropic_actor"`

          default: anthropic_actor

        - `email_address: optional string or null`

          format: email

      - `SystemActor object`

        Automated background processing performed by Anthropic systems, acting
        without a user or customer credential.

        - `type: optional "system_actor"`

          default: system_actor

        - `service: optional string or null`

          Name of the automated process that performed the action, when known.

      - `AgentActor object`

        An agent acting under its own identity rather than a user's.

        - `type: optional "agent_actor"`

          default: agent_actor

        - `agent_id: string`

          The agent's ID, such as "cagt_01HX...".

      - `AdminAPIKeyActor object`

        - `type: optional "admin_api_key_actor"`

          default: admin_api_key_actor

        - `admin_api_key_id: string`

        - `ip_address: string`

        - `user_agent: string`

      - `ServiceAccountActor object`

        - `type: optional "service_account_actor"`

          default: service_account_actor

        - `ip_address: string`

        - `service_account_id: string`

        - `user_agent: string`

      - `ScimDirectorySyncActor object`

        - `type: optional "scim_directory_sync_actor"`

          default: scim_directory_sync_actor

        - `directory_id: string`

        - `workos_event_id: string`

        - `idp_connection_type: optional string or null`

      - `FederatedIdentityActor object`

        A federated external workload authenticated via a verified OIDC token.

        Carries the verified issuer, subject, and audience claims from the
        presented JWT.

        - `type: optional "federated_identity_actor"`

          default: federated_identity_actor

        - `issuer: string`

        - `subject: string`

        - `audience: optional array of string`

        - `ip_address: optional string or null`

        - `user_agent: optional string or null`

      - `FederatedActor object`

        An external identity asserted by a trusted provider — a cloud-provider
        gateway or a customer-registered federation issuer — acting without an
        Anthropic-provisioned account or service account.

        - `type: optional "federated_actor"`

          default: federated_actor

        - `provider: Aws or Azure or Gcp or Oidc`

          - `Aws object`

            Asserting party: the AWS account the organization is bound to.

            - `type: optional "aws"`

              default: aws

            - `account_id: string`

            - `signed_principal: string`

              The AWS-signed ARN of the IAM principal that requested the token.

          - `Azure object`

            Asserting party: the Azure subscription the organization is bound to.

            - `type: optional "azure"`

              default: azure

            - `subscription_id: string`

          - `Gcp object`

            Asserting party: the GCP project the organization is bound to.

            - `type: optional "gcp"`

              default: gcp

            - `project_number: string`

          - `Oidc object`

            Asserting party: a customer-registered OIDC federation issuer.

            - `type: optional "oidc"`

              default: oidc

            - `issuer: optional string or null`

              The federation issuer's URL. Null when the presented credential failed verification.

        - `ip_address: optional string or null`

        - `subject: optional string or null`

          The provider's verified identifier for the caller; its form depends on the provider.

        - `user_agent: optional string or null`

      - `AttestedDeviceActor object`

        An attested mobile device authenticated via Apple App Attest.

        - `type: optional "attested_device_actor"`

          default: attested_device_actor

        - `external_client_id: string`

        - `kid_hash: string`

        - `ip_address: optional string or null`

        - `user_agent: optional string or null`

    - `memory_id: string`

      Tagged memory ID, e.g. "mem_01HX...".

    - `memory_store_id: string`

      Tagged ID of the memory store the memory belongs to, e.g. "memstore_01HX...".

    - `id: optional string`

      Unique identifier for the activity e.g. 'activity_abcd1234'

    - `created_at: optional string`

      When this activity occurred.

      format: date-time

    - `memory_version_id: optional string or null`

      Tagged ID of the memory version produced by this change, e.g. "memver_01HX...". Links this event to the version history.

    - `organization_id: optional string or null`

      Organization ID this activity is associated with

    - `organization_uuid: optional string or null`

      Organization UUID where the activity occurred. Null when the activity is not tied to an organization (for example, login and logout events or calls to the Compliance API).

    - `workspace_id: optional string or null`

      Tagged ID of the workspace the request was scoped to, e.g. "wrkspc_01HX...". For organization-scoped credentials this is the organization's default workspace. May differ from the workspace the store was created in when the store is account-scoped.

  - `PlatformMemoryVersionRedacted object`

    A historical version of an agent memory document was redacted. Redaction scrubs the stored content of a specific version while preserving the version's existence in the history.

    - `type: optional "platform_memory_version_redacted"`

      default: platform_memory_version_redacted

    - `actor: APIActor or UserActor or UnauthenticatedUserActor or 9 more`

      - `APIActor object`

        - `type: optional "api_actor"`

          default: api_actor

        - `api_key_id: string`

        - `ip_address: string`

        - `user_agent: string`

      - `UserActor object`

        - `type: optional "user_actor"`

          default: user_actor

        - `email_address: string`

          format: email

        - `ip_address: string`

        - `user_agent: string`

        - `user_id: string`

      - `UnauthenticatedUserActor object`

        - `type: optional "unauthenticated_user_actor"`

          default: unauthenticated_user_actor

        - `ip_address: string`

        - `user_agent: string`

        - `unauthenticated_email_address: optional string or null`

          format: email

      - `AnthropicActor object`

        - `type: optional "anthropic_actor"`

          default: anthropic_actor

        - `email_address: optional string or null`

          format: email

      - `SystemActor object`

        Automated background processing performed by Anthropic systems, acting
        without a user or customer credential.

        - `type: optional "system_actor"`

          default: system_actor

        - `service: optional string or null`

          Name of the automated process that performed the action, when known.

      - `AgentActor object`

        An agent acting under its own identity rather than a user's.

        - `type: optional "agent_actor"`

          default: agent_actor

        - `agent_id: string`

          The agent's ID, such as "cagt_01HX...".

      - `AdminAPIKeyActor object`

        - `type: optional "admin_api_key_actor"`

          default: admin_api_key_actor

        - `admin_api_key_id: string`

        - `ip_address: string`

        - `user_agent: string`

      - `ServiceAccountActor object`

        - `type: optional "service_account_actor"`

          default: service_account_actor

        - `ip_address: string`

        - `service_account_id: string`

        - `user_agent: string`

      - `ScimDirectorySyncActor object`

        - `type: optional "scim_directory_sync_actor"`

          default: scim_directory_sync_actor

        - `directory_id: string`

        - `workos_event_id: string`

        - `idp_connection_type: optional string or null`

      - `FederatedIdentityActor object`

        A federated external workload authenticated via a verified OIDC token.

        Carries the verified issuer, subject, and audience claims from the
        presented JWT.

        - `type: optional "federated_identity_actor"`

          default: federated_identity_actor

        - `issuer: string`

        - `subject: string`

        - `audience: optional array of string`

        - `ip_address: optional string or null`

        - `user_agent: optional string or null`

      - `FederatedActor object`

        An external identity asserted by a trusted provider — a cloud-provider
        gateway or a customer-registered federation issuer — acting without an
        Anthropic-provisioned account or service account.

        - `type: optional "federated_actor"`

          default: federated_actor

        - `provider: Aws or Azure or Gcp or Oidc`

          - `Aws object`

            Asserting party: the AWS account the organization is bound to.

            - `type: optional "aws"`

              default: aws

            - `account_id: string`

            - `signed_principal: string`

              The AWS-signed ARN of the IAM principal that requested the token.

          - `Azure object`

            Asserting party: the Azure subscription the organization is bound to.

            - `type: optional "azure"`

              default: azure

            - `subscription_id: string`

          - `Gcp object`

            Asserting party: the GCP project the organization is bound to.

            - `type: optional "gcp"`

              default: gcp

            - `project_number: string`

          - `Oidc object`

            Asserting party: a customer-registered OIDC federation issuer.

            - `type: optional "oidc"`

              default: oidc

            - `issuer: optional string or null`

              The federation issuer's URL. Null when the presented credential failed verification.

        - `ip_address: optional string or null`

        - `subject: optional string or null`

          The provider's verified identifier for the caller; its form depends on the provider.

        - `user_agent: optional string or null`

      - `AttestedDeviceActor object`

        An attested mobile device authenticated via Apple App Attest.

        - `type: optional "attested_device_actor"`

          default: attested_device_actor

        - `external_client_id: string`

        - `kid_hash: string`

        - `ip_address: optional string or null`

        - `user_agent: optional string or null`

    - `memory_id: string`

      Tagged ID of the memory the version belongs to, e.g. "mem_01HX...".

    - `memory_store_id: string`

      Tagged ID of the memory store the memory belongs to, e.g. "memstore_01HX...".

    - `memory_version_id: string`

      Tagged memory version ID, e.g. "memver_01HX...".

    - `id: optional string`

      Unique identifier for the activity e.g. 'activity_abcd1234'

    - `created_at: optional string`

      When this activity occurred.

      format: date-time

    - `organization_id: optional string or null`

      Organization ID this activity is associated with

    - `organization_uuid: optional string or null`

      Organization UUID where the activity occurred. Null when the activity is not tied to an organization (for example, login and logout events or calls to the Compliance API).

    - `workspace_id: optional string or null`

      Tagged ID of the workspace the request was scoped to, e.g. "wrkspc_01HX...". For organization-scoped credentials this is the organization's default workspace. May differ from the workspace the store was created in when the store is account-scoped.

  - `PlatformMessageBatchDeleted object`

    A Message Batch, with its results, was deleted via DELETE /v1/messages/batches/{message_batch_id}.

    - `type: optional "platform_message_batch_deleted"`

      default: platform_message_batch_deleted

    - `actor: APIActor or UserActor or UnauthenticatedUserActor or 9 more`

      - `APIActor object`

        - `type: optional "api_actor"`

          default: api_actor

        - `api_key_id: string`

        - `ip_address: string`

        - `user_agent: string`

      - `UserActor object`

        - `type: optional "user_actor"`

          default: user_actor

        - `email_address: string`

          format: email

        - `ip_address: string`

        - `user_agent: string`

        - `user_id: string`

      - `UnauthenticatedUserActor object`

        - `type: optional "unauthenticated_user_actor"`

          default: unauthenticated_user_actor

        - `ip_address: string`

        - `user_agent: string`

        - `unauthenticated_email_address: optional string or null`

          format: email

      - `AnthropicActor object`

        - `type: optional "anthropic_actor"`

          default: anthropic_actor

        - `email_address: optional string or null`

          format: email

      - `SystemActor object`

        Automated background processing performed by Anthropic systems, acting
        without a user or customer credential.

        - `type: optional "system_actor"`

          default: system_actor

        - `service: optional string or null`

          Name of the automated process that performed the action, when known.

      - `AgentActor object`

        An agent acting under its own identity rather than a user's.

        - `type: optional "agent_actor"`

          default: agent_actor

        - `agent_id: string`

          The agent's ID, such as "cagt_01HX...".

      - `AdminAPIKeyActor object`

        - `type: optional "admin_api_key_actor"`

          default: admin_api_key_actor

        - `admin_api_key_id: string`

        - `ip_address: string`

        - `user_agent: string`

      - `ServiceAccountActor object`

        - `type: optional "service_account_actor"`

          default: service_account_actor

        - `ip_address: string`

        - `service_account_id: string`

        - `user_agent: string`

      - `ScimDirectorySyncActor object`

        - `type: optional "scim_directory_sync_actor"`

          default: scim_directory_sync_actor

        - `directory_id: string`

        - `workos_event_id: string`

        - `idp_connection_type: optional string or null`

      - `FederatedIdentityActor object`

        A federated external workload authenticated via a verified OIDC token.

        Carries the verified issuer, subject, and audience claims from the
        presented JWT.

        - `type: optional "federated_identity_actor"`

          default: federated_identity_actor

        - `issuer: string`

        - `subject: string`

        - `audience: optional array of string`

        - `ip_address: optional string or null`

        - `user_agent: optional string or null`

      - `FederatedActor object`

        An external identity asserted by a trusted provider — a cloud-provider
        gateway or a customer-registered federation issuer — acting without an
        Anthropic-provisioned account or service account.

        - `type: optional "federated_actor"`

          default: federated_actor

        - `provider: Aws or Azure or Gcp or Oidc`

          - `Aws object`

            Asserting party: the AWS account the organization is bound to.

            - `type: optional "aws"`

              default: aws

            - `account_id: string`

            - `signed_principal: string`

              The AWS-signed ARN of the IAM principal that requested the token.

          - `Azure object`

            Asserting party: the Azure subscription the organization is bound to.

            - `type: optional "azure"`

              default: azure

            - `subscription_id: string`

          - `Gcp object`

            Asserting party: the GCP project the organization is bound to.

            - `type: optional "gcp"`

              default: gcp

            - `project_number: string`

          - `Oidc object`

            Asserting party: a customer-registered OIDC federation issuer.

            - `type: optional "oidc"`

              default: oidc

            - `issuer: optional string or null`

              The federation issuer's URL. Null when the presented credential failed verification.

        - `ip_address: optional string or null`

        - `subject: optional string or null`

          The provider's verified identifier for the caller; its form depends on the provider.

        - `user_agent: optional string or null`

      - `AttestedDeviceActor object`

        An attested mobile device authenticated via Apple App Attest.

        - `type: optional "attested_device_actor"`

          default: attested_device_actor

        - `external_client_id: string`

        - `kid_hash: string`

        - `ip_address: optional string or null`

        - `user_agent: optional string or null`

    - `message_batch_id: string`

      The ID of the deleted Message Batch, e.g. "msgbatch_01HX...".

    - `id: optional string`

      Unique identifier for the activity e.g. 'activity_abcd1234'

    - `created_at: optional string`

      When this activity occurred.

      format: date-time

    - `organization_id: optional string or null`

      Organization ID this activity is associated with

    - `organization_uuid: optional string or null`

      Organization UUID where the activity occurred. Null when the activity is not tied to an organization (for example, login and logout events or calls to the Compliance API).

  - `PlatformOAuthAppClientSecretCreated object`

    A client secret was created for an OAuth app, so the app can authenticate with it.

    - `type: optional "platform_oauth_app_client_secret_created"`

      default: platform_oauth_app_client_secret_created

    - `actor: APIActor or UserActor or UnauthenticatedUserActor or 9 more`

      - `APIActor object`

        - `type: optional "api_actor"`

          default: api_actor

        - `api_key_id: string`

        - `ip_address: string`

        - `user_agent: string`

      - `UserActor object`

        - `type: optional "user_actor"`

          default: user_actor

        - `email_address: string`

          format: email

        - `ip_address: string`

        - `user_agent: string`

        - `user_id: string`

      - `UnauthenticatedUserActor object`

        - `type: optional "unauthenticated_user_actor"`

          default: unauthenticated_user_actor

        - `ip_address: string`

        - `user_agent: string`

        - `unauthenticated_email_address: optional string or null`

          format: email

      - `AnthropicActor object`

        - `type: optional "anthropic_actor"`

          default: anthropic_actor

        - `email_address: optional string or null`

          format: email

      - `SystemActor object`

        Automated background processing performed by Anthropic systems, acting
        without a user or customer credential.

        - `type: optional "system_actor"`

          default: system_actor

        - `service: optional string or null`

          Name of the automated process that performed the action, when known.

      - `AgentActor object`

        An agent acting under its own identity rather than a user's.

        - `type: optional "agent_actor"`

          default: agent_actor

        - `agent_id: string`

          The agent's ID, such as "cagt_01HX...".

      - `AdminAPIKeyActor object`

        - `type: optional "admin_api_key_actor"`

          default: admin_api_key_actor

        - `admin_api_key_id: string`

        - `ip_address: string`

        - `user_agent: string`

      - `ServiceAccountActor object`

        - `type: optional "service_account_actor"`

          default: service_account_actor

        - `ip_address: string`

        - `service_account_id: string`

        - `user_agent: string`

      - `ScimDirectorySyncActor object`

        - `type: optional "scim_directory_sync_actor"`

          default: scim_directory_sync_actor

        - `directory_id: string`

        - `workos_event_id: string`

        - `idp_connection_type: optional string or null`

      - `FederatedIdentityActor object`

        A federated external workload authenticated via a verified OIDC token.

        Carries the verified issuer, subject, and audience claims from the
        presented JWT.

        - `type: optional "federated_identity_actor"`

          default: federated_identity_actor

        - `issuer: string`

        - `subject: string`

        - `audience: optional array of string`

        - `ip_address: optional string or null`

        - `user_agent: optional string or null`

      - `FederatedActor object`

        An external identity asserted by a trusted provider — a cloud-provider
        gateway or a customer-registered federation issuer — acting without an
        Anthropic-provisioned account or service account.

        - `type: optional "federated_actor"`

          default: federated_actor

        - `provider: Aws or Azure or Gcp or Oidc`

          - `Aws object`

            Asserting party: the AWS account the organization is bound to.

            - `type: optional "aws"`

              default: aws

            - `account_id: string`

            - `signed_principal: string`

              The AWS-signed ARN of the IAM principal that requested the token.

          - `Azure object`

            Asserting party: the Azure subscription the organization is bound to.

            - `type: optional "azure"`

              default: azure

            - `subscription_id: string`

          - `Gcp object`

            Asserting party: the GCP project the organization is bound to.

            - `type: optional "gcp"`

              default: gcp

            - `project_number: string`

          - `Oidc object`

            Asserting party: a customer-registered OIDC federation issuer.

            - `type: optional "oidc"`

              default: oidc

            - `issuer: optional string or null`

              The federation issuer's URL. Null when the presented credential failed verification.

        - `ip_address: optional string or null`

        - `subject: optional string or null`

          The provider's verified identifier for the caller; its form depends on the provider.

        - `user_agent: optional string or null`

      - `AttestedDeviceActor object`

        An attested mobile device authenticated via Apple App Attest.

        - `type: optional "attested_device_actor"`

          default: attested_device_actor

        - `external_client_id: string`

        - `kid_hash: string`

        - `ip_address: optional string or null`

        - `user_agent: optional string or null`

    - `oauth_app_id: string`

      Tagged ID of the OAuth app the secret belongs to

    - `oauth_client_secret_id: string`

      Tagged ID of the new client secret. It identifies the secret and is not the secret.

    - `id: optional string`

      Unique identifier for the activity e.g. 'activity_abcd1234'

    - `created_at: optional string`

      When this activity occurred.

      format: date-time

    - `organization_id: optional string or null`

      Organization ID this activity is associated with

    - `organization_uuid: optional string or null`

      Organization UUID where the activity occurred. Null when the activity is not tied to an organization (for example, login and logout events or calls to the Compliance API).

  - `PlatformOAuthAppClientSecretRevoked object`

    A client secret of an OAuth app was revoked, so the app can no longer authenticate with it.

    - `type: optional "platform_oauth_app_client_secret_revoked"`

      default: platform_oauth_app_client_secret_revoked

    - `actor: APIActor or UserActor or UnauthenticatedUserActor or 9 more`

      - `APIActor object`

        - `type: optional "api_actor"`

          default: api_actor

        - `api_key_id: string`

        - `ip_address: string`

        - `user_agent: string`

      - `UserActor object`

        - `type: optional "user_actor"`

          default: user_actor

        - `email_address: string`

          format: email

        - `ip_address: string`

        - `user_agent: string`

        - `user_id: string`

      - `UnauthenticatedUserActor object`

        - `type: optional "unauthenticated_user_actor"`

          default: unauthenticated_user_actor

        - `ip_address: string`

        - `user_agent: string`

        - `unauthenticated_email_address: optional string or null`

          format: email

      - `AnthropicActor object`

        - `type: optional "anthropic_actor"`

          default: anthropic_actor

        - `email_address: optional string or null`

          format: email

      - `SystemActor object`

        Automated background processing performed by Anthropic systems, acting
        without a user or customer credential.

        - `type: optional "system_actor"`

          default: system_actor

        - `service: optional string or null`

          Name of the automated process that performed the action, when known.

      - `AgentActor object`

        An agent acting under its own identity rather than a user's.

        - `type: optional "agent_actor"`

          default: agent_actor

        - `agent_id: string`

          The agent's ID, such as "cagt_01HX...".

      - `AdminAPIKeyActor object`

        - `type: optional "admin_api_key_actor"`

          default: admin_api_key_actor

        - `admin_api_key_id: string`

        - `ip_address: string`

        - `user_agent: string`

      - `ServiceAccountActor object`

        - `type: optional "service_account_actor"`

          default: service_account_actor

        - `ip_address: string`

        - `service_account_id: string`

        - `user_agent: string`

      - `ScimDirectorySyncActor object`

        - `type: optional "scim_directory_sync_actor"`

          default: scim_directory_sync_actor

        - `directory_id: string`

        - `workos_event_id: string`

        - `idp_connection_type: optional string or null`

      - `FederatedIdentityActor object`

        A federated external workload authenticated via a verified OIDC token.

        Carries the verified issuer, subject, and audience claims from the
        presented JWT.

        - `type: optional "federated_identity_actor"`

          default: federated_identity_actor

        - `issuer: string`

        - `subject: string`

        - `audience: optional array of string`

        - `ip_address: optional string or null`

        - `user_agent: optional string or null`

      - `FederatedActor object`

        An external identity asserted by a trusted provider — a cloud-provider
        gateway or a customer-registered federation issuer — acting without an
        Anthropic-provisioned account or service account.

        - `type: optional "federated_actor"`

          default: federated_actor

        - `provider: Aws or Azure or Gcp or Oidc`

          - `Aws object`

            Asserting party: the AWS account the organization is bound to.

            - `type: optional "aws"`

              default: aws

            - `account_id: string`

            - `signed_principal: string`

              The AWS-signed ARN of the IAM principal that requested the token.

          - `Azure object`

            Asserting party: the Azure subscription the organization is bound to.

            - `type: optional "azure"`

              default: azure

            - `subscription_id: string`

          - `Gcp object`

            Asserting party: the GCP project the organization is bound to.

            - `type: optional "gcp"`

              default: gcp

            - `project_number: string`

          - `Oidc object`

            Asserting party: a customer-registered OIDC federation issuer.

            - `type: optional "oidc"`

              default: oidc

            - `issuer: optional string or null`

              The federation issuer's URL. Null when the presented credential failed verification.

        - `ip_address: optional string or null`

        - `subject: optional string or null`

          The provider's verified identifier for the caller; its form depends on the provider.

        - `user_agent: optional string or null`

      - `AttestedDeviceActor object`

        An attested mobile device authenticated via Apple App Attest.

        - `type: optional "attested_device_actor"`

          default: attested_device_actor

        - `external_client_id: string`

        - `kid_hash: string`

        - `ip_address: optional string or null`

        - `user_agent: optional string or null`

    - `oauth_app_id: string`

      Tagged ID of the OAuth app the secret belonged to

    - `oauth_client_secret_id: string`

      Tagged ID of the revoked client secret. It identifies the secret and is not the secret.

    - `id: optional string`

      Unique identifier for the activity e.g. 'activity_abcd1234'

    - `created_at: optional string`

      When this activity occurred.

      format: date-time

    - `organization_id: optional string or null`

      Organization ID this activity is associated with

    - `organization_uuid: optional string or null`

      Organization UUID where the activity occurred. Null when the activity is not tied to an organization (for example, login and logout events or calls to the Compliance API).

  - `PlatformOAuthAppCreated object`

    An OAuth app was created.

    - `type: optional "platform_oauth_app_created"`

      default: platform_oauth_app_created

    - `actor: APIActor or UserActor or UnauthenticatedUserActor or 9 more`

      - `APIActor object`

        - `type: optional "api_actor"`

          default: api_actor

        - `api_key_id: string`

        - `ip_address: string`

        - `user_agent: string`

      - `UserActor object`

        - `type: optional "user_actor"`

          default: user_actor

        - `email_address: string`

          format: email

        - `ip_address: string`

        - `user_agent: string`

        - `user_id: string`

      - `UnauthenticatedUserActor object`

        - `type: optional "unauthenticated_user_actor"`

          default: unauthenticated_user_actor

        - `ip_address: string`

        - `user_agent: string`

        - `unauthenticated_email_address: optional string or null`

          format: email

      - `AnthropicActor object`

        - `type: optional "anthropic_actor"`

          default: anthropic_actor

        - `email_address: optional string or null`

          format: email

      - `SystemActor object`

        Automated background processing performed by Anthropic systems, acting
        without a user or customer credential.

        - `type: optional "system_actor"`

          default: system_actor

        - `service: optional string or null`

          Name of the automated process that performed the action, when known.

      - `AgentActor object`

        An agent acting under its own identity rather than a user's.

        - `type: optional "agent_actor"`

          default: agent_actor

        - `agent_id: string`

          The agent's ID, such as "cagt_01HX...".

      - `AdminAPIKeyActor object`

        - `type: optional "admin_api_key_actor"`

          default: admin_api_key_actor

        - `admin_api_key_id: string`

        - `ip_address: string`

        - `user_agent: string`

      - `ServiceAccountActor object`

        - `type: optional "service_account_actor"`

          default: service_account_actor

        - `ip_address: string`

        - `service_account_id: string`

        - `user_agent: string`

      - `ScimDirectorySyncActor object`

        - `type: optional "scim_directory_sync_actor"`

          default: scim_directory_sync_actor

        - `directory_id: string`

        - `workos_event_id: string`

        - `idp_connection_type: optional string or null`

      - `FederatedIdentityActor object`

        A federated external workload authenticated via a verified OIDC token.

        Carries the verified issuer, subject, and audience claims from the
        presented JWT.

        - `type: optional "federated_identity_actor"`

          default: federated_identity_actor

        - `issuer: string`

        - `subject: string`

        - `audience: optional array of string`

        - `ip_address: optional string or null`

        - `user_agent: optional string or null`

      - `FederatedActor object`

        An external identity asserted by a trusted provider — a cloud-provider
        gateway or a customer-registered federation issuer — acting without an
        Anthropic-provisioned account or service account.

        - `type: optional "federated_actor"`

          default: federated_actor

        - `provider: Aws or Azure or Gcp or Oidc`

          - `Aws object`

            Asserting party: the AWS account the organization is bound to.

            - `type: optional "aws"`

              default: aws

            - `account_id: string`

            - `signed_principal: string`

              The AWS-signed ARN of the IAM principal that requested the token.

          - `Azure object`

            Asserting party: the Azure subscription the organization is bound to.

            - `type: optional "azure"`

              default: azure

            - `subscription_id: string`

          - `Gcp object`

            Asserting party: the GCP project the organization is bound to.

            - `type: optional "gcp"`

              default: gcp

            - `project_number: string`

          - `Oidc object`

            Asserting party: a customer-registered OIDC federation issuer.

            - `type: optional "oidc"`

              default: oidc

            - `issuer: optional string or null`

              The federation issuer's URL. Null when the presented credential failed verification.

        - `ip_address: optional string or null`

        - `subject: optional string or null`

          The provider's verified identifier for the caller; its form depends on the provider.

        - `user_agent: optional string or null`

      - `AttestedDeviceActor object`

        An attested mobile device authenticated via Apple App Attest.

        - `type: optional "attested_device_actor"`

          default: attested_device_actor

        - `external_client_id: string`

        - `kid_hash: string`

        - `ip_address: optional string or null`

        - `user_agent: optional string or null`

    - `oauth_app_id: string`

      Tagged ID of the created app

    - `id: optional string`

      Unique identifier for the activity e.g. 'activity_abcd1234'

    - `created_at: optional string`

      When this activity occurred.

      format: date-time

    - `operator_service_account_id: optional string or null`

      Tagged ID of the app's operator service account, which the app's back end authenticates as when it calls the Claude API. Null or absent if none was set when the app was created, and for an app that uses Apple App Attest.

    - `organization_id: optional string or null`

      Organization ID this activity is associated with

    - `organization_uuid: optional string or null`

      Organization UUID where the activity occurred. Null when the activity is not tied to an organization (for example, login and logout events or calls to the Compliance API).

    - `redirect_uris: optional array of string`

      URIs that users may be sent back to after they authorize the app. Empty for an app that uses Apple App Attest.

    - `workspace_id: optional string or null`

      Tagged ID of the workspace the app is scoped to. Null or absent if the app is not scoped to a workspace.

  - `PlatformOAuthAppRevoked object`

    An OAuth app was revoked.

    - `type: optional "platform_oauth_app_revoked"`

      default: platform_oauth_app_revoked

    - `actor: APIActor or UserActor or UnauthenticatedUserActor or 9 more`

      - `APIActor object`

        - `type: optional "api_actor"`

          default: api_actor

        - `api_key_id: string`

        - `ip_address: string`

        - `user_agent: string`

      - `UserActor object`

        - `type: optional "user_actor"`

          default: user_actor

        - `email_address: string`

          format: email

        - `ip_address: string`

        - `user_agent: string`

        - `user_id: string`

      - `UnauthenticatedUserActor object`

        - `type: optional "unauthenticated_user_actor"`

          default: unauthenticated_user_actor

        - `ip_address: string`

        - `user_agent: string`

        - `unauthenticated_email_address: optional string or null`

          format: email

      - `AnthropicActor object`

        - `type: optional "anthropic_actor"`

          default: anthropic_actor

        - `email_address: optional string or null`

          format: email

      - `SystemActor object`

        Automated background processing performed by Anthropic systems, acting
        without a user or customer credential.

        - `type: optional "system_actor"`

          default: system_actor

        - `service: optional string or null`

          Name of the automated process that performed the action, when known.

      - `AgentActor object`

        An agent acting under its own identity rather than a user's.

        - `type: optional "agent_actor"`

          default: agent_actor

        - `agent_id: string`

          The agent's ID, such as "cagt_01HX...".

      - `AdminAPIKeyActor object`

        - `type: optional "admin_api_key_actor"`

          default: admin_api_key_actor

        - `admin_api_key_id: string`

        - `ip_address: string`

        - `user_agent: string`

      - `ServiceAccountActor object`

        - `type: optional "service_account_actor"`

          default: service_account_actor

        - `ip_address: string`

        - `service_account_id: string`

        - `user_agent: string`

      - `ScimDirectorySyncActor object`

        - `type: optional "scim_directory_sync_actor"`

          default: scim_directory_sync_actor

        - `directory_id: string`

        - `workos_event_id: string`

        - `idp_connection_type: optional string or null`

      - `FederatedIdentityActor object`

        A federated external workload authenticated via a verified OIDC token.

        Carries the verified issuer, subject, and audience claims from the
        presented JWT.

        - `type: optional "federated_identity_actor"`

          default: federated_identity_actor

        - `issuer: string`

        - `subject: string`

        - `audience: optional array of string`

        - `ip_address: optional string or null`

        - `user_agent: optional string or null`

      - `FederatedActor object`

        An external identity asserted by a trusted provider — a cloud-provider
        gateway or a customer-registered federation issuer — acting without an
        Anthropic-provisioned account or service account.

        - `type: optional "federated_actor"`

          default: federated_actor

        - `provider: Aws or Azure or Gcp or Oidc`

          - `Aws object`

            Asserting party: the AWS account the organization is bound to.

            - `type: optional "aws"`

              default: aws

            - `account_id: string`

            - `signed_principal: string`

              The AWS-signed ARN of the IAM principal that requested the token.

          - `Azure object`

            Asserting party: the Azure subscription the organization is bound to.

            - `type: optional "azure"`

              default: azure

            - `subscription_id: string`

          - `Gcp object`

            Asserting party: the GCP project the organization is bound to.

            - `type: optional "gcp"`

              default: gcp

            - `project_number: string`

          - `Oidc object`

            Asserting party: a customer-registered OIDC federation issuer.

            - `type: optional "oidc"`

              default: oidc

            - `issuer: optional string or null`

              The federation issuer's URL. Null when the presented credential failed verification.

        - `ip_address: optional string or null`

        - `subject: optional string or null`

          The provider's verified identifier for the caller; its form depends on the provider.

        - `user_agent: optional string or null`

      - `AttestedDeviceActor object`

        An attested mobile device authenticated via Apple App Attest.

        - `type: optional "attested_device_actor"`

          default: attested_device_actor

        - `external_client_id: string`

        - `kid_hash: string`

        - `ip_address: optional string or null`

        - `user_agent: optional string or null`

    - `oauth_app_id: string`

      Tagged ID of the revoked app

    - `id: optional string`

      Unique identifier for the activity e.g. 'activity_abcd1234'

    - `created_at: optional string`

      When this activity occurred.

      format: date-time

    - `organization_id: optional string or null`

      Organization ID this activity is associated with

    - `organization_uuid: optional string or null`

      Organization UUID where the activity occurred. Null when the activity is not tied to an organization (for example, login and logout events or calls to the Compliance API).

  - `PlatformOAuthAppUpdated object`

    An OAuth app was updated.

    - `type: optional "platform_oauth_app_updated"`

      default: platform_oauth_app_updated

    - `actor: APIActor or UserActor or UnauthenticatedUserActor or 9 more`

      - `APIActor object`

        - `type: optional "api_actor"`

          default: api_actor

        - `api_key_id: string`

        - `ip_address: string`

        - `user_agent: string`

      - `UserActor object`

        - `type: optional "user_actor"`

          default: user_actor

        - `email_address: string`

          format: email

        - `ip_address: string`

        - `user_agent: string`

        - `user_id: string`

      - `UnauthenticatedUserActor object`

        - `type: optional "unauthenticated_user_actor"`

          default: unauthenticated_user_actor

        - `ip_address: string`

        - `user_agent: string`

        - `unauthenticated_email_address: optional string or null`

          format: email

      - `AnthropicActor object`

        - `type: optional "anthropic_actor"`

          default: anthropic_actor

        - `email_address: optional string or null`

          format: email

      - `SystemActor object`

        Automated background processing performed by Anthropic systems, acting
        without a user or customer credential.

        - `type: optional "system_actor"`

          default: system_actor

        - `service: optional string or null`

          Name of the automated process that performed the action, when known.

      - `AgentActor object`

        An agent acting under its own identity rather than a user's.

        - `type: optional "agent_actor"`

          default: agent_actor

        - `agent_id: string`

          The agent's ID, such as "cagt_01HX...".

      - `AdminAPIKeyActor object`

        - `type: optional "admin_api_key_actor"`

          default: admin_api_key_actor

        - `admin_api_key_id: string`

        - `ip_address: string`

        - `user_agent: string`

      - `ServiceAccountActor object`

        - `type: optional "service_account_actor"`

          default: service_account_actor

        - `ip_address: string`

        - `service_account_id: string`

        - `user_agent: string`

      - `ScimDirectorySyncActor object`

        - `type: optional "scim_directory_sync_actor"`

          default: scim_directory_sync_actor

        - `directory_id: string`

        - `workos_event_id: string`

        - `idp_connection_type: optional string or null`

      - `FederatedIdentityActor object`

        A federated external workload authenticated via a verified OIDC token.

        Carries the verified issuer, subject, and audience claims from the
        presented JWT.

        - `type: optional "federated_identity_actor"`

          default: federated_identity_actor

        - `issuer: string`

        - `subject: string`

        - `audience: optional array of string`

        - `ip_address: optional string or null`

        - `user_agent: optional string or null`

      - `FederatedActor object`

        An external identity asserted by a trusted provider — a cloud-provider
        gateway or a customer-registered federation issuer — acting without an
        Anthropic-provisioned account or service account.

        - `type: optional "federated_actor"`

          default: federated_actor

        - `provider: Aws or Azure or Gcp or Oidc`

          - `Aws object`

            Asserting party: the AWS account the organization is bound to.

            - `type: optional "aws"`

              default: aws

            - `account_id: string`

            - `signed_principal: string`

              The AWS-signed ARN of the IAM principal that requested the token.

          - `Azure object`

            Asserting party: the Azure subscription the organization is bound to.

            - `type: optional "azure"`

              default: azure

            - `subscription_id: string`

          - `Gcp object`

            Asserting party: the GCP project the organization is bound to.

            - `type: optional "gcp"`

              default: gcp

            - `project_number: string`

          - `Oidc object`

            Asserting party: a customer-registered OIDC federation issuer.

            - `type: optional "oidc"`

              default: oidc

            - `issuer: optional string or null`

              The federation issuer's URL. Null when the presented credential failed verification.

        - `ip_address: optional string or null`

        - `subject: optional string or null`

          The provider's verified identifier for the caller; its form depends on the provider.

        - `user_agent: optional string or null`

      - `AttestedDeviceActor object`

        An attested mobile device authenticated via Apple App Attest.

        - `type: optional "attested_device_actor"`

          default: attested_device_actor

        - `external_client_id: string`

        - `kid_hash: string`

        - `ip_address: optional string or null`

        - `user_agent: optional string or null`

    - `oauth_app_id: string`

      Tagged ID of the updated app

    - `id: optional string`

      Unique identifier for the activity e.g. 'activity_abcd1234'

    - `created_at: optional string`

      When this activity occurred.

      format: date-time

    - `organization_id: optional string or null`

      Organization ID this activity is associated with

    - `organization_uuid: optional string or null`

      Organization UUID where the activity occurred. Null when the activity is not tied to an organization (for example, login and logout events or calls to the Compliance API).

    - `updates: optional array of object`

      The field-level changes applied in this update

      - `type: "apple_ios_attestation_environment" or "apple_ios_bundles" or "client_federation_rule_id" or 11 more`

        The OAuth app field that changed

        - `"apple_ios_attestation_environment"`

        - `"apple_ios_bundles"`

        - `"client_federation_rule_id"`

        - `"display_name"`

        - `"homepage_uri"`

        - `"logo_image_sha256"`

        - `"logo_uri"`

        - `"name"`

        - `"redirect_uris"`

        - `"scopes"`

        - `"status"`

        - `"unspecified"`

        - `"user_restrictions"`

        - `"verification_status"`

      - `current_value: string`

        Field value immediately after this change

      - `previous_value: string`

        Field value immediately before this change

  - `PlatformOAuthConnectionGranted object`

    A member of the organization approved an OAuth app's request to connect, creating a new OAuth connection.

    - `type: optional "platform_oauth_connection_granted"`

      default: platform_oauth_connection_granted

    - `actor: APIActor or UserActor or UnauthenticatedUserActor or 9 more`

      - `APIActor object`

        - `type: optional "api_actor"`

          default: api_actor

        - `api_key_id: string`

        - `ip_address: string`

        - `user_agent: string`

      - `UserActor object`

        - `type: optional "user_actor"`

          default: user_actor

        - `email_address: string`

          format: email

        - `ip_address: string`

        - `user_agent: string`

        - `user_id: string`

      - `UnauthenticatedUserActor object`

        - `type: optional "unauthenticated_user_actor"`

          default: unauthenticated_user_actor

        - `ip_address: string`

        - `user_agent: string`

        - `unauthenticated_email_address: optional string or null`

          format: email

      - `AnthropicActor object`

        - `type: optional "anthropic_actor"`

          default: anthropic_actor

        - `email_address: optional string or null`

          format: email

      - `SystemActor object`

        Automated background processing performed by Anthropic systems, acting
        without a user or customer credential.

        - `type: optional "system_actor"`

          default: system_actor

        - `service: optional string or null`

          Name of the automated process that performed the action, when known.

      - `AgentActor object`

        An agent acting under its own identity rather than a user's.

        - `type: optional "agent_actor"`

          default: agent_actor

        - `agent_id: string`

          The agent's ID, such as "cagt_01HX...".

      - `AdminAPIKeyActor object`

        - `type: optional "admin_api_key_actor"`

          default: admin_api_key_actor

        - `admin_api_key_id: string`

        - `ip_address: string`

        - `user_agent: string`

      - `ServiceAccountActor object`

        - `type: optional "service_account_actor"`

          default: service_account_actor

        - `ip_address: string`

        - `service_account_id: string`

        - `user_agent: string`

      - `ScimDirectorySyncActor object`

        - `type: optional "scim_directory_sync_actor"`

          default: scim_directory_sync_actor

        - `directory_id: string`

        - `workos_event_id: string`

        - `idp_connection_type: optional string or null`

      - `FederatedIdentityActor object`

        A federated external workload authenticated via a verified OIDC token.

        Carries the verified issuer, subject, and audience claims from the
        presented JWT.

        - `type: optional "federated_identity_actor"`

          default: federated_identity_actor

        - `issuer: string`

        - `subject: string`

        - `audience: optional array of string`

        - `ip_address: optional string or null`

        - `user_agent: optional string or null`

      - `FederatedActor object`

        An external identity asserted by a trusted provider — a cloud-provider
        gateway or a customer-registered federation issuer — acting without an
        Anthropic-provisioned account or service account.

        - `type: optional "federated_actor"`

          default: federated_actor

        - `provider: Aws or Azure or Gcp or Oidc`

          - `Aws object`

            Asserting party: the AWS account the organization is bound to.

            - `type: optional "aws"`

              default: aws

            - `account_id: string`

            - `signed_principal: string`

              The AWS-signed ARN of the IAM principal that requested the token.

          - `Azure object`

            Asserting party: the Azure subscription the organization is bound to.

            - `type: optional "azure"`

              default: azure

            - `subscription_id: string`

          - `Gcp object`

            Asserting party: the GCP project the organization is bound to.

            - `type: optional "gcp"`

              default: gcp

            - `project_number: string`

          - `Oidc object`

            Asserting party: a customer-registered OIDC federation issuer.

            - `type: optional "oidc"`

              default: oidc

            - `issuer: optional string or null`

              The federation issuer's URL. Null when the presented credential failed verification.

        - `ip_address: optional string or null`

        - `subject: optional string or null`

          The provider's verified identifier for the caller; its form depends on the provider.

        - `user_agent: optional string or null`

      - `AttestedDeviceActor object`

        An attested mobile device authenticated via Apple App Attest.

        - `type: optional "attested_device_actor"`

          default: attested_device_actor

        - `external_client_id: string`

        - `kid_hash: string`

        - `ip_address: optional string or null`

        - `user_agent: optional string or null`

    - `oauth_client_id: string`

      OAuth client ID of the app the connection was granted to: either a tagged ID (clid_…), which may belong to an app another organization registered, or an untagged UUID

    - `oauth_connection_id: string`

      Tagged ID of the granted OAuth connection

    - `id: optional string`

      Unique identifier for the activity e.g. 'activity_abcd1234'

    - `created_at: optional string`

      When this activity occurred.

      format: date-time

    - `organization_id: optional string or null`

      Organization ID this activity is associated with

    - `organization_uuid: optional string or null`

      Organization UUID where the activity occurred. Null when the activity is not tied to an organization (for example, login and logout events or calls to the Compliance API).

  - `PlatformOAuthConnectionRevoked object`

    An OAuth connection, the consent given to an OAuth app, was revoked, so the app can no longer get new tokens through it. Not every revocation is recorded. One by the app, or by the organization that registered the app, is recorded, if at all, only in that organization.

    - `type: optional "platform_oauth_connection_revoked"`

      default: platform_oauth_connection_revoked

    - `actor: APIActor or UserActor or UnauthenticatedUserActor or 9 more`

      - `APIActor object`

        - `type: optional "api_actor"`

          default: api_actor

        - `api_key_id: string`

        - `ip_address: string`

        - `user_agent: string`

      - `UserActor object`

        - `type: optional "user_actor"`

          default: user_actor

        - `email_address: string`

          format: email

        - `ip_address: string`

        - `user_agent: string`

        - `user_id: string`

      - `UnauthenticatedUserActor object`

        - `type: optional "unauthenticated_user_actor"`

          default: unauthenticated_user_actor

        - `ip_address: string`

        - `user_agent: string`

        - `unauthenticated_email_address: optional string or null`

          format: email

      - `AnthropicActor object`

        - `type: optional "anthropic_actor"`

          default: anthropic_actor

        - `email_address: optional string or null`

          format: email

      - `SystemActor object`

        Automated background processing performed by Anthropic systems, acting
        without a user or customer credential.

        - `type: optional "system_actor"`

          default: system_actor

        - `service: optional string or null`

          Name of the automated process that performed the action, when known.

      - `AgentActor object`

        An agent acting under its own identity rather than a user's.

        - `type: optional "agent_actor"`

          default: agent_actor

        - `agent_id: string`

          The agent's ID, such as "cagt_01HX...".

      - `AdminAPIKeyActor object`

        - `type: optional "admin_api_key_actor"`

          default: admin_api_key_actor

        - `admin_api_key_id: string`

        - `ip_address: string`

        - `user_agent: string`

      - `ServiceAccountActor object`

        - `type: optional "service_account_actor"`

          default: service_account_actor

        - `ip_address: string`

        - `service_account_id: string`

        - `user_agent: string`

      - `ScimDirectorySyncActor object`

        - `type: optional "scim_directory_sync_actor"`

          default: scim_directory_sync_actor

        - `directory_id: string`

        - `workos_event_id: string`

        - `idp_connection_type: optional string or null`

      - `FederatedIdentityActor object`

        A federated external workload authenticated via a verified OIDC token.

        Carries the verified issuer, subject, and audience claims from the
        presented JWT.

        - `type: optional "federated_identity_actor"`

          default: federated_identity_actor

        - `issuer: string`

        - `subject: string`

        - `audience: optional array of string`

        - `ip_address: optional string or null`

        - `user_agent: optional string or null`

      - `FederatedActor object`

        An external identity asserted by a trusted provider — a cloud-provider
        gateway or a customer-registered federation issuer — acting without an
        Anthropic-provisioned account or service account.

        - `type: optional "federated_actor"`

          default: federated_actor

        - `provider: Aws or Azure or Gcp or Oidc`

          - `Aws object`

            Asserting party: the AWS account the organization is bound to.

            - `type: optional "aws"`

              default: aws

            - `account_id: string`

            - `signed_principal: string`

              The AWS-signed ARN of the IAM principal that requested the token.

          - `Azure object`

            Asserting party: the Azure subscription the organization is bound to.

            - `type: optional "azure"`

              default: azure

            - `subscription_id: string`

          - `Gcp object`

            Asserting party: the GCP project the organization is bound to.

            - `type: optional "gcp"`

              default: gcp

            - `project_number: string`

          - `Oidc object`

            Asserting party: a customer-registered OIDC federation issuer.

            - `type: optional "oidc"`

              default: oidc

            - `issuer: optional string or null`

              The federation issuer's URL. Null when the presented credential failed verification.

        - `ip_address: optional string or null`

        - `subject: optional string or null`

          The provider's verified identifier for the caller; its form depends on the provider.

        - `user_agent: optional string or null`

      - `AttestedDeviceActor object`

        An attested mobile device authenticated via Apple App Attest.

        - `type: optional "attested_device_actor"`

          default: attested_device_actor

        - `external_client_id: string`

        - `kid_hash: string`

        - `ip_address: optional string or null`

        - `user_agent: optional string or null`

    - `oauth_client_id: string`

      OAuth client ID of the app the connection was granted to: either a tagged ID (clid_…), which may belong to an app another organization registered, or an untagged UUID

    - `oauth_connection_id: string`

      Tagged ID of the revoked OAuth connection

    - `id: optional string`

      Unique identifier for the activity e.g. 'activity_abcd1234'

    - `created_at: optional string`

      When this activity occurred.

      format: date-time

    - `organization_id: optional string or null`

      Organization ID this activity is associated with

    - `organization_uuid: optional string or null`

      Organization UUID where the activity occurred. Null when the activity is not tied to an organization (for example, login and logout events or calls to the Compliance API).

    - `reason: optional "refresh_token_reused" or "superseded" or "unspecified" or null`

      Why the connection was revoked. `superseded`: a member's newer approval of the same app ended this connection; the record's actor is that member. `refresh_token_reused`: a refresh token issued through this connection was presented after it had already been replaced or revoked; the actor is a system actor, because no person acted. Absent when a person revoked the connection directly (the actor says who), when the app itself revoked it, when a system actor revoked it for a reason not listed here, and on older records. Values may be added over time; treat an unrecognized value as another reason. `unspecified` is never recorded.

      - `"refresh_token_reused"`

      - `"superseded"`

      - `"unspecified"`

  - `PlatformOrganizationCreated object`

    An owner of the organization created a Claude Console organization under the same parent organization.

    - `type: optional "platform_organization_created"`

      default: platform_organization_created

    - `actor: APIActor or UserActor or UnauthenticatedUserActor or 9 more`

      - `APIActor object`

        - `type: optional "api_actor"`

          default: api_actor

        - `api_key_id: string`

        - `ip_address: string`

        - `user_agent: string`

      - `UserActor object`

        - `type: optional "user_actor"`

          default: user_actor

        - `email_address: string`

          format: email

        - `ip_address: string`

        - `user_agent: string`

        - `user_id: string`

      - `UnauthenticatedUserActor object`

        - `type: optional "unauthenticated_user_actor"`

          default: unauthenticated_user_actor

        - `ip_address: string`

        - `user_agent: string`

        - `unauthenticated_email_address: optional string or null`

          format: email

      - `AnthropicActor object`

        - `type: optional "anthropic_actor"`

          default: anthropic_actor

        - `email_address: optional string or null`

          format: email

      - `SystemActor object`

        Automated background processing performed by Anthropic systems, acting
        without a user or customer credential.

        - `type: optional "system_actor"`

          default: system_actor

        - `service: optional string or null`

          Name of the automated process that performed the action, when known.

      - `AgentActor object`

        An agent acting under its own identity rather than a user's.

        - `type: optional "agent_actor"`

          default: agent_actor

        - `agent_id: string`

          The agent's ID, such as "cagt_01HX...".

      - `AdminAPIKeyActor object`

        - `type: optional "admin_api_key_actor"`

          default: admin_api_key_actor

        - `admin_api_key_id: string`

        - `ip_address: string`

        - `user_agent: string`

      - `ServiceAccountActor object`

        - `type: optional "service_account_actor"`

          default: service_account_actor

        - `ip_address: string`

        - `service_account_id: string`

        - `user_agent: string`

      - `ScimDirectorySyncActor object`

        - `type: optional "scim_directory_sync_actor"`

          default: scim_directory_sync_actor

        - `directory_id: string`

        - `workos_event_id: string`

        - `idp_connection_type: optional string or null`

      - `FederatedIdentityActor object`

        A federated external workload authenticated via a verified OIDC token.

        Carries the verified issuer, subject, and audience claims from the
        presented JWT.

        - `type: optional "federated_identity_actor"`

          default: federated_identity_actor

        - `issuer: string`

        - `subject: string`

        - `audience: optional array of string`

        - `ip_address: optional string or null`

        - `user_agent: optional string or null`

      - `FederatedActor object`

        An external identity asserted by a trusted provider — a cloud-provider
        gateway or a customer-registered federation issuer — acting without an
        Anthropic-provisioned account or service account.

        - `type: optional "federated_actor"`

          default: federated_actor

        - `provider: Aws or Azure or Gcp or Oidc`

          - `Aws object`

            Asserting party: the AWS account the organization is bound to.

            - `type: optional "aws"`

              default: aws

            - `account_id: string`

            - `signed_principal: string`

              The AWS-signed ARN of the IAM principal that requested the token.

          - `Azure object`

            Asserting party: the Azure subscription the organization is bound to.

            - `type: optional "azure"`

              default: azure

            - `subscription_id: string`

          - `Gcp object`

            Asserting party: the GCP project the organization is bound to.

            - `type: optional "gcp"`

              default: gcp

            - `project_number: string`

          - `Oidc object`

            Asserting party: a customer-registered OIDC federation issuer.

            - `type: optional "oidc"`

              default: oidc

            - `issuer: optional string or null`

              The federation issuer's URL. Null when the presented credential failed verification.

        - `ip_address: optional string or null`

        - `subject: optional string or null`

          The provider's verified identifier for the caller; its form depends on the provider.

        - `user_agent: optional string or null`

      - `AttestedDeviceActor object`

        An attested mobile device authenticated via Apple App Attest.

        - `type: optional "attested_device_actor"`

          default: attested_device_actor

        - `external_client_id: string`

        - `kid_hash: string`

        - `ip_address: optional string or null`

        - `user_agent: optional string or null`

    - `admin_email: string`

      The email address of the new organization's initial administrator.

    - `parent_organization_id: string`

      The parent organization both organizations belong to, e.g. "parent_org_01HX...".

    - `id: optional string`

      Unique identifier for the activity e.g. 'activity_abcd1234'

    - `created_at: optional string`

      When this activity occurred.

      format: date-time

    - `created_organization_uuid: optional string or null`

      The UUID of the Claude Console organization that was created. Not set on events recorded before this field existed.

    - `organization_id: optional string or null`

      Organization ID this activity is associated with

    - `organization_uuid: optional string or null`

      Organization UUID where the activity occurred. Null when the activity is not tied to an organization (for example, login and logout events or calls to the Compliance API).

    - `created_organization_id: string`

      **Deprecated**

      The Claude Console organization that was created, e.g. "org_01HX...". Deprecated: use created_organization_uuid instead.

  - `PlatformPluginDirectorySubmissionCreated object`

    A plugin directory submission was created on the API platform. A plugin directory submission is a request to list a plugin in the public plugin directory.

    - `type: optional "platform_plugin_directory_submission_created"`

      default: platform_plugin_directory_submission_created

    - `actor: APIActor or UserActor or UnauthenticatedUserActor or 9 more`

      - `APIActor object`

        - `type: optional "api_actor"`

          default: api_actor

        - `api_key_id: string`

        - `ip_address: string`

        - `user_agent: string`

      - `UserActor object`

        - `type: optional "user_actor"`

          default: user_actor

        - `email_address: string`

          format: email

        - `ip_address: string`

        - `user_agent: string`

        - `user_id: string`

      - `UnauthenticatedUserActor object`

        - `type: optional "unauthenticated_user_actor"`

          default: unauthenticated_user_actor

        - `ip_address: string`

        - `user_agent: string`

        - `unauthenticated_email_address: optional string or null`

          format: email

      - `AnthropicActor object`

        - `type: optional "anthropic_actor"`

          default: anthropic_actor

        - `email_address: optional string or null`

          format: email

      - `SystemActor object`

        Automated background processing performed by Anthropic systems, acting
        without a user or customer credential.

        - `type: optional "system_actor"`

          default: system_actor

        - `service: optional string or null`

          Name of the automated process that performed the action, when known.

      - `AgentActor object`

        An agent acting under its own identity rather than a user's.

        - `type: optional "agent_actor"`

          default: agent_actor

        - `agent_id: string`

          The agent's ID, such as "cagt_01HX...".

      - `AdminAPIKeyActor object`

        - `type: optional "admin_api_key_actor"`

          default: admin_api_key_actor

        - `admin_api_key_id: string`

        - `ip_address: string`

        - `user_agent: string`

      - `ServiceAccountActor object`

        - `type: optional "service_account_actor"`

          default: service_account_actor

        - `ip_address: string`

        - `service_account_id: string`

        - `user_agent: string`

      - `ScimDirectorySyncActor object`

        - `type: optional "scim_directory_sync_actor"`

          default: scim_directory_sync_actor

        - `directory_id: string`

        - `workos_event_id: string`

        - `idp_connection_type: optional string or null`

      - `FederatedIdentityActor object`

        A federated external workload authenticated via a verified OIDC token.

        Carries the verified issuer, subject, and audience claims from the
        presented JWT.

        - `type: optional "federated_identity_actor"`

          default: federated_identity_actor

        - `issuer: string`

        - `subject: string`

        - `audience: optional array of string`

        - `ip_address: optional string or null`

        - `user_agent: optional string or null`

      - `FederatedActor object`

        An external identity asserted by a trusted provider — a cloud-provider
        gateway or a customer-registered federation issuer — acting without an
        Anthropic-provisioned account or service account.

        - `type: optional "federated_actor"`

          default: federated_actor

        - `provider: Aws or Azure or Gcp or Oidc`

          - `Aws object`

            Asserting party: the AWS account the organization is bound to.

            - `type: optional "aws"`

              default: aws

            - `account_id: string`

            - `signed_principal: string`

              The AWS-signed ARN of the IAM principal that requested the token.

          - `Azure object`

            Asserting party: the Azure subscription the organization is bound to.

            - `type: optional "azure"`

              default: azure

            - `subscription_id: string`

          - `Gcp object`

            Asserting party: the GCP project the organization is bound to.

            - `type: optional "gcp"`

              default: gcp

            - `project_number: string`

          - `Oidc object`

            Asserting party: a customer-registered OIDC federation issuer.

            - `type: optional "oidc"`

              default: oidc

            - `issuer: optional string or null`

              The federation issuer's URL. Null when the presented credential failed verification.

        - `ip_address: optional string or null`

        - `subject: optional string or null`

          The provider's verified identifier for the caller; its form depends on the provider.

        - `user_agent: optional string or null`

      - `AttestedDeviceActor object`

        An attested mobile device authenticated via Apple App Attest.

        - `type: optional "attested_device_actor"`

          default: attested_device_actor

        - `external_client_id: string`

        - `kid_hash: string`

        - `ip_address: optional string or null`

        - `user_agent: optional string or null`

    - `plugin_name: string`

      The name of the plugin being submitted.

    - `submission_id: string`

      The submission that was created, e.g. "psub_01HX...".

    - `id: optional string`

      Unique identifier for the activity e.g. 'activity_abcd1234'

    - `created_at: optional string`

      When this activity occurred.

      format: date-time

    - `organization_id: optional string or null`

      Organization ID this activity is associated with

    - `organization_uuid: optional string or null`

      Organization UUID where the activity occurred. Null when the activity is not tied to an organization (for example, login and logout events or calls to the Compliance API).

  - `PlatformPluginDirectorySubmissionDeleted object`

    A plugin directory submission was deleted on the API platform.

    - `type: optional "platform_plugin_directory_submission_deleted"`

      default: platform_plugin_directory_submission_deleted

    - `actor: APIActor or UserActor or UnauthenticatedUserActor or 9 more`

      - `APIActor object`

        - `type: optional "api_actor"`

          default: api_actor

        - `api_key_id: string`

        - `ip_address: string`

        - `user_agent: string`

      - `UserActor object`

        - `type: optional "user_actor"`

          default: user_actor

        - `email_address: string`

          format: email

        - `ip_address: string`

        - `user_agent: string`

        - `user_id: string`

      - `UnauthenticatedUserActor object`

        - `type: optional "unauthenticated_user_actor"`

          default: unauthenticated_user_actor

        - `ip_address: string`

        - `user_agent: string`

        - `unauthenticated_email_address: optional string or null`

          format: email

      - `AnthropicActor object`

        - `type: optional "anthropic_actor"`

          default: anthropic_actor

        - `email_address: optional string or null`

          format: email

      - `SystemActor object`

        Automated background processing performed by Anthropic systems, acting
        without a user or customer credential.

        - `type: optional "system_actor"`

          default: system_actor

        - `service: optional string or null`

          Name of the automated process that performed the action, when known.

      - `AgentActor object`

        An agent acting under its own identity rather than a user's.

        - `type: optional "agent_actor"`

          default: agent_actor

        - `agent_id: string`

          The agent's ID, such as "cagt_01HX...".

      - `AdminAPIKeyActor object`

        - `type: optional "admin_api_key_actor"`

          default: admin_api_key_actor

        - `admin_api_key_id: string`

        - `ip_address: string`

        - `user_agent: string`

      - `ServiceAccountActor object`

        - `type: optional "service_account_actor"`

          default: service_account_actor

        - `ip_address: string`

        - `service_account_id: string`

        - `user_agent: string`

      - `ScimDirectorySyncActor object`

        - `type: optional "scim_directory_sync_actor"`

          default: scim_directory_sync_actor

        - `directory_id: string`

        - `workos_event_id: string`

        - `idp_connection_type: optional string or null`

      - `FederatedIdentityActor object`

        A federated external workload authenticated via a verified OIDC token.

        Carries the verified issuer, subject, and audience claims from the
        presented JWT.

        - `type: optional "federated_identity_actor"`

          default: federated_identity_actor

        - `issuer: string`

        - `subject: string`

        - `audience: optional array of string`

        - `ip_address: optional string or null`

        - `user_agent: optional string or null`

      - `FederatedActor object`

        An external identity asserted by a trusted provider — a cloud-provider
        gateway or a customer-registered federation issuer — acting without an
        Anthropic-provisioned account or service account.

        - `type: optional "federated_actor"`

          default: federated_actor

        - `provider: Aws or Azure or Gcp or Oidc`

          - `Aws object`

            Asserting party: the AWS account the organization is bound to.

            - `type: optional "aws"`

              default: aws

            - `account_id: string`

            - `signed_principal: string`

              The AWS-signed ARN of the IAM principal that requested the token.

          - `Azure object`

            Asserting party: the Azure subscription the organization is bound to.

            - `type: optional "azure"`

              default: azure

            - `subscription_id: string`

          - `Gcp object`

            Asserting party: the GCP project the organization is bound to.

            - `type: optional "gcp"`

              default: gcp

            - `project_number: string`

          - `Oidc object`

            Asserting party: a customer-registered OIDC federation issuer.

            - `type: optional "oidc"`

              default: oidc

            - `issuer: optional string or null`

              The federation issuer's URL. Null when the presented credential failed verification.

        - `ip_address: optional string or null`

        - `subject: optional string or null`

          The provider's verified identifier for the caller; its form depends on the provider.

        - `user_agent: optional string or null`

      - `AttestedDeviceActor object`

        An attested mobile device authenticated via Apple App Attest.

        - `type: optional "attested_device_actor"`

          default: attested_device_actor

        - `external_client_id: string`

        - `kid_hash: string`

        - `ip_address: optional string or null`

        - `user_agent: optional string or null`

    - `submission_id: string`

      The submission that was deleted, e.g. "psub_01HX...".

    - `id: optional string`

      Unique identifier for the activity e.g. 'activity_abcd1234'

    - `created_at: optional string`

      When this activity occurred.

      format: date-time

    - `organization_id: optional string or null`

      Organization ID this activity is associated with

    - `organization_uuid: optional string or null`

      Organization UUID where the activity occurred. Null when the activity is not tied to an organization (for example, login and logout events or calls to the Compliance API).

  - `PlatformPluginDirectorySubmissionUpdated object`

    A plugin directory submission was updated on the API platform.

    - `type: optional "platform_plugin_directory_submission_updated"`

      default: platform_plugin_directory_submission_updated

    - `actor: APIActor or UserActor or UnauthenticatedUserActor or 9 more`

      - `APIActor object`

        - `type: optional "api_actor"`

          default: api_actor

        - `api_key_id: string`

        - `ip_address: string`

        - `user_agent: string`

      - `UserActor object`

        - `type: optional "user_actor"`

          default: user_actor

        - `email_address: string`

          format: email

        - `ip_address: string`

        - `user_agent: string`

        - `user_id: string`

      - `UnauthenticatedUserActor object`

        - `type: optional "unauthenticated_user_actor"`

          default: unauthenticated_user_actor

        - `ip_address: string`

        - `user_agent: string`

        - `unauthenticated_email_address: optional string or null`

          format: email

      - `AnthropicActor object`

        - `type: optional "anthropic_actor"`

          default: anthropic_actor

        - `email_address: optional string or null`

          format: email

      - `SystemActor object`

        Automated background processing performed by Anthropic systems, acting
        without a user or customer credential.

        - `type: optional "system_actor"`

          default: system_actor

        - `service: optional string or null`

          Name of the automated process that performed the action, when known.

      - `AgentActor object`

        An agent acting under its own identity rather than a user's.

        - `type: optional "agent_actor"`

          default: agent_actor

        - `agent_id: string`

          The agent's ID, such as "cagt_01HX...".

      - `AdminAPIKeyActor object`

        - `type: optional "admin_api_key_actor"`

          default: admin_api_key_actor

        - `admin_api_key_id: string`

        - `ip_address: string`

        - `user_agent: string`

      - `ServiceAccountActor object`

        - `type: optional "service_account_actor"`

          default: service_account_actor

        - `ip_address: string`

        - `service_account_id: string`

        - `user_agent: string`

      - `ScimDirectorySyncActor object`

        - `type: optional "scim_directory_sync_actor"`

          default: scim_directory_sync_actor

        - `directory_id: string`

        - `workos_event_id: string`

        - `idp_connection_type: optional string or null`

      - `FederatedIdentityActor object`

        A federated external workload authenticated via a verified OIDC token.

        Carries the verified issuer, subject, and audience claims from the
        presented JWT.

        - `type: optional "federated_identity_actor"`

          default: federated_identity_actor

        - `issuer: string`

        - `subject: string`

        - `audience: optional array of string`

        - `ip_address: optional string or null`

        - `user_agent: optional string or null`

      - `FederatedActor object`

        An external identity asserted by a trusted provider — a cloud-provider
        gateway or a customer-registered federation issuer — acting without an
        Anthropic-provisioned account or service account.

        - `type: optional "federated_actor"`

          default: federated_actor

        - `provider: Aws or Azure or Gcp or Oidc`

          - `Aws object`

            Asserting party: the AWS account the organization is bound to.

            - `type: optional "aws"`

              default: aws

            - `account_id: string`

            - `signed_principal: string`

              The AWS-signed ARN of the IAM principal that requested the token.

          - `Azure object`

            Asserting party: the Azure subscription the organization is bound to.

            - `type: optional "azure"`

              default: azure

            - `subscription_id: string`

          - `Gcp object`

            Asserting party: the GCP project the organization is bound to.

            - `type: optional "gcp"`

              default: gcp

            - `project_number: string`

          - `Oidc object`

            Asserting party: a customer-registered OIDC federation issuer.

            - `type: optional "oidc"`

              default: oidc

            - `issuer: optional string or null`

              The federation issuer's URL. Null when the presented credential failed verification.

        - `ip_address: optional string or null`

        - `subject: optional string or null`

          The provider's verified identifier for the caller; its form depends on the provider.

        - `user_agent: optional string or null`

      - `AttestedDeviceActor object`

        An attested mobile device authenticated via Apple App Attest.

        - `type: optional "attested_device_actor"`

          default: attested_device_actor

        - `external_client_id: string`

        - `kid_hash: string`

        - `ip_address: optional string or null`

        - `user_agent: optional string or null`

    - `status: string`

      The submission's status after the update.

    - `submission_id: string`

      The submission that was updated, e.g. "psub_01HX...".

    - `id: optional string`

      Unique identifier for the activity e.g. 'activity_abcd1234'

    - `created_at: optional string`

      When this activity occurred.

      format: date-time

    - `organization_id: optional string or null`

      Organization ID this activity is associated with

    - `organization_uuid: optional string or null`

      Organization UUID where the activity occurred. Null when the activity is not tied to an organization (for example, login and logout events or calls to the Compliance API).

  - `PlatformPrepaidCreditsPurchased object`

    Prepaid credits were purchased for the organization.

    - `type: optional "platform_prepaid_credits_purchased"`

      default: platform_prepaid_credits_purchased

    - `actor: APIActor or UserActor or UnauthenticatedUserActor or 9 more`

      - `APIActor object`

        - `type: optional "api_actor"`

          default: api_actor

        - `api_key_id: string`

        - `ip_address: string`

        - `user_agent: string`

      - `UserActor object`

        - `type: optional "user_actor"`

          default: user_actor

        - `email_address: string`

          format: email

        - `ip_address: string`

        - `user_agent: string`

        - `user_id: string`

      - `UnauthenticatedUserActor object`

        - `type: optional "unauthenticated_user_actor"`

          default: unauthenticated_user_actor

        - `ip_address: string`

        - `user_agent: string`

        - `unauthenticated_email_address: optional string or null`

          format: email

      - `AnthropicActor object`

        - `type: optional "anthropic_actor"`

          default: anthropic_actor

        - `email_address: optional string or null`

          format: email

      - `SystemActor object`

        Automated background processing performed by Anthropic systems, acting
        without a user or customer credential.

        - `type: optional "system_actor"`

          default: system_actor

        - `service: optional string or null`

          Name of the automated process that performed the action, when known.

      - `AgentActor object`

        An agent acting under its own identity rather than a user's.

        - `type: optional "agent_actor"`

          default: agent_actor

        - `agent_id: string`

          The agent's ID, such as "cagt_01HX...".

      - `AdminAPIKeyActor object`

        - `type: optional "admin_api_key_actor"`

          default: admin_api_key_actor

        - `admin_api_key_id: string`

        - `ip_address: string`

        - `user_agent: string`

      - `ServiceAccountActor object`

        - `type: optional "service_account_actor"`

          default: service_account_actor

        - `ip_address: string`

        - `service_account_id: string`

        - `user_agent: string`

      - `ScimDirectorySyncActor object`

        - `type: optional "scim_directory_sync_actor"`

          default: scim_directory_sync_actor

        - `directory_id: string`

        - `workos_event_id: string`

        - `idp_connection_type: optional string or null`

      - `FederatedIdentityActor object`

        A federated external workload authenticated via a verified OIDC token.

        Carries the verified issuer, subject, and audience claims from the
        presented JWT.

        - `type: optional "federated_identity_actor"`

          default: federated_identity_actor

        - `issuer: string`

        - `subject: string`

        - `audience: optional array of string`

        - `ip_address: optional string or null`

        - `user_agent: optional string or null`

      - `FederatedActor object`

        An external identity asserted by a trusted provider — a cloud-provider
        gateway or a customer-registered federation issuer — acting without an
        Anthropic-provisioned account or service account.

        - `type: optional "federated_actor"`

          default: federated_actor

        - `provider: Aws or Azure or Gcp or Oidc`

          - `Aws object`

            Asserting party: the AWS account the organization is bound to.

            - `type: optional "aws"`

              default: aws

            - `account_id: string`

            - `signed_principal: string`

              The AWS-signed ARN of the IAM principal that requested the token.

          - `Azure object`

            Asserting party: the Azure subscription the organization is bound to.

            - `type: optional "azure"`

              default: azure

            - `subscription_id: string`

          - `Gcp object`

            Asserting party: the GCP project the organization is bound to.

            - `type: optional "gcp"`

              default: gcp

            - `project_number: string`

          - `Oidc object`

            Asserting party: a customer-registered OIDC federation issuer.

            - `type: optional "oidc"`

              default: oidc

            - `issuer: optional string or null`

              The federation issuer's URL. Null when the presented credential failed verification.

        - `ip_address: optional string or null`

        - `subject: optional string or null`

          The provider's verified identifier for the caller; its form depends on the provider.

        - `user_agent: optional string or null`

      - `AttestedDeviceActor object`

        An attested mobile device authenticated via Apple App Attest.

        - `type: optional "attested_device_actor"`

          default: attested_device_actor

        - `external_client_id: string`

        - `kid_hash: string`

        - `ip_address: optional string or null`

        - `user_agent: optional string or null`

    - `amount_minor_units: number`

      The amount of credit granted by this purchase, in the smallest unit of `currency` (for example, cents when `currency` is "USD").

    - `currency: string`

      ISO 4217 currency code for the purchase, for example "USD".

    - `purchase_path: "api_credits" or "unspecified" or "usage_credits"`

      Which kind of credit was purchased: `api_credits` for API Console prepaid credits, or `usage_credits` for extra usage credits on a subscription plan.

      - `"api_credits"`

      - `"unspecified"`

      - `"usage_credits"`

    - `id: optional string`

      Unique identifier for the activity e.g. 'activity_abcd1234'

    - `bundle_id: optional string or null`

      The predefined credit bundle that was purchased, when the purchase was of a bundle rather than a custom amount.

    - `created_at: optional string`

      When this activity occurred.

      format: date-time

    - `organization_id: optional string or null`

      Organization ID this activity is associated with

    - `organization_uuid: optional string or null`

      Organization UUID where the activity occurred. Null when the activity is not tied to an organization (for example, login and logout events or calls to the Compliance API).

    - `purchase_id: optional string or null`

      The purchase that was paid, e.g. "cpur_01HX...".

  - `PlatformServiceAccountArchived object`

    A service account was archived.

    - `type: optional "platform_service_account_archived"`

      default: platform_service_account_archived

    - `actor: APIActor or UserActor or UnauthenticatedUserActor or 9 more`

      - `APIActor object`

        - `type: optional "api_actor"`

          default: api_actor

        - `api_key_id: string`

        - `ip_address: string`

        - `user_agent: string`

      - `UserActor object`

        - `type: optional "user_actor"`

          default: user_actor

        - `email_address: string`

          format: email

        - `ip_address: string`

        - `user_agent: string`

        - `user_id: string`

      - `UnauthenticatedUserActor object`

        - `type: optional "unauthenticated_user_actor"`

          default: unauthenticated_user_actor

        - `ip_address: string`

        - `user_agent: string`

        - `unauthenticated_email_address: optional string or null`

          format: email

      - `AnthropicActor object`

        - `type: optional "anthropic_actor"`

          default: anthropic_actor

        - `email_address: optional string or null`

          format: email

      - `SystemActor object`

        Automated background processing performed by Anthropic systems, acting
        without a user or customer credential.

        - `type: optional "system_actor"`

          default: system_actor

        - `service: optional string or null`

          Name of the automated process that performed the action, when known.

      - `AgentActor object`

        An agent acting under its own identity rather than a user's.

        - `type: optional "agent_actor"`

          default: agent_actor

        - `agent_id: string`

          The agent's ID, such as "cagt_01HX...".

      - `AdminAPIKeyActor object`

        - `type: optional "admin_api_key_actor"`

          default: admin_api_key_actor

        - `admin_api_key_id: string`

        - `ip_address: string`

        - `user_agent: string`

      - `ServiceAccountActor object`

        - `type: optional "service_account_actor"`

          default: service_account_actor

        - `ip_address: string`

        - `service_account_id: string`

        - `user_agent: string`

      - `ScimDirectorySyncActor object`

        - `type: optional "scim_directory_sync_actor"`

          default: scim_directory_sync_actor

        - `directory_id: string`

        - `workos_event_id: string`

        - `idp_connection_type: optional string or null`

      - `FederatedIdentityActor object`

        A federated external workload authenticated via a verified OIDC token.

        Carries the verified issuer, subject, and audience claims from the
        presented JWT.

        - `type: optional "federated_identity_actor"`

          default: federated_identity_actor

        - `issuer: string`

        - `subject: string`

        - `audience: optional array of string`

        - `ip_address: optional string or null`

        - `user_agent: optional string or null`

      - `FederatedActor object`

        An external identity asserted by a trusted provider — a cloud-provider
        gateway or a customer-registered federation issuer — acting without an
        Anthropic-provisioned account or service account.

        - `type: optional "federated_actor"`

          default: federated_actor

        - `provider: Aws or Azure or Gcp or Oidc`

          - `Aws object`

            Asserting party: the AWS account the organization is bound to.

            - `type: optional "aws"`

              default: aws

            - `account_id: string`

            - `signed_principal: string`

              The AWS-signed ARN of the IAM principal that requested the token.

          - `Azure object`

            Asserting party: the Azure subscription the organization is bound to.

            - `type: optional "azure"`

              default: azure

            - `subscription_id: string`

          - `Gcp object`

            Asserting party: the GCP project the organization is bound to.

            - `type: optional "gcp"`

              default: gcp

            - `project_number: string`

          - `Oidc object`

            Asserting party: a customer-registered OIDC federation issuer.

            - `type: optional "oidc"`

              default: oidc

            - `issuer: optional string or null`

              The federation issuer's URL. Null when the presented credential failed verification.

        - `ip_address: optional string or null`

        - `subject: optional string or null`

          The provider's verified identifier for the caller; its form depends on the provider.

        - `user_agent: optional string or null`

      - `AttestedDeviceActor object`

        An attested mobile device authenticated via Apple App Attest.

        - `type: optional "attested_device_actor"`

          default: attested_device_actor

        - `external_client_id: string`

        - `kid_hash: string`

        - `ip_address: optional string or null`

        - `user_agent: optional string or null`

    - `service_account_id: string`

      Tagged ID of the archived service account

    - `id: optional string`

      Unique identifier for the activity e.g. 'activity_abcd1234'

    - `created_at: optional string`

      When this activity occurred.

      format: date-time

    - `organization_id: optional string or null`

      Organization ID this activity is associated with

    - `organization_uuid: optional string or null`

      Organization UUID where the activity occurred. Null when the activity is not tied to an organization (for example, login and logout events or calls to the Compliance API).

  - `PlatformServiceAccountCreated object`

    A service account was created.

    - `type: optional "platform_service_account_created"`

      default: platform_service_account_created

    - `actor: APIActor or UserActor or UnauthenticatedUserActor or 9 more`

      - `APIActor object`

        - `type: optional "api_actor"`

          default: api_actor

        - `api_key_id: string`

        - `ip_address: string`

        - `user_agent: string`

      - `UserActor object`

        - `type: optional "user_actor"`

          default: user_actor

        - `email_address: string`

          format: email

        - `ip_address: string`

        - `user_agent: string`

        - `user_id: string`

      - `UnauthenticatedUserActor object`

        - `type: optional "unauthenticated_user_actor"`

          default: unauthenticated_user_actor

        - `ip_address: string`

        - `user_agent: string`

        - `unauthenticated_email_address: optional string or null`

          format: email

      - `AnthropicActor object`

        - `type: optional "anthropic_actor"`

          default: anthropic_actor

        - `email_address: optional string or null`

          format: email

      - `SystemActor object`

        Automated background processing performed by Anthropic systems, acting
        without a user or customer credential.

        - `type: optional "system_actor"`

          default: system_actor

        - `service: optional string or null`

          Name of the automated process that performed the action, when known.

      - `AgentActor object`

        An agent acting under its own identity rather than a user's.

        - `type: optional "agent_actor"`

          default: agent_actor

        - `agent_id: string`

          The agent's ID, such as "cagt_01HX...".

      - `AdminAPIKeyActor object`

        - `type: optional "admin_api_key_actor"`

          default: admin_api_key_actor

        - `admin_api_key_id: string`

        - `ip_address: string`

        - `user_agent: string`

      - `ServiceAccountActor object`

        - `type: optional "service_account_actor"`

          default: service_account_actor

        - `ip_address: string`

        - `service_account_id: string`

        - `user_agent: string`

      - `ScimDirectorySyncActor object`

        - `type: optional "scim_directory_sync_actor"`

          default: scim_directory_sync_actor

        - `directory_id: string`

        - `workos_event_id: string`

        - `idp_connection_type: optional string or null`

      - `FederatedIdentityActor object`

        A federated external workload authenticated via a verified OIDC token.

        Carries the verified issuer, subject, and audience claims from the
        presented JWT.

        - `type: optional "federated_identity_actor"`

          default: federated_identity_actor

        - `issuer: string`

        - `subject: string`

        - `audience: optional array of string`

        - `ip_address: optional string or null`

        - `user_agent: optional string or null`

      - `FederatedActor object`

        An external identity asserted by a trusted provider — a cloud-provider
        gateway or a customer-registered federation issuer — acting without an
        Anthropic-provisioned account or service account.

        - `type: optional "federated_actor"`

          default: federated_actor

        - `provider: Aws or Azure or Gcp or Oidc`

          - `Aws object`

            Asserting party: the AWS account the organization is bound to.

            - `type: optional "aws"`

              default: aws

            - `account_id: string`

            - `signed_principal: string`

              The AWS-signed ARN of the IAM principal that requested the token.

          - `Azure object`

            Asserting party: the Azure subscription the organization is bound to.

            - `type: optional "azure"`

              default: azure

            - `subscription_id: string`

          - `Gcp object`

            Asserting party: the GCP project the organization is bound to.

            - `type: optional "gcp"`

              default: gcp

            - `project_number: string`

          - `Oidc object`

            Asserting party: a customer-registered OIDC federation issuer.

            - `type: optional "oidc"`

              default: oidc

            - `issuer: optional string or null`

              The federation issuer's URL. Null when the presented credential failed verification.

        - `ip_address: optional string or null`

        - `subject: optional string or null`

          The provider's verified identifier for the caller; its form depends on the provider.

        - `user_agent: optional string or null`

      - `AttestedDeviceActor object`

        An attested mobile device authenticated via Apple App Attest.

        - `type: optional "attested_device_actor"`

          default: attested_device_actor

        - `external_client_id: string`

        - `kid_hash: string`

        - `ip_address: optional string or null`

        - `user_agent: optional string or null`

    - `organization_role: string`

      Organization role the service account was created with — typically "admin" or "developer". A role this service does not recognize is recorded verbatim.

    - `service_account_id: string`

      Tagged ID of the created service account, e.g. "svac_..."

    - `id: optional string`

      Unique identifier for the activity e.g. 'activity_abcd1234'

    - `created_at: optional string`

      When this activity occurred.

      format: date-time

    - `organization_id: optional string or null`

      Organization ID this activity is associated with

    - `organization_uuid: optional string or null`

      Organization UUID where the activity occurred. Null when the activity is not tied to an organization (for example, login and logout events or calls to the Compliance API).

  - `PlatformServiceAccountUpdated object`

    A service account was updated.

    - `type: optional "platform_service_account_updated"`

      default: platform_service_account_updated

    - `actor: APIActor or UserActor or UnauthenticatedUserActor or 9 more`

      - `APIActor object`

        - `type: optional "api_actor"`

          default: api_actor

        - `api_key_id: string`

        - `ip_address: string`

        - `user_agent: string`

      - `UserActor object`

        - `type: optional "user_actor"`

          default: user_actor

        - `email_address: string`

          format: email

        - `ip_address: string`

        - `user_agent: string`

        - `user_id: string`

      - `UnauthenticatedUserActor object`

        - `type: optional "unauthenticated_user_actor"`

          default: unauthenticated_user_actor

        - `ip_address: string`

        - `user_agent: string`

        - `unauthenticated_email_address: optional string or null`

          format: email

      - `AnthropicActor object`

        - `type: optional "anthropic_actor"`

          default: anthropic_actor

        - `email_address: optional string or null`

          format: email

      - `SystemActor object`

        Automated background processing performed by Anthropic systems, acting
        without a user or customer credential.

        - `type: optional "system_actor"`

          default: system_actor

        - `service: optional string or null`

          Name of the automated process that performed the action, when known.

      - `AgentActor object`

        An agent acting under its own identity rather than a user's.

        - `type: optional "agent_actor"`

          default: agent_actor

        - `agent_id: string`

          The agent's ID, such as "cagt_01HX...".

      - `AdminAPIKeyActor object`

        - `type: optional "admin_api_key_actor"`

          default: admin_api_key_actor

        - `admin_api_key_id: string`

        - `ip_address: string`

        - `user_agent: string`

      - `ServiceAccountActor object`

        - `type: optional "service_account_actor"`

          default: service_account_actor

        - `ip_address: string`

        - `service_account_id: string`

        - `user_agent: string`

      - `ScimDirectorySyncActor object`

        - `type: optional "scim_directory_sync_actor"`

          default: scim_directory_sync_actor

        - `directory_id: string`

        - `workos_event_id: string`

        - `idp_connection_type: optional string or null`

      - `FederatedIdentityActor object`

        A federated external workload authenticated via a verified OIDC token.

        Carries the verified issuer, subject, and audience claims from the
        presented JWT.

        - `type: optional "federated_identity_actor"`

          default: federated_identity_actor

        - `issuer: string`

        - `subject: string`

        - `audience: optional array of string`

        - `ip_address: optional string or null`

        - `user_agent: optional string or null`

      - `FederatedActor object`

        An external identity asserted by a trusted provider — a cloud-provider
        gateway or a customer-registered federation issuer — acting without an
        Anthropic-provisioned account or service account.

        - `type: optional "federated_actor"`

          default: federated_actor

        - `provider: Aws or Azure or Gcp or Oidc`

          - `Aws object`

            Asserting party: the AWS account the organization is bound to.

            - `type: optional "aws"`

              default: aws

            - `account_id: string`

            - `signed_principal: string`

              The AWS-signed ARN of the IAM principal that requested the token.

          - `Azure object`

            Asserting party: the Azure subscription the organization is bound to.

            - `type: optional "azure"`

              default: azure

            - `subscription_id: string`

          - `Gcp object`

            Asserting party: the GCP project the organization is bound to.

            - `type: optional "gcp"`

              default: gcp

            - `project_number: string`

          - `Oidc object`

            Asserting party: a customer-registered OIDC federation issuer.

            - `type: optional "oidc"`

              default: oidc

            - `issuer: optional string or null`

              The federation issuer's URL. Null when the presented credential failed verification.

        - `ip_address: optional string or null`

        - `subject: optional string or null`

          The provider's verified identifier for the caller; its form depends on the provider.

        - `user_agent: optional string or null`

      - `AttestedDeviceActor object`

        An attested mobile device authenticated via Apple App Attest.

        - `type: optional "attested_device_actor"`

          default: attested_device_actor

        - `external_client_id: string`

        - `kid_hash: string`

        - `ip_address: optional string or null`

        - `user_agent: optional string or null`

    - `service_account_id: string`

      Tagged ID of the updated service account

    - `id: optional string`

      Unique identifier for the activity e.g. 'activity_abcd1234'

    - `created_at: optional string`

      When this activity occurred.

      format: date-time

    - `organization_id: optional string or null`

      Organization ID this activity is associated with

    - `organization_uuid: optional string or null`

      Organization UUID where the activity occurred. Null when the activity is not tied to an organization (for example, login and logout events or calls to the Compliance API).

    - `updates: optional array of object`

      The field-level changes applied in this update

      - `type: "description" or "organization_role" or "unspecified"`

        The service account field that changed

        - `"description"`

        - `"organization_role"`

        - `"unspecified"`

      - `current_value: string`

        Field value immediately after this change

      - `previous_value: string`

        Field value immediately before this change

  - `PlatformServiceAccountWorkspaceMemberAdded object`

    A service account was added as a member of a workspace.

    - `type: optional "platform_service_account_workspace_member_added"`

      default: platform_service_account_workspace_member_added

    - `actor: APIActor or UserActor or UnauthenticatedUserActor or 9 more`

      - `APIActor object`

        - `type: optional "api_actor"`

          default: api_actor

        - `api_key_id: string`

        - `ip_address: string`

        - `user_agent: string`

      - `UserActor object`

        - `type: optional "user_actor"`

          default: user_actor

        - `email_address: string`

          format: email

        - `ip_address: string`

        - `user_agent: string`

        - `user_id: string`

      - `UnauthenticatedUserActor object`

        - `type: optional "unauthenticated_user_actor"`

          default: unauthenticated_user_actor

        - `ip_address: string`

        - `user_agent: string`

        - `unauthenticated_email_address: optional string or null`

          format: email

      - `AnthropicActor object`

        - `type: optional "anthropic_actor"`

          default: anthropic_actor

        - `email_address: optional string or null`

          format: email

      - `SystemActor object`

        Automated background processing performed by Anthropic systems, acting
        without a user or customer credential.

        - `type: optional "system_actor"`

          default: system_actor

        - `service: optional string or null`

          Name of the automated process that performed the action, when known.

      - `AgentActor object`

        An agent acting under its own identity rather than a user's.

        - `type: optional "agent_actor"`

          default: agent_actor

        - `agent_id: string`

          The agent's ID, such as "cagt_01HX...".

      - `AdminAPIKeyActor object`

        - `type: optional "admin_api_key_actor"`

          default: admin_api_key_actor

        - `admin_api_key_id: string`

        - `ip_address: string`

        - `user_agent: string`

      - `ServiceAccountActor object`

        - `type: optional "service_account_actor"`

          default: service_account_actor

        - `ip_address: string`

        - `service_account_id: string`

        - `user_agent: string`

      - `ScimDirectorySyncActor object`

        - `type: optional "scim_directory_sync_actor"`

          default: scim_directory_sync_actor

        - `directory_id: string`

        - `workos_event_id: string`

        - `idp_connection_type: optional string or null`

      - `FederatedIdentityActor object`

        A federated external workload authenticated via a verified OIDC token.

        Carries the verified issuer, subject, and audience claims from the
        presented JWT.

        - `type: optional "federated_identity_actor"`

          default: federated_identity_actor

        - `issuer: string`

        - `subject: string`

        - `audience: optional array of string`

        - `ip_address: optional string or null`

        - `user_agent: optional string or null`

      - `FederatedActor object`

        An external identity asserted by a trusted provider — a cloud-provider
        gateway or a customer-registered federation issuer — acting without an
        Anthropic-provisioned account or service account.

        - `type: optional "federated_actor"`

          default: federated_actor

        - `provider: Aws or Azure or Gcp or Oidc`

          - `Aws object`

            Asserting party: the AWS account the organization is bound to.

            - `type: optional "aws"`

              default: aws

            - `account_id: string`

            - `signed_principal: string`

              The AWS-signed ARN of the IAM principal that requested the token.

          - `Azure object`

            Asserting party: the Azure subscription the organization is bound to.

            - `type: optional "azure"`

              default: azure

            - `subscription_id: string`

          - `Gcp object`

            Asserting party: the GCP project the organization is bound to.

            - `type: optional "gcp"`

              default: gcp

            - `project_number: string`

          - `Oidc object`

            Asserting party: a customer-registered OIDC federation issuer.

            - `type: optional "oidc"`

              default: oidc

            - `issuer: optional string or null`

              The federation issuer's URL. Null when the presented credential failed verification.

        - `ip_address: optional string or null`

        - `subject: optional string or null`

          The provider's verified identifier for the caller; its form depends on the provider.

        - `user_agent: optional string or null`

      - `AttestedDeviceActor object`

        An attested mobile device authenticated via Apple App Attest.

        - `type: optional "attested_device_actor"`

          default: attested_device_actor

        - `external_client_id: string`

        - `kid_hash: string`

        - `ip_address: optional string or null`

        - `user_agent: optional string or null`

    - `service_account_id: string`

      Tagged ID of the service account

    - `workspace_id: string`

      Tagged ID of the workspace

    - `id: optional string`

      Unique identifier for the activity e.g. 'activity_abcd1234'

    - `created_at: optional string`

      When this activity occurred.

      format: date-time

    - `organization_id: optional string or null`

      Organization ID this activity is associated with

    - `organization_uuid: optional string or null`

      Organization UUID where the activity occurred. Null when the activity is not tied to an organization (for example, login and logout events or calls to the Compliance API).

    - `workspace_role: optional string or null`

      Role the service account was given in the workspace, for example workspace_developer.

  - `PlatformServiceAccountWorkspaceMemberRemoved object`

    A service account was removed from a workspace.

    - `type: optional "platform_service_account_workspace_member_removed"`

      default: platform_service_account_workspace_member_removed

    - `actor: APIActor or UserActor or UnauthenticatedUserActor or 9 more`

      - `APIActor object`

        - `type: optional "api_actor"`

          default: api_actor

        - `api_key_id: string`

        - `ip_address: string`

        - `user_agent: string`

      - `UserActor object`

        - `type: optional "user_actor"`

          default: user_actor

        - `email_address: string`

          format: email

        - `ip_address: string`

        - `user_agent: string`

        - `user_id: string`

      - `UnauthenticatedUserActor object`

        - `type: optional "unauthenticated_user_actor"`

          default: unauthenticated_user_actor

        - `ip_address: string`

        - `user_agent: string`

        - `unauthenticated_email_address: optional string or null`

          format: email

      - `AnthropicActor object`

        - `type: optional "anthropic_actor"`

          default: anthropic_actor

        - `email_address: optional string or null`

          format: email

      - `SystemActor object`

        Automated background processing performed by Anthropic systems, acting
        without a user or customer credential.

        - `type: optional "system_actor"`

          default: system_actor

        - `service: optional string or null`

          Name of the automated process that performed the action, when known.

      - `AgentActor object`

        An agent acting under its own identity rather than a user's.

        - `type: optional "agent_actor"`

          default: agent_actor

        - `agent_id: string`

          The agent's ID, such as "cagt_01HX...".

      - `AdminAPIKeyActor object`

        - `type: optional "admin_api_key_actor"`

          default: admin_api_key_actor

        - `admin_api_key_id: string`

        - `ip_address: string`

        - `user_agent: string`

      - `ServiceAccountActor object`

        - `type: optional "service_account_actor"`

          default: service_account_actor

        - `ip_address: string`

        - `service_account_id: string`

        - `user_agent: string`

      - `ScimDirectorySyncActor object`

        - `type: optional "scim_directory_sync_actor"`

          default: scim_directory_sync_actor

        - `directory_id: string`

        - `workos_event_id: string`

        - `idp_connection_type: optional string or null`

      - `FederatedIdentityActor object`

        A federated external workload authenticated via a verified OIDC token.

        Carries the verified issuer, subject, and audience claims from the
        presented JWT.

        - `type: optional "federated_identity_actor"`

          default: federated_identity_actor

        - `issuer: string`

        - `subject: string`

        - `audience: optional array of string`

        - `ip_address: optional string or null`

        - `user_agent: optional string or null`

      - `FederatedActor object`

        An external identity asserted by a trusted provider — a cloud-provider
        gateway or a customer-registered federation issuer — acting without an
        Anthropic-provisioned account or service account.

        - `type: optional "federated_actor"`

          default: federated_actor

        - `provider: Aws or Azure or Gcp or Oidc`

          - `Aws object`

            Asserting party: the AWS account the organization is bound to.

            - `type: optional "aws"`

              default: aws

            - `account_id: string`

            - `signed_principal: string`

              The AWS-signed ARN of the IAM principal that requested the token.

          - `Azure object`

            Asserting party: the Azure subscription the organization is bound to.

            - `type: optional "azure"`

              default: azure

            - `subscription_id: string`

          - `Gcp object`

            Asserting party: the GCP project the organization is bound to.

            - `type: optional "gcp"`

              default: gcp

            - `project_number: string`

          - `Oidc object`

            Asserting party: a customer-registered OIDC federation issuer.

            - `type: optional "oidc"`

              default: oidc

            - `issuer: optional string or null`

              The federation issuer's URL. Null when the presented credential failed verification.

        - `ip_address: optional string or null`

        - `subject: optional string or null`

          The provider's verified identifier for the caller; its form depends on the provider.

        - `user_agent: optional string or null`

      - `AttestedDeviceActor object`

        An attested mobile device authenticated via Apple App Attest.

        - `type: optional "attested_device_actor"`

          default: attested_device_actor

        - `external_client_id: string`

        - `kid_hash: string`

        - `ip_address: optional string or null`

        - `user_agent: optional string or null`

    - `service_account_id: string`

      Tagged ID of the service account

    - `workspace_id: string`

      Tagged ID of the workspace

    - `id: optional string`

      Unique identifier for the activity e.g. 'activity_abcd1234'

    - `created_at: optional string`

      When this activity occurred.

      format: date-time

    - `organization_id: optional string or null`

      Organization ID this activity is associated with

    - `organization_uuid: optional string or null`

      Organization UUID where the activity occurred. Null when the activity is not tied to an organization (for example, login and logout events or calls to the Compliance API).

  - `PlatformServiceAccountWorkspaceMemberUpdated object`

    A service account's workspace membership role was updated.

    - `type: optional "platform_service_account_workspace_member_updated"`

      default: platform_service_account_workspace_member_updated

    - `actor: APIActor or UserActor or UnauthenticatedUserActor or 9 more`

      - `APIActor object`

        - `type: optional "api_actor"`

          default: api_actor

        - `api_key_id: string`

        - `ip_address: string`

        - `user_agent: string`

      - `UserActor object`

        - `type: optional "user_actor"`

          default: user_actor

        - `email_address: string`

          format: email

        - `ip_address: string`

        - `user_agent: string`

        - `user_id: string`

      - `UnauthenticatedUserActor object`

        - `type: optional "unauthenticated_user_actor"`

          default: unauthenticated_user_actor

        - `ip_address: string`

        - `user_agent: string`

        - `unauthenticated_email_address: optional string or null`

          format: email

      - `AnthropicActor object`

        - `type: optional "anthropic_actor"`

          default: anthropic_actor

        - `email_address: optional string or null`

          format: email

      - `SystemActor object`

        Automated background processing performed by Anthropic systems, acting
        without a user or customer credential.

        - `type: optional "system_actor"`

          default: system_actor

        - `service: optional string or null`

          Name of the automated process that performed the action, when known.

      - `AgentActor object`

        An agent acting under its own identity rather than a user's.

        - `type: optional "agent_actor"`

          default: agent_actor

        - `agent_id: string`

          The agent's ID, such as "cagt_01HX...".

      - `AdminAPIKeyActor object`

        - `type: optional "admin_api_key_actor"`

          default: admin_api_key_actor

        - `admin_api_key_id: string`

        - `ip_address: string`

        - `user_agent: string`

      - `ServiceAccountActor object`

        - `type: optional "service_account_actor"`

          default: service_account_actor

        - `ip_address: string`

        - `service_account_id: string`

        - `user_agent: string`

      - `ScimDirectorySyncActor object`

        - `type: optional "scim_directory_sync_actor"`

          default: scim_directory_sync_actor

        - `directory_id: string`

        - `workos_event_id: string`

        - `idp_connection_type: optional string or null`

      - `FederatedIdentityActor object`

        A federated external workload authenticated via a verified OIDC token.

        Carries the verified issuer, subject, and audience claims from the
        presented JWT.

        - `type: optional "federated_identity_actor"`

          default: federated_identity_actor

        - `issuer: string`

        - `subject: string`

        - `audience: optional array of string`

        - `ip_address: optional string or null`

        - `user_agent: optional string or null`

      - `FederatedActor object`

        An external identity asserted by a trusted provider — a cloud-provider
        gateway or a customer-registered federation issuer — acting without an
        Anthropic-provisioned account or service account.

        - `type: optional "federated_actor"`

          default: federated_actor

        - `provider: Aws or Azure or Gcp or Oidc`

          - `Aws object`

            Asserting party: the AWS account the organization is bound to.

            - `type: optional "aws"`

              default: aws

            - `account_id: string`

            - `signed_principal: string`

              The AWS-signed ARN of the IAM principal that requested the token.

          - `Azure object`

            Asserting party: the Azure subscription the organization is bound to.

            - `type: optional "azure"`

              default: azure

            - `subscription_id: string`

          - `Gcp object`

            Asserting party: the GCP project the organization is bound to.

            - `type: optional "gcp"`

              default: gcp

            - `project_number: string`

          - `Oidc object`

            Asserting party: a customer-registered OIDC federation issuer.

            - `type: optional "oidc"`

              default: oidc

            - `issuer: optional string or null`

              The federation issuer's URL. Null when the presented credential failed verification.

        - `ip_address: optional string or null`

        - `subject: optional string or null`

          The provider's verified identifier for the caller; its form depends on the provider.

        - `user_agent: optional string or null`

      - `AttestedDeviceActor object`

        An attested mobile device authenticated via Apple App Attest.

        - `type: optional "attested_device_actor"`

          default: attested_device_actor

        - `external_client_id: string`

        - `kid_hash: string`

        - `ip_address: optional string or null`

        - `user_agent: optional string or null`

    - `service_account_id: string`

      Tagged ID of the service account

    - `workspace_id: string`

      Tagged ID of the workspace

    - `id: optional string`

      Unique identifier for the activity e.g. 'activity_abcd1234'

    - `created_at: optional string`

      When this activity occurred.

      format: date-time

    - `organization_id: optional string or null`

      Organization ID this activity is associated with

    - `organization_uuid: optional string or null`

      Organization UUID where the activity occurred. Null when the activity is not tied to an organization (for example, login and logout events or calls to the Compliance API).

    - `updates: optional array of object`

      The field-level changes applied in this update

      - `type: "unspecified" or "workspace_role"`

        The service account's workspace membership field that changed

        - `"unspecified"`

        - `"workspace_role"`

      - `current_value: string`

        Field value immediately after this change

      - `previous_value: string`

        Field value immediately before this change

  - `PlatformSigningKeyCreated object`

    Activity logged when a new request-signing key is registered for the org.

    - `type: optional "platform_signing_key_created"`

      default: platform_signing_key_created

    - `actor: APIActor or UserActor or UnauthenticatedUserActor or 9 more`

      - `APIActor object`

        - `type: optional "api_actor"`

          default: api_actor

        - `api_key_id: string`

        - `ip_address: string`

        - `user_agent: string`

      - `UserActor object`

        - `type: optional "user_actor"`

          default: user_actor

        - `email_address: string`

          format: email

        - `ip_address: string`

        - `user_agent: string`

        - `user_id: string`

      - `UnauthenticatedUserActor object`

        - `type: optional "unauthenticated_user_actor"`

          default: unauthenticated_user_actor

        - `ip_address: string`

        - `user_agent: string`

        - `unauthenticated_email_address: optional string or null`

          format: email

      - `AnthropicActor object`

        - `type: optional "anthropic_actor"`

          default: anthropic_actor

        - `email_address: optional string or null`

          format: email

      - `SystemActor object`

        Automated background processing performed by Anthropic systems, acting
        without a user or customer credential.

        - `type: optional "system_actor"`

          default: system_actor

        - `service: optional string or null`

          Name of the automated process that performed the action, when known.

      - `AgentActor object`

        An agent acting under its own identity rather than a user's.

        - `type: optional "agent_actor"`

          default: agent_actor

        - `agent_id: string`

          The agent's ID, such as "cagt_01HX...".

      - `AdminAPIKeyActor object`

        - `type: optional "admin_api_key_actor"`

          default: admin_api_key_actor

        - `admin_api_key_id: string`

        - `ip_address: string`

        - `user_agent: string`

      - `ServiceAccountActor object`

        - `type: optional "service_account_actor"`

          default: service_account_actor

        - `ip_address: string`

        - `service_account_id: string`

        - `user_agent: string`

      - `ScimDirectorySyncActor object`

        - `type: optional "scim_directory_sync_actor"`

          default: scim_directory_sync_actor

        - `directory_id: string`

        - `workos_event_id: string`

        - `idp_connection_type: optional string or null`

      - `FederatedIdentityActor object`

        A federated external workload authenticated via a verified OIDC token.

        Carries the verified issuer, subject, and audience claims from the
        presented JWT.

        - `type: optional "federated_identity_actor"`

          default: federated_identity_actor

        - `issuer: string`

        - `subject: string`

        - `audience: optional array of string`

        - `ip_address: optional string or null`

        - `user_agent: optional string or null`

      - `FederatedActor object`

        An external identity asserted by a trusted provider — a cloud-provider
        gateway or a customer-registered federation issuer — acting without an
        Anthropic-provisioned account or service account.

        - `type: optional "federated_actor"`

          default: federated_actor

        - `provider: Aws or Azure or Gcp or Oidc`

          - `Aws object`

            Asserting party: the AWS account the organization is bound to.

            - `type: optional "aws"`

              default: aws

            - `account_id: string`

            - `signed_principal: string`

              The AWS-signed ARN of the IAM principal that requested the token.

          - `Azure object`

            Asserting party: the Azure subscription the organization is bound to.

            - `type: optional "azure"`

              default: azure

            - `subscription_id: string`

          - `Gcp object`

            Asserting party: the GCP project the organization is bound to.

            - `type: optional "gcp"`

              default: gcp

            - `project_number: string`

          - `Oidc object`

            Asserting party: a customer-registered OIDC federation issuer.

            - `type: optional "oidc"`

              default: oidc

            - `issuer: optional string or null`

              The federation issuer's URL. Null when the presented credential failed verification.

        - `ip_address: optional string or null`

        - `subject: optional string or null`

          The provider's verified identifier for the caller; its form depends on the provider.

        - `user_agent: optional string or null`

      - `AttestedDeviceActor object`

        An attested mobile device authenticated via Apple App Attest.

        - `type: optional "attested_device_actor"`

          default: attested_device_actor

        - `external_client_id: string`

        - `kid_hash: string`

        - `ip_address: optional string or null`

        - `user_agent: optional string or null`

    - `algorithm: string`

      The signing algorithm (e.g. ecdsa-p256-sha256)

    - `key_backing_type: string`

      The backing type of the key (IN_MEMORY or CLOUD_KMS)

    - `signing_key_id: string`

      The tagged ID of the created signing key

    - `status: string`

      The initial status of the key (ACTIVE or PENDING)

    - `id: optional string`

      Unique identifier for the activity e.g. 'activity_abcd1234'

    - `created_at: optional string`

      When this activity occurred.

      format: date-time

    - `organization_id: optional string or null`

      Organization ID this activity is associated with

    - `organization_uuid: optional string or null`

      Organization UUID where the activity occurred. Null when the activity is not tied to an organization (for example, login and logout events or calls to the Compliance API).

  - `PlatformSigningKeyDeleted object`

    Activity logged when a signing key is permanently deleted.

    - `type: optional "platform_signing_key_deleted"`

      default: platform_signing_key_deleted

    - `actor: APIActor or UserActor or UnauthenticatedUserActor or 9 more`

      - `APIActor object`

        - `type: optional "api_actor"`

          default: api_actor

        - `api_key_id: string`

        - `ip_address: string`

        - `user_agent: string`

      - `UserActor object`

        - `type: optional "user_actor"`

          default: user_actor

        - `email_address: string`

          format: email

        - `ip_address: string`

        - `user_agent: string`

        - `user_id: string`

      - `UnauthenticatedUserActor object`

        - `type: optional "unauthenticated_user_actor"`

          default: unauthenticated_user_actor

        - `ip_address: string`

        - `user_agent: string`

        - `unauthenticated_email_address: optional string or null`

          format: email

      - `AnthropicActor object`

        - `type: optional "anthropic_actor"`

          default: anthropic_actor

        - `email_address: optional string or null`

          format: email

      - `SystemActor object`

        Automated background processing performed by Anthropic systems, acting
        without a user or customer credential.

        - `type: optional "system_actor"`

          default: system_actor

        - `service: optional string or null`

          Name of the automated process that performed the action, when known.

      - `AgentActor object`

        An agent acting under its own identity rather than a user's.

        - `type: optional "agent_actor"`

          default: agent_actor

        - `agent_id: string`

          The agent's ID, such as "cagt_01HX...".

      - `AdminAPIKeyActor object`

        - `type: optional "admin_api_key_actor"`

          default: admin_api_key_actor

        - `admin_api_key_id: string`

        - `ip_address: string`

        - `user_agent: string`

      - `ServiceAccountActor object`

        - `type: optional "service_account_actor"`

          default: service_account_actor

        - `ip_address: string`

        - `service_account_id: string`

        - `user_agent: string`

      - `ScimDirectorySyncActor object`

        - `type: optional "scim_directory_sync_actor"`

          default: scim_directory_sync_actor

        - `directory_id: string`

        - `workos_event_id: string`

        - `idp_connection_type: optional string or null`

      - `FederatedIdentityActor object`

        A federated external workload authenticated via a verified OIDC token.

        Carries the verified issuer, subject, and audience claims from the
        presented JWT.

        - `type: optional "federated_identity_actor"`

          default: federated_identity_actor

        - `issuer: string`

        - `subject: string`

        - `audience: optional array of string`

        - `ip_address: optional string or null`

        - `user_agent: optional string or null`

      - `FederatedActor object`

        An external identity asserted by a trusted provider — a cloud-provider
        gateway or a customer-registered federation issuer — acting without an
        Anthropic-provisioned account or service account.

        - `type: optional "federated_actor"`

          default: federated_actor

        - `provider: Aws or Azure or Gcp or Oidc`

          - `Aws object`

            Asserting party: the AWS account the organization is bound to.

            - `type: optional "aws"`

              default: aws

            - `account_id: string`

            - `signed_principal: string`

              The AWS-signed ARN of the IAM principal that requested the token.

          - `Azure object`

            Asserting party: the Azure subscription the organization is bound to.

            - `type: optional "azure"`

              default: azure

            - `subscription_id: string`

          - `Gcp object`

            Asserting party: the GCP project the organization is bound to.

            - `type: optional "gcp"`

              default: gcp

            - `project_number: string`

          - `Oidc object`

            Asserting party: a customer-registered OIDC federation issuer.

            - `type: optional "oidc"`

              default: oidc

            - `issuer: optional string or null`

              The federation issuer's URL. Null when the presented credential failed verification.

        - `ip_address: optional string or null`

        - `subject: optional string or null`

          The provider's verified identifier for the caller; its form depends on the provider.

        - `user_agent: optional string or null`

      - `AttestedDeviceActor object`

        An attested mobile device authenticated via Apple App Attest.

        - `type: optional "attested_device_actor"`

          default: attested_device_actor

        - `external_client_id: string`

        - `kid_hash: string`

        - `ip_address: optional string or null`

        - `user_agent: optional string or null`

    - `algorithm: string`

      The algorithm of the deleted key

    - `key_backing_type: string`

      The backing type of the deleted key (IN_MEMORY or CLOUD_KMS)

    - `key_name: string`

      The name of the deleted key

    - `signing_key_id: string`

      The tagged ID of the deleted signing key

    - `id: optional string`

      Unique identifier for the activity e.g. 'activity_abcd1234'

    - `created_at: optional string`

      When this activity occurred.

      format: date-time

    - `organization_id: optional string or null`

      Organization ID this activity is associated with

    - `organization_uuid: optional string or null`

      Organization UUID where the activity occurred. Null when the activity is not tied to an organization (for example, login and logout events or calls to the Compliance API).

  - `PlatformSigningKeyRotated object`

    Activity logged when an in-memory signing key is rotated.

    - `type: optional "platform_signing_key_rotated"`

      default: platform_signing_key_rotated

    - `actor: APIActor or UserActor or UnauthenticatedUserActor or 9 more`

      - `APIActor object`

        - `type: optional "api_actor"`

          default: api_actor

        - `api_key_id: string`

        - `ip_address: string`

        - `user_agent: string`

      - `UserActor object`

        - `type: optional "user_actor"`

          default: user_actor

        - `email_address: string`

          format: email

        - `ip_address: string`

        - `user_agent: string`

        - `user_id: string`

      - `UnauthenticatedUserActor object`

        - `type: optional "unauthenticated_user_actor"`

          default: unauthenticated_user_actor

        - `ip_address: string`

        - `user_agent: string`

        - `unauthenticated_email_address: optional string or null`

          format: email

      - `AnthropicActor object`

        - `type: optional "anthropic_actor"`

          default: anthropic_actor

        - `email_address: optional string or null`

          format: email

      - `SystemActor object`

        Automated background processing performed by Anthropic systems, acting
        without a user or customer credential.

        - `type: optional "system_actor"`

          default: system_actor

        - `service: optional string or null`

          Name of the automated process that performed the action, when known.

      - `AgentActor object`

        An agent acting under its own identity rather than a user's.

        - `type: optional "agent_actor"`

          default: agent_actor

        - `agent_id: string`

          The agent's ID, such as "cagt_01HX...".

      - `AdminAPIKeyActor object`

        - `type: optional "admin_api_key_actor"`

          default: admin_api_key_actor

        - `admin_api_key_id: string`

        - `ip_address: string`

        - `user_agent: string`

      - `ServiceAccountActor object`

        - `type: optional "service_account_actor"`

          default: service_account_actor

        - `ip_address: string`

        - `service_account_id: string`

        - `user_agent: string`

      - `ScimDirectorySyncActor object`

        - `type: optional "scim_directory_sync_actor"`

          default: scim_directory_sync_actor

        - `directory_id: string`

        - `workos_event_id: string`

        - `idp_connection_type: optional string or null`

      - `FederatedIdentityActor object`

        A federated external workload authenticated via a verified OIDC token.

        Carries the verified issuer, subject, and audience claims from the
        presented JWT.

        - `type: optional "federated_identity_actor"`

          default: federated_identity_actor

        - `issuer: string`

        - `subject: string`

        - `audience: optional array of string`

        - `ip_address: optional string or null`

        - `user_agent: optional string or null`

      - `FederatedActor object`

        An external identity asserted by a trusted provider — a cloud-provider
        gateway or a customer-registered federation issuer — acting without an
        Anthropic-provisioned account or service account.

        - `type: optional "federated_actor"`

          default: federated_actor

        - `provider: Aws or Azure or Gcp or Oidc`

          - `Aws object`

            Asserting party: the AWS account the organization is bound to.

            - `type: optional "aws"`

              default: aws

            - `account_id: string`

            - `signed_principal: string`

              The AWS-signed ARN of the IAM principal that requested the token.

          - `Azure object`

            Asserting party: the Azure subscription the organization is bound to.

            - `type: optional "azure"`

              default: azure

            - `subscription_id: string`

          - `Gcp object`

            Asserting party: the GCP project the organization is bound to.

            - `type: optional "gcp"`

              default: gcp

            - `project_number: string`

          - `Oidc object`

            Asserting party: a customer-registered OIDC federation issuer.

            - `type: optional "oidc"`

              default: oidc

            - `issuer: optional string or null`

              The federation issuer's URL. Null when the presented credential failed verification.

        - `ip_address: optional string or null`

        - `subject: optional string or null`

          The provider's verified identifier for the caller; its form depends on the provider.

        - `user_agent: optional string or null`

      - `AttestedDeviceActor object`

        An attested mobile device authenticated via Apple App Attest.

        - `type: optional "attested_device_actor"`

          default: attested_device_actor

        - `external_client_id: string`

        - `kid_hash: string`

        - `ip_address: optional string or null`

        - `user_agent: optional string or null`

    - `algorithm: string`

      The algorithm of the new key

    - `key_group_identifier: string`

      The key group identifier linking old and new keys

    - `new_signing_key_id: string`

      The tagged ID of the newly created key

    - `old_signing_key_id: string`

      The tagged ID of the expired old key

    - `id: optional string`

      Unique identifier for the activity e.g. 'activity_abcd1234'

    - `created_at: optional string`

      When this activity occurred.

      format: date-time

    - `organization_id: optional string or null`

      Organization ID this activity is associated with

    - `organization_uuid: optional string or null`

      Organization UUID where the activity occurred. Null when the activity is not tied to an organization (for example, login and logout events or calls to the Compliance API).

  - `PlatformSkillVersionContentDownloaded object`

    The content of a skill version was downloaded through the Skills API.

    - `type: optional "platform_skill_version_content_downloaded"`

      default: platform_skill_version_content_downloaded

    - `actor: APIActor or UserActor or UnauthenticatedUserActor or 9 more`

      - `APIActor object`

        - `type: optional "api_actor"`

          default: api_actor

        - `api_key_id: string`

        - `ip_address: string`

        - `user_agent: string`

      - `UserActor object`

        - `type: optional "user_actor"`

          default: user_actor

        - `email_address: string`

          format: email

        - `ip_address: string`

        - `user_agent: string`

        - `user_id: string`

      - `UnauthenticatedUserActor object`

        - `type: optional "unauthenticated_user_actor"`

          default: unauthenticated_user_actor

        - `ip_address: string`

        - `user_agent: string`

        - `unauthenticated_email_address: optional string or null`

          format: email

      - `AnthropicActor object`

        - `type: optional "anthropic_actor"`

          default: anthropic_actor

        - `email_address: optional string or null`

          format: email

      - `SystemActor object`

        Automated background processing performed by Anthropic systems, acting
        without a user or customer credential.

        - `type: optional "system_actor"`

          default: system_actor

        - `service: optional string or null`

          Name of the automated process that performed the action, when known.

      - `AgentActor object`

        An agent acting under its own identity rather than a user's.

        - `type: optional "agent_actor"`

          default: agent_actor

        - `agent_id: string`

          The agent's ID, such as "cagt_01HX...".

      - `AdminAPIKeyActor object`

        - `type: optional "admin_api_key_actor"`

          default: admin_api_key_actor

        - `admin_api_key_id: string`

        - `ip_address: string`

        - `user_agent: string`

      - `ServiceAccountActor object`

        - `type: optional "service_account_actor"`

          default: service_account_actor

        - `ip_address: string`

        - `service_account_id: string`

        - `user_agent: string`

      - `ScimDirectorySyncActor object`

        - `type: optional "scim_directory_sync_actor"`

          default: scim_directory_sync_actor

        - `directory_id: string`

        - `workos_event_id: string`

        - `idp_connection_type: optional string or null`

      - `FederatedIdentityActor object`

        A federated external workload authenticated via a verified OIDC token.

        Carries the verified issuer, subject, and audience claims from the
        presented JWT.

        - `type: optional "federated_identity_actor"`

          default: federated_identity_actor

        - `issuer: string`

        - `subject: string`

        - `audience: optional array of string`

        - `ip_address: optional string or null`

        - `user_agent: optional string or null`

      - `FederatedActor object`

        An external identity asserted by a trusted provider — a cloud-provider
        gateway or a customer-registered federation issuer — acting without an
        Anthropic-provisioned account or service account.

        - `type: optional "federated_actor"`

          default: federated_actor

        - `provider: Aws or Azure or Gcp or Oidc`

          - `Aws object`

            Asserting party: the AWS account the organization is bound to.

            - `type: optional "aws"`

              default: aws

            - `account_id: string`

            - `signed_principal: string`

              The AWS-signed ARN of the IAM principal that requested the token.

          - `Azure object`

            Asserting party: the Azure subscription the organization is bound to.

            - `type: optional "azure"`

              default: azure

            - `subscription_id: string`

          - `Gcp object`

            Asserting party: the GCP project the organization is bound to.

            - `type: optional "gcp"`

              default: gcp

            - `project_number: string`

          - `Oidc object`

            Asserting party: a customer-registered OIDC federation issuer.

            - `type: optional "oidc"`

              default: oidc

            - `issuer: optional string or null`

              The federation issuer's URL. Null when the presented credential failed verification.

        - `ip_address: optional string or null`

        - `subject: optional string or null`

          The provider's verified identifier for the caller; its form depends on the provider.

        - `user_agent: optional string or null`

      - `AttestedDeviceActor object`

        An attested mobile device authenticated via Apple App Attest.

        - `type: optional "attested_device_actor"`

          default: attested_device_actor

        - `external_client_id: string`

        - `kid_hash: string`

        - `ip_address: optional string or null`

        - `user_agent: optional string or null`

    - `skill_id: string`

      The tagged ID of the skill

    - `version: string`

      The version of the skill whose content was downloaded

    - `id: optional string`

      Unique identifier for the activity e.g. 'activity_abcd1234'

    - `created_at: optional string`

      When this activity occurred.

      format: date-time

    - `organization_id: optional string or null`

      Organization ID this activity is associated with

    - `organization_uuid: optional string or null`

      Organization UUID where the activity occurred. Null when the activity is not tied to an organization (for example, login and logout events or calls to the Compliance API).

  - `PlatformSkillVersionCreated object`

    Activity logged when a skill version is created via POST /v1/skills/{skill_id}/versions.

    - `type: optional "platform_skill_version_created"`

      default: platform_skill_version_created

    - `actor: APIActor or UserActor or UnauthenticatedUserActor or 9 more`

      - `APIActor object`

        - `type: optional "api_actor"`

          default: api_actor

        - `api_key_id: string`

        - `ip_address: string`

        - `user_agent: string`

      - `UserActor object`

        - `type: optional "user_actor"`

          default: user_actor

        - `email_address: string`

          format: email

        - `ip_address: string`

        - `user_agent: string`

        - `user_id: string`

      - `UnauthenticatedUserActor object`

        - `type: optional "unauthenticated_user_actor"`

          default: unauthenticated_user_actor

        - `ip_address: string`

        - `user_agent: string`

        - `unauthenticated_email_address: optional string or null`

          format: email

      - `AnthropicActor object`

        - `type: optional "anthropic_actor"`

          default: anthropic_actor

        - `email_address: optional string or null`

          format: email

      - `SystemActor object`

        Automated background processing performed by Anthropic systems, acting
        without a user or customer credential.

        - `type: optional "system_actor"`

          default: system_actor

        - `service: optional string or null`

          Name of the automated process that performed the action, when known.

      - `AgentActor object`

        An agent acting under its own identity rather than a user's.

        - `type: optional "agent_actor"`

          default: agent_actor

        - `agent_id: string`

          The agent's ID, such as "cagt_01HX...".

      - `AdminAPIKeyActor object`

        - `type: optional "admin_api_key_actor"`

          default: admin_api_key_actor

        - `admin_api_key_id: string`

        - `ip_address: string`

        - `user_agent: string`

      - `ServiceAccountActor object`

        - `type: optional "service_account_actor"`

          default: service_account_actor

        - `ip_address: string`

        - `service_account_id: string`

        - `user_agent: string`

      - `ScimDirectorySyncActor object`

        - `type: optional "scim_directory_sync_actor"`

          default: scim_directory_sync_actor

        - `directory_id: string`

        - `workos_event_id: string`

        - `idp_connection_type: optional string or null`

      - `FederatedIdentityActor object`

        A federated external workload authenticated via a verified OIDC token.

        Carries the verified issuer, subject, and audience claims from the
        presented JWT.

        - `type: optional "federated_identity_actor"`

          default: federated_identity_actor

        - `issuer: string`

        - `subject: string`

        - `audience: optional array of string`

        - `ip_address: optional string or null`

        - `user_agent: optional string or null`

      - `FederatedActor object`

        An external identity asserted by a trusted provider — a cloud-provider
        gateway or a customer-registered federation issuer — acting without an
        Anthropic-provisioned account or service account.

        - `type: optional "federated_actor"`

          default: federated_actor

        - `provider: Aws or Azure or Gcp or Oidc`

          - `Aws object`

            Asserting party: the AWS account the organization is bound to.

            - `type: optional "aws"`

              default: aws

            - `account_id: string`

            - `signed_principal: string`

              The AWS-signed ARN of the IAM principal that requested the token.

          - `Azure object`

            Asserting party: the Azure subscription the organization is bound to.

            - `type: optional "azure"`

              default: azure

            - `subscription_id: string`

          - `Gcp object`

            Asserting party: the GCP project the organization is bound to.

            - `type: optional "gcp"`

              default: gcp

            - `project_number: string`

          - `Oidc object`

            Asserting party: a customer-registered OIDC federation issuer.

            - `type: optional "oidc"`

              default: oidc

            - `issuer: optional string or null`

              The federation issuer's URL. Null when the presented credential failed verification.

        - `ip_address: optional string or null`

        - `subject: optional string or null`

          The provider's verified identifier for the caller; its form depends on the provider.

        - `user_agent: optional string or null`

      - `AttestedDeviceActor object`

        An attested mobile device authenticated via Apple App Attest.

        - `type: optional "attested_device_actor"`

          default: attested_device_actor

        - `external_client_id: string`

        - `kid_hash: string`

        - `ip_address: optional string or null`

        - `user_agent: optional string or null`

    - `skill_id: string`

      The tagged ID of the skill

    - `version: string`

      The version number of the created version

    - `id: optional string`

      Unique identifier for the activity e.g. 'activity_abcd1234'

    - `created_at: optional string`

      When this activity occurred.

      format: date-time

    - `organization_id: optional string or null`

      Organization ID this activity is associated with

    - `organization_uuid: optional string or null`

      Organization UUID where the activity occurred. Null when the activity is not tied to an organization (for example, login and logout events or calls to the Compliance API).

  - `PlatformSkillVersionDeleted object`

    Activity logged when a skill version is deleted via DELETE /v1/skills/{skill_id}/versions/{version}.

    - `type: optional "platform_skill_version_deleted"`

      default: platform_skill_version_deleted

    - `actor: APIActor or UserActor or UnauthenticatedUserActor or 9 more`

      - `APIActor object`

        - `type: optional "api_actor"`

          default: api_actor

        - `api_key_id: string`

        - `ip_address: string`

        - `user_agent: string`

      - `UserActor object`

        - `type: optional "user_actor"`

          default: user_actor

        - `email_address: string`

          format: email

        - `ip_address: string`

        - `user_agent: string`

        - `user_id: string`

      - `UnauthenticatedUserActor object`

        - `type: optional "unauthenticated_user_actor"`

          default: unauthenticated_user_actor

        - `ip_address: string`

        - `user_agent: string`

        - `unauthenticated_email_address: optional string or null`

          format: email

      - `AnthropicActor object`

        - `type: optional "anthropic_actor"`

          default: anthropic_actor

        - `email_address: optional string or null`

          format: email

      - `SystemActor object`

        Automated background processing performed by Anthropic systems, acting
        without a user or customer credential.

        - `type: optional "system_actor"`

          default: system_actor

        - `service: optional string or null`

          Name of the automated process that performed the action, when known.

      - `AgentActor object`

        An agent acting under its own identity rather than a user's.

        - `type: optional "agent_actor"`

          default: agent_actor

        - `agent_id: string`

          The agent's ID, such as "cagt_01HX...".

      - `AdminAPIKeyActor object`

        - `type: optional "admin_api_key_actor"`

          default: admin_api_key_actor

        - `admin_api_key_id: string`

        - `ip_address: string`

        - `user_agent: string`

      - `ServiceAccountActor object`

        - `type: optional "service_account_actor"`

          default: service_account_actor

        - `ip_address: string`

        - `service_account_id: string`

        - `user_agent: string`

      - `ScimDirectorySyncActor object`

        - `type: optional "scim_directory_sync_actor"`

          default: scim_directory_sync_actor

        - `directory_id: string`

        - `workos_event_id: string`

        - `idp_connection_type: optional string or null`

      - `FederatedIdentityActor object`

        A federated external workload authenticated via a verified OIDC token.

        Carries the verified issuer, subject, and audience claims from the
        presented JWT.

        - `type: optional "federated_identity_actor"`

          default: federated_identity_actor

        - `issuer: string`

        - `subject: string`

        - `audience: optional array of string`

        - `ip_address: optional string or null`

        - `user_agent: optional string or null`

      - `FederatedActor object`

        An external identity asserted by a trusted provider — a cloud-provider
        gateway or a customer-registered federation issuer — acting without an
        Anthropic-provisioned account or service account.

        - `type: optional "federated_actor"`

          default: federated_actor

        - `provider: Aws or Azure or Gcp or Oidc`

          - `Aws object`

            Asserting party: the AWS account the organization is bound to.

            - `type: optional "aws"`

              default: aws

            - `account_id: string`

            - `signed_principal: string`

              The AWS-signed ARN of the IAM principal that requested the token.

          - `Azure object`

            Asserting party: the Azure subscription the organization is bound to.

            - `type: optional "azure"`

              default: azure

            - `subscription_id: string`

          - `Gcp object`

            Asserting party: the GCP project the organization is bound to.

            - `type: optional "gcp"`

              default: gcp

            - `project_number: string`

          - `Oidc object`

            Asserting party: a customer-registered OIDC federation issuer.

            - `type: optional "oidc"`

              default: oidc

            - `issuer: optional string or null`

              The federation issuer's URL. Null when the presented credential failed verification.

        - `ip_address: optional string or null`

        - `subject: optional string or null`

          The provider's verified identifier for the caller; its form depends on the provider.

        - `user_agent: optional string or null`

      - `AttestedDeviceActor object`

        An attested mobile device authenticated via Apple App Attest.

        - `type: optional "attested_device_actor"`

          default: attested_device_actor

        - `external_client_id: string`

        - `kid_hash: string`

        - `ip_address: optional string or null`

        - `user_agent: optional string or null`

    - `skill_id: string`

      The tagged ID of the skill

    - `version: string`

      The version number of the deleted version

    - `id: optional string`

      Unique identifier for the activity e.g. 'activity_abcd1234'

    - `created_at: optional string`

      When this activity occurred.

      format: date-time

    - `organization_id: optional string or null`

      Organization ID this activity is associated with

    - `organization_uuid: optional string or null`

      Organization UUID where the activity occurred. Null when the activity is not tied to an organization (for example, login and logout events or calls to the Compliance API).

  - `PlatformSpendLimitAlertEmailsUpdated object`

    Spend limit alert email addresses and role targets were updated for an org.

    - `type: optional "platform_spend_limit_alert_emails_updated"`

      default: platform_spend_limit_alert_emails_updated

    - `actor: APIActor or UserActor or UnauthenticatedUserActor or 9 more`

      - `APIActor object`

        - `type: optional "api_actor"`

          default: api_actor

        - `api_key_id: string`

        - `ip_address: string`

        - `user_agent: string`

      - `UserActor object`

        - `type: optional "user_actor"`

          default: user_actor

        - `email_address: string`

          format: email

        - `ip_address: string`

        - `user_agent: string`

        - `user_id: string`

      - `UnauthenticatedUserActor object`

        - `type: optional "unauthenticated_user_actor"`

          default: unauthenticated_user_actor

        - `ip_address: string`

        - `user_agent: string`

        - `unauthenticated_email_address: optional string or null`

          format: email

      - `AnthropicActor object`

        - `type: optional "anthropic_actor"`

          default: anthropic_actor

        - `email_address: optional string or null`

          format: email

      - `SystemActor object`

        Automated background processing performed by Anthropic systems, acting
        without a user or customer credential.

        - `type: optional "system_actor"`

          default: system_actor

        - `service: optional string or null`

          Name of the automated process that performed the action, when known.

      - `AgentActor object`

        An agent acting under its own identity rather than a user's.

        - `type: optional "agent_actor"`

          default: agent_actor

        - `agent_id: string`

          The agent's ID, such as "cagt_01HX...".

      - `AdminAPIKeyActor object`

        - `type: optional "admin_api_key_actor"`

          default: admin_api_key_actor

        - `admin_api_key_id: string`

        - `ip_address: string`

        - `user_agent: string`

      - `ServiceAccountActor object`

        - `type: optional "service_account_actor"`

          default: service_account_actor

        - `ip_address: string`

        - `service_account_id: string`

        - `user_agent: string`

      - `ScimDirectorySyncActor object`

        - `type: optional "scim_directory_sync_actor"`

          default: scim_directory_sync_actor

        - `directory_id: string`

        - `workos_event_id: string`

        - `idp_connection_type: optional string or null`

      - `FederatedIdentityActor object`

        A federated external workload authenticated via a verified OIDC token.

        Carries the verified issuer, subject, and audience claims from the
        presented JWT.

        - `type: optional "federated_identity_actor"`

          default: federated_identity_actor

        - `issuer: string`

        - `subject: string`

        - `audience: optional array of string`

        - `ip_address: optional string or null`

        - `user_agent: optional string or null`

      - `FederatedActor object`

        An external identity asserted by a trusted provider — a cloud-provider
        gateway or a customer-registered federation issuer — acting without an
        Anthropic-provisioned account or service account.

        - `type: optional "federated_actor"`

          default: federated_actor

        - `provider: Aws or Azure or Gcp or Oidc`

          - `Aws object`

            Asserting party: the AWS account the organization is bound to.

            - `type: optional "aws"`

              default: aws

            - `account_id: string`

            - `signed_principal: string`

              The AWS-signed ARN of the IAM principal that requested the token.

          - `Azure object`

            Asserting party: the Azure subscription the organization is bound to.

            - `type: optional "azure"`

              default: azure

            - `subscription_id: string`

          - `Gcp object`

            Asserting party: the GCP project the organization is bound to.

            - `type: optional "gcp"`

              default: gcp

            - `project_number: string`

          - `Oidc object`

            Asserting party: a customer-registered OIDC federation issuer.

            - `type: optional "oidc"`

              default: oidc

            - `issuer: optional string or null`

              The federation issuer's URL. Null when the presented credential failed verification.

        - `ip_address: optional string or null`

        - `subject: optional string or null`

          The provider's verified identifier for the caller; its form depends on the provider.

        - `user_agent: optional string or null`

      - `AttestedDeviceActor object`

        An attested mobile device authenticated via Apple App Attest.

        - `type: optional "attested_device_actor"`

          default: attested_device_actor

        - `external_client_id: string`

        - `kid_hash: string`

        - `ip_address: optional string or null`

        - `user_agent: optional string or null`

    - `id: optional string`

      Unique identifier for the activity e.g. 'activity_abcd1234'

    - `alert_emails: optional array of string or null`

      Updated list of alert email addresses.

    - `alerted_roles: optional array of string or null`

      Updated list of alerted roles.

    - `created_at: optional string`

      When this activity occurred.

      format: date-time

    - `organization_id: optional string or null`

      Organization ID this activity is associated with

    - `organization_uuid: optional string or null`

      Organization UUID where the activity occurred. Null when the activity is not tied to an organization (for example, login and logout events or calls to the Compliance API).

  - `PlatformSpendLimitCreated object`

    An org-level fixed-dollar spend limit was created.

    - `type: optional "platform_spend_limit_created"`

      default: platform_spend_limit_created

    - `actor: APIActor or UserActor or UnauthenticatedUserActor or 9 more`

      - `APIActor object`

        - `type: optional "api_actor"`

          default: api_actor

        - `api_key_id: string`

        - `ip_address: string`

        - `user_agent: string`

      - `UserActor object`

        - `type: optional "user_actor"`

          default: user_actor

        - `email_address: string`

          format: email

        - `ip_address: string`

        - `user_agent: string`

        - `user_id: string`

      - `UnauthenticatedUserActor object`

        - `type: optional "unauthenticated_user_actor"`

          default: unauthenticated_user_actor

        - `ip_address: string`

        - `user_agent: string`

        - `unauthenticated_email_address: optional string or null`

          format: email

      - `AnthropicActor object`

        - `type: optional "anthropic_actor"`

          default: anthropic_actor

        - `email_address: optional string or null`

          format: email

      - `SystemActor object`

        Automated background processing performed by Anthropic systems, acting
        without a user or customer credential.

        - `type: optional "system_actor"`

          default: system_actor

        - `service: optional string or null`

          Name of the automated process that performed the action, when known.

      - `AgentActor object`

        An agent acting under its own identity rather than a user's.

        - `type: optional "agent_actor"`

          default: agent_actor

        - `agent_id: string`

          The agent's ID, such as "cagt_01HX...".

      - `AdminAPIKeyActor object`

        - `type: optional "admin_api_key_actor"`

          default: admin_api_key_actor

        - `admin_api_key_id: string`

        - `ip_address: string`

        - `user_agent: string`

      - `ServiceAccountActor object`

        - `type: optional "service_account_actor"`

          default: service_account_actor

        - `ip_address: string`

        - `service_account_id: string`

        - `user_agent: string`

      - `ScimDirectorySyncActor object`

        - `type: optional "scim_directory_sync_actor"`

          default: scim_directory_sync_actor

        - `directory_id: string`

        - `workos_event_id: string`

        - `idp_connection_type: optional string or null`

      - `FederatedIdentityActor object`

        A federated external workload authenticated via a verified OIDC token.

        Carries the verified issuer, subject, and audience claims from the
        presented JWT.

        - `type: optional "federated_identity_actor"`

          default: federated_identity_actor

        - `issuer: string`

        - `subject: string`

        - `audience: optional array of string`

        - `ip_address: optional string or null`

        - `user_agent: optional string or null`

      - `FederatedActor object`

        An external identity asserted by a trusted provider — a cloud-provider
        gateway or a customer-registered federation issuer — acting without an
        Anthropic-provisioned account or service account.

        - `type: optional "federated_actor"`

          default: federated_actor

        - `provider: Aws or Azure or Gcp or Oidc`

          - `Aws object`

            Asserting party: the AWS account the organization is bound to.

            - `type: optional "aws"`

              default: aws

            - `account_id: string`

            - `signed_principal: string`

              The AWS-signed ARN of the IAM principal that requested the token.

          - `Azure object`

            Asserting party: the Azure subscription the organization is bound to.

            - `type: optional "azure"`

              default: azure

            - `subscription_id: string`

          - `Gcp object`

            Asserting party: the GCP project the organization is bound to.

            - `type: optional "gcp"`

              default: gcp

            - `project_number: string`

          - `Oidc object`

            Asserting party: a customer-registered OIDC federation issuer.

            - `type: optional "oidc"`

              default: oidc

            - `issuer: optional string or null`

              The federation issuer's URL. Null when the presented credential failed verification.

        - `ip_address: optional string or null`

        - `subject: optional string or null`

          The provider's verified identifier for the caller; its form depends on the provider.

        - `user_agent: optional string or null`

      - `AttestedDeviceActor object`

        An attested mobile device authenticated via Apple App Attest.

        - `type: optional "attested_device_actor"`

          default: attested_device_actor

        - `external_client_id: string`

        - `kid_hash: string`

        - `ip_address: optional string or null`

        - `user_agent: optional string or null`

    - `id: optional string`

      Unique identifier for the activity e.g. 'activity_abcd1234'

    - `created_at: optional string`

      When this activity occurred.

      format: date-time

    - `limit_action: optional string or null`

      The action taken when the limit is reached (notify_only or notify_and_pause).

    - `limit_usd: optional number or null`

      The spend limit threshold in USD cents.

    - `organization_id: optional string or null`

      Organization ID this activity is associated with

    - `organization_uuid: optional string or null`

      Organization UUID where the activity occurred. Null when the activity is not tied to an organization (for example, login and logout events or calls to the Compliance API).

    - `request_source: optional "admin_api" or "console" or "unspecified" or null`

      Where the change was made: "console" (in the Claude Console) or "admin_api" (through the Admin API).

      - `"admin_api"`

      - `"console"`

      - `"unspecified"`

    - `tagged_spend_limit_id: optional string or null`

      Tagged ID of the spend limit (for example "spl_01..."), as the Admin API returns it.

  - `PlatformSpendLimitDeleted object`

    An org-level spend limit was removed.

    - `type: optional "platform_spend_limit_deleted"`

      default: platform_spend_limit_deleted

    - `actor: APIActor or UserActor or UnauthenticatedUserActor or 9 more`

      - `APIActor object`

        - `type: optional "api_actor"`

          default: api_actor

        - `api_key_id: string`

        - `ip_address: string`

        - `user_agent: string`

      - `UserActor object`

        - `type: optional "user_actor"`

          default: user_actor

        - `email_address: string`

          format: email

        - `ip_address: string`

        - `user_agent: string`

        - `user_id: string`

      - `UnauthenticatedUserActor object`

        - `type: optional "unauthenticated_user_actor"`

          default: unauthenticated_user_actor

        - `ip_address: string`

        - `user_agent: string`

        - `unauthenticated_email_address: optional string or null`

          format: email

      - `AnthropicActor object`

        - `type: optional "anthropic_actor"`

          default: anthropic_actor

        - `email_address: optional string or null`

          format: email

      - `SystemActor object`

        Automated background processing performed by Anthropic systems, acting
        without a user or customer credential.

        - `type: optional "system_actor"`

          default: system_actor

        - `service: optional string or null`

          Name of the automated process that performed the action, when known.

      - `AgentActor object`

        An agent acting under its own identity rather than a user's.

        - `type: optional "agent_actor"`

          default: agent_actor

        - `agent_id: string`

          The agent's ID, such as "cagt_01HX...".

      - `AdminAPIKeyActor object`

        - `type: optional "admin_api_key_actor"`

          default: admin_api_key_actor

        - `admin_api_key_id: string`

        - `ip_address: string`

        - `user_agent: string`

      - `ServiceAccountActor object`

        - `type: optional "service_account_actor"`

          default: service_account_actor

        - `ip_address: string`

        - `service_account_id: string`

        - `user_agent: string`

      - `ScimDirectorySyncActor object`

        - `type: optional "scim_directory_sync_actor"`

          default: scim_directory_sync_actor

        - `directory_id: string`

        - `workos_event_id: string`

        - `idp_connection_type: optional string or null`

      - `FederatedIdentityActor object`

        A federated external workload authenticated via a verified OIDC token.

        Carries the verified issuer, subject, and audience claims from the
        presented JWT.

        - `type: optional "federated_identity_actor"`

          default: federated_identity_actor

        - `issuer: string`

        - `subject: string`

        - `audience: optional array of string`

        - `ip_address: optional string or null`

        - `user_agent: optional string or null`

      - `FederatedActor object`

        An external identity asserted by a trusted provider — a cloud-provider
        gateway or a customer-registered federation issuer — acting without an
        Anthropic-provisioned account or service account.

        - `type: optional "federated_actor"`

          default: federated_actor

        - `provider: Aws or Azure or Gcp or Oidc`

          - `Aws object`

            Asserting party: the AWS account the organization is bound to.

            - `type: optional "aws"`

              default: aws

            - `account_id: string`

            - `signed_principal: string`

              The AWS-signed ARN of the IAM principal that requested the token.

          - `Azure object`

            Asserting party: the Azure subscription the organization is bound to.

            - `type: optional "azure"`

              default: azure

            - `subscription_id: string`

          - `Gcp object`

            Asserting party: the GCP project the organization is bound to.

            - `type: optional "gcp"`

              default: gcp

            - `project_number: string`

          - `Oidc object`

            Asserting party: a customer-registered OIDC federation issuer.

            - `type: optional "oidc"`

              default: oidc

            - `issuer: optional string or null`

              The federation issuer's URL. Null when the presented credential failed verification.

        - `ip_address: optional string or null`

        - `subject: optional string or null`

          The provider's verified identifier for the caller; its form depends on the provider.

        - `user_agent: optional string or null`

      - `AttestedDeviceActor object`

        An attested mobile device authenticated via Apple App Attest.

        - `type: optional "attested_device_actor"`

          default: attested_device_actor

        - `external_client_id: string`

        - `kid_hash: string`

        - `ip_address: optional string or null`

        - `user_agent: optional string or null`

    - `id: optional string`

      Unique identifier for the activity e.g. 'activity_abcd1234'

    - `created_at: optional string`

      When this activity occurred.

      format: date-time

    - `organization_id: optional string or null`

      Organization ID this activity is associated with

    - `organization_uuid: optional string or null`

      Organization UUID where the activity occurred. Null when the activity is not tied to an organization (for example, login and logout events or calls to the Compliance API).

    - `request_source: optional "admin_api" or "console" or "unspecified" or null`

      Where the change was made: "console" (in the Claude Console) or "admin_api" (through the Admin API).

      - `"admin_api"`

      - `"console"`

      - `"unspecified"`

    - `spend_limit_id: optional string or null`

      UUID of the deleted spend limit.

    - `tagged_spend_limit_id: optional string or null`

      Tagged ID of the spend limit (for example "spl_01..."), as the Admin API returns it.

  - `PlatformSpendLimitUpdated object`

    The amount of an org-level spend limit was changed, or the limit was snoozed or its snooze was removed.

    - `type: optional "platform_spend_limit_updated"`

      default: platform_spend_limit_updated

    - `actor: APIActor or UserActor or UnauthenticatedUserActor or 9 more`

      - `APIActor object`

        - `type: optional "api_actor"`

          default: api_actor

        - `api_key_id: string`

        - `ip_address: string`

        - `user_agent: string`

      - `UserActor object`

        - `type: optional "user_actor"`

          default: user_actor

        - `email_address: string`

          format: email

        - `ip_address: string`

        - `user_agent: string`

        - `user_id: string`

      - `UnauthenticatedUserActor object`

        - `type: optional "unauthenticated_user_actor"`

          default: unauthenticated_user_actor

        - `ip_address: string`

        - `user_agent: string`

        - `unauthenticated_email_address: optional string or null`

          format: email

      - `AnthropicActor object`

        - `type: optional "anthropic_actor"`

          default: anthropic_actor

        - `email_address: optional string or null`

          format: email

      - `SystemActor object`

        Automated background processing performed by Anthropic systems, acting
        without a user or customer credential.

        - `type: optional "system_actor"`

          default: system_actor

        - `service: optional string or null`

          Name of the automated process that performed the action, when known.

      - `AgentActor object`

        An agent acting under its own identity rather than a user's.

        - `type: optional "agent_actor"`

          default: agent_actor

        - `agent_id: string`

          The agent's ID, such as "cagt_01HX...".

      - `AdminAPIKeyActor object`

        - `type: optional "admin_api_key_actor"`

          default: admin_api_key_actor

        - `admin_api_key_id: string`

        - `ip_address: string`

        - `user_agent: string`

      - `ServiceAccountActor object`

        - `type: optional "service_account_actor"`

          default: service_account_actor

        - `ip_address: string`

        - `service_account_id: string`

        - `user_agent: string`

      - `ScimDirectorySyncActor object`

        - `type: optional "scim_directory_sync_actor"`

          default: scim_directory_sync_actor

        - `directory_id: string`

        - `workos_event_id: string`

        - `idp_connection_type: optional string or null`

      - `FederatedIdentityActor object`

        A federated external workload authenticated via a verified OIDC token.

        Carries the verified issuer, subject, and audience claims from the
        presented JWT.

        - `type: optional "federated_identity_actor"`

          default: federated_identity_actor

        - `issuer: string`

        - `subject: string`

        - `audience: optional array of string`

        - `ip_address: optional string or null`

        - `user_agent: optional string or null`

      - `FederatedActor object`

        An external identity asserted by a trusted provider — a cloud-provider
        gateway or a customer-registered federation issuer — acting without an
        Anthropic-provisioned account or service account.

        - `type: optional "federated_actor"`

          default: federated_actor

        - `provider: Aws or Azure or Gcp or Oidc`

          - `Aws object`

            Asserting party: the AWS account the organization is bound to.

            - `type: optional "aws"`

              default: aws

            - `account_id: string`

            - `signed_principal: string`

              The AWS-signed ARN of the IAM principal that requested the token.

          - `Azure object`

            Asserting party: the Azure subscription the organization is bound to.

            - `type: optional "azure"`

              default: azure

            - `subscription_id: string`

          - `Gcp object`

            Asserting party: the GCP project the organization is bound to.

            - `type: optional "gcp"`

              default: gcp

            - `project_number: string`

          - `Oidc object`

            Asserting party: a customer-registered OIDC federation issuer.

            - `type: optional "oidc"`

              default: oidc

            - `issuer: optional string or null`

              The federation issuer's URL. Null when the presented credential failed verification.

        - `ip_address: optional string or null`

        - `subject: optional string or null`

          The provider's verified identifier for the caller; its form depends on the provider.

        - `user_agent: optional string or null`

      - `AttestedDeviceActor object`

        An attested mobile device authenticated via Apple App Attest.

        - `type: optional "attested_device_actor"`

          default: attested_device_actor

        - `external_client_id: string`

        - `kid_hash: string`

        - `ip_address: optional string or null`

        - `user_agent: optional string or null`

    - `id: optional string`

      Unique identifier for the activity e.g. 'activity_abcd1234'

    - `created_at: optional string`

      When this activity occurred.

      format: date-time

    - `ignore: optional boolean or null`

      Whether the limit is being snoozed (ignored). Unset when the amount changed.

    - `limit_action: optional string or null`

      The action taken when the limit is reached (notify_only or notify_and_pause). Set only when the amount changed.

    - `limit_usd: optional number or null`

      The spend limit threshold in USD cents after the change. Set only when the amount changed.

    - `organization_id: optional string or null`

      Organization ID this activity is associated with

    - `organization_uuid: optional string or null`

      Organization UUID where the activity occurred. Null when the activity is not tied to an organization (for example, login and logout events or calls to the Compliance API).

    - `previous_limit_usd: optional number or null`

      The spend limit threshold in USD cents before the change. Set only when the amount changed.

    - `request_source: optional "admin_api" or "console" or "unspecified" or null`

      Where the change was made: "console" (in the Claude Console) or "admin_api" (through the Admin API).

      - `"admin_api"`

      - `"console"`

      - `"unspecified"`

    - `spend_limit_id: optional string or null`

      UUID of the spend limit.

    - `tagged_spend_limit_id: optional string or null`

      Tagged ID of the spend limit (for example "spl_01..."), as the Admin API returns it.

  - `PlatformTelemetryDestinationAutoDisabled object`

    A telemetry destination was disabled automatically after deliveries to it failed, so no telemetry is sent to it until an administrator enables it again.

    - `type: optional "platform_telemetry_destination_auto_disabled"`

      default: platform_telemetry_destination_auto_disabled

    - `actor: APIActor or UserActor or UnauthenticatedUserActor or 9 more`

      - `APIActor object`

        - `type: optional "api_actor"`

          default: api_actor

        - `api_key_id: string`

        - `ip_address: string`

        - `user_agent: string`

      - `UserActor object`

        - `type: optional "user_actor"`

          default: user_actor

        - `email_address: string`

          format: email

        - `ip_address: string`

        - `user_agent: string`

        - `user_id: string`

      - `UnauthenticatedUserActor object`

        - `type: optional "unauthenticated_user_actor"`

          default: unauthenticated_user_actor

        - `ip_address: string`

        - `user_agent: string`

        - `unauthenticated_email_address: optional string or null`

          format: email

      - `AnthropicActor object`

        - `type: optional "anthropic_actor"`

          default: anthropic_actor

        - `email_address: optional string or null`

          format: email

      - `SystemActor object`

        Automated background processing performed by Anthropic systems, acting
        without a user or customer credential.

        - `type: optional "system_actor"`

          default: system_actor

        - `service: optional string or null`

          Name of the automated process that performed the action, when known.

      - `AgentActor object`

        An agent acting under its own identity rather than a user's.

        - `type: optional "agent_actor"`

          default: agent_actor

        - `agent_id: string`

          The agent's ID, such as "cagt_01HX...".

      - `AdminAPIKeyActor object`

        - `type: optional "admin_api_key_actor"`

          default: admin_api_key_actor

        - `admin_api_key_id: string`

        - `ip_address: string`

        - `user_agent: string`

      - `ServiceAccountActor object`

        - `type: optional "service_account_actor"`

          default: service_account_actor

        - `ip_address: string`

        - `service_account_id: string`

        - `user_agent: string`

      - `ScimDirectorySyncActor object`

        - `type: optional "scim_directory_sync_actor"`

          default: scim_directory_sync_actor

        - `directory_id: string`

        - `workos_event_id: string`

        - `idp_connection_type: optional string or null`

      - `FederatedIdentityActor object`

        A federated external workload authenticated via a verified OIDC token.

        Carries the verified issuer, subject, and audience claims from the
        presented JWT.

        - `type: optional "federated_identity_actor"`

          default: federated_identity_actor

        - `issuer: string`

        - `subject: string`

        - `audience: optional array of string`

        - `ip_address: optional string or null`

        - `user_agent: optional string or null`

      - `FederatedActor object`

        An external identity asserted by a trusted provider — a cloud-provider
        gateway or a customer-registered federation issuer — acting without an
        Anthropic-provisioned account or service account.

        - `type: optional "federated_actor"`

          default: federated_actor

        - `provider: Aws or Azure or Gcp or Oidc`

          - `Aws object`

            Asserting party: the AWS account the organization is bound to.

            - `type: optional "aws"`

              default: aws

            - `account_id: string`

            - `signed_principal: string`

              The AWS-signed ARN of the IAM principal that requested the token.

          - `Azure object`

            Asserting party: the Azure subscription the organization is bound to.

            - `type: optional "azure"`

              default: azure

            - `subscription_id: string`

          - `Gcp object`

            Asserting party: the GCP project the organization is bound to.

            - `type: optional "gcp"`

              default: gcp

            - `project_number: string`

          - `Oidc object`

            Asserting party: a customer-registered OIDC federation issuer.

            - `type: optional "oidc"`

              default: oidc

            - `issuer: optional string or null`

              The federation issuer's URL. Null when the presented credential failed verification.

        - `ip_address: optional string or null`

        - `subject: optional string or null`

          The provider's verified identifier for the caller; its form depends on the provider.

        - `user_agent: optional string or null`

      - `AttestedDeviceActor object`

        An attested mobile device authenticated via Apple App Attest.

        - `type: optional "attested_device_actor"`

          default: attested_device_actor

        - `external_client_id: string`

        - `kid_hash: string`

        - `ip_address: optional string or null`

        - `user_agent: optional string or null`

    - `telemetry_destination_id: string`

      Tagged telemetry destination ID, e.g. "tdst_01HX...".

    - `trigger: "invalid_address" or "redirect" or "sustained_failure" or "unspecified"`

      Why the destination was disabled: deliveries failed for longer than Anthropic allows ("sustained_failure"), they failed that long and the hostname does not resolve to a public address ("invalid_address"), or the endpoint answered with an HTTP redirect ("redirect").

      - `"invalid_address"`

      - `"redirect"`

      - `"sustained_failure"`

      - `"unspecified"`

    - `id: optional string`

      Unique identifier for the activity e.g. 'activity_abcd1234'

    - `created_at: optional string`

      When this activity occurred.

      format: date-time

    - `organization_id: optional string or null`

      Organization ID this activity is associated with

    - `organization_uuid: optional string or null`

      Organization UUID where the activity occurred. Null when the activity is not tied to an organization (for example, login and logout events or calls to the Compliance API).

  - `PlatformTelemetryDestinationCreated object`

    A telemetry destination was registered for the organization.

    - `type: optional "platform_telemetry_destination_created"`

      default: platform_telemetry_destination_created

    - `actor: APIActor or UserActor or UnauthenticatedUserActor or 9 more`

      - `APIActor object`

        - `type: optional "api_actor"`

          default: api_actor

        - `api_key_id: string`

        - `ip_address: string`

        - `user_agent: string`

      - `UserActor object`

        - `type: optional "user_actor"`

          default: user_actor

        - `email_address: string`

          format: email

        - `ip_address: string`

        - `user_agent: string`

        - `user_id: string`

      - `UnauthenticatedUserActor object`

        - `type: optional "unauthenticated_user_actor"`

          default: unauthenticated_user_actor

        - `ip_address: string`

        - `user_agent: string`

        - `unauthenticated_email_address: optional string or null`

          format: email

      - `AnthropicActor object`

        - `type: optional "anthropic_actor"`

          default: anthropic_actor

        - `email_address: optional string or null`

          format: email

      - `SystemActor object`

        Automated background processing performed by Anthropic systems, acting
        without a user or customer credential.

        - `type: optional "system_actor"`

          default: system_actor

        - `service: optional string or null`

          Name of the automated process that performed the action, when known.

      - `AgentActor object`

        An agent acting under its own identity rather than a user's.

        - `type: optional "agent_actor"`

          default: agent_actor

        - `agent_id: string`

          The agent's ID, such as "cagt_01HX...".

      - `AdminAPIKeyActor object`

        - `type: optional "admin_api_key_actor"`

          default: admin_api_key_actor

        - `admin_api_key_id: string`

        - `ip_address: string`

        - `user_agent: string`

      - `ServiceAccountActor object`

        - `type: optional "service_account_actor"`

          default: service_account_actor

        - `ip_address: string`

        - `service_account_id: string`

        - `user_agent: string`

      - `ScimDirectorySyncActor object`

        - `type: optional "scim_directory_sync_actor"`

          default: scim_directory_sync_actor

        - `directory_id: string`

        - `workos_event_id: string`

        - `idp_connection_type: optional string or null`

      - `FederatedIdentityActor object`

        A federated external workload authenticated via a verified OIDC token.

        Carries the verified issuer, subject, and audience claims from the
        presented JWT.

        - `type: optional "federated_identity_actor"`

          default: federated_identity_actor

        - `issuer: string`

        - `subject: string`

        - `audience: optional array of string`

        - `ip_address: optional string or null`

        - `user_agent: optional string or null`

      - `FederatedActor object`

        An external identity asserted by a trusted provider — a cloud-provider
        gateway or a customer-registered federation issuer — acting without an
        Anthropic-provisioned account or service account.

        - `type: optional "federated_actor"`

          default: federated_actor

        - `provider: Aws or Azure or Gcp or Oidc`

          - `Aws object`

            Asserting party: the AWS account the organization is bound to.

            - `type: optional "aws"`

              default: aws

            - `account_id: string`

            - `signed_principal: string`

              The AWS-signed ARN of the IAM principal that requested the token.

          - `Azure object`

            Asserting party: the Azure subscription the organization is bound to.

            - `type: optional "azure"`

              default: azure

            - `subscription_id: string`

          - `Gcp object`

            Asserting party: the GCP project the organization is bound to.

            - `type: optional "gcp"`

              default: gcp

            - `project_number: string`

          - `Oidc object`

            Asserting party: a customer-registered OIDC federation issuer.

            - `type: optional "oidc"`

              default: oidc

            - `issuer: optional string or null`

              The federation issuer's URL. Null when the presented credential failed verification.

        - `ip_address: optional string or null`

        - `subject: optional string or null`

          The provider's verified identifier for the caller; its form depends on the provider.

        - `user_agent: optional string or null`

      - `AttestedDeviceActor object`

        An attested mobile device authenticated via Apple App Attest.

        - `type: optional "attested_device_actor"`

          default: attested_device_actor

        - `external_client_id: string`

        - `kid_hash: string`

        - `ip_address: optional string or null`

        - `user_agent: optional string or null`

    - `telemetry_destination_id: string`

      Tagged telemetry destination ID, e.g. "tdst_01HX...".

    - `id: optional string`

      Unique identifier for the activity e.g. 'activity_abcd1234'

    - `created_at: optional string`

      When this activity occurred.

      format: date-time

    - `endpoint_url: optional string or null`

      The scheme, host and port of the destination's endpoint URL, e.g. "https://collector.example.com", with no path. Older events can carry the whole URL as stored.

    - `organization_id: optional string or null`

      Organization ID this activity is associated with

    - `organization_uuid: optional string or null`

      Organization UUID where the activity occurred. Null when the activity is not tied to an organization (for example, login and logout events or calls to the Compliance API).

    - `traces: optional object or null`

      The destination's settings for traces.

      - `content_mode: string`

        What the exported spans contain: "metadata_only", or "content" when they also carry message and tool content.

      - `enabled: boolean`

        Whether the destination receives traces.

      - `endpoint_url: optional string or null`

        The scheme, host and port of the destination's separate traces URL, e.g. "https://collector.example.com", with no path. Older events can carry the whole URL as stored. Omitted when the destination has none; traces then go to the whole endpoint URL plus "/v1/traces".

      - `max_content_bytes: optional number or null`

        The most bytes of content that one exported span keeps; omitted when the destination sets no bound and only Anthropic's maximum applies.

    - `workspaces: optional object or null`

      Which workspaces the destination covers, as the API returns it: its type only, "all", "include" or "exclude". The workspaces put on its list by the same request are recorded as workspace_added activities.

      - `type: string`

        "all": every workspace of the organization; "include": the workspaces on the destination's list; "exclude": every workspace but those on its list.

  - `PlatformTelemetryDestinationDeleted object`

    A telemetry destination was deleted.

    - `type: optional "platform_telemetry_destination_deleted"`

      default: platform_telemetry_destination_deleted

    - `actor: APIActor or UserActor or UnauthenticatedUserActor or 9 more`

      - `APIActor object`

        - `type: optional "api_actor"`

          default: api_actor

        - `api_key_id: string`

        - `ip_address: string`

        - `user_agent: string`

      - `UserActor object`

        - `type: optional "user_actor"`

          default: user_actor

        - `email_address: string`

          format: email

        - `ip_address: string`

        - `user_agent: string`

        - `user_id: string`

      - `UnauthenticatedUserActor object`

        - `type: optional "unauthenticated_user_actor"`

          default: unauthenticated_user_actor

        - `ip_address: string`

        - `user_agent: string`

        - `unauthenticated_email_address: optional string or null`

          format: email

      - `AnthropicActor object`

        - `type: optional "anthropic_actor"`

          default: anthropic_actor

        - `email_address: optional string or null`

          format: email

      - `SystemActor object`

        Automated background processing performed by Anthropic systems, acting
        without a user or customer credential.

        - `type: optional "system_actor"`

          default: system_actor

        - `service: optional string or null`

          Name of the automated process that performed the action, when known.

      - `AgentActor object`

        An agent acting under its own identity rather than a user's.

        - `type: optional "agent_actor"`

          default: agent_actor

        - `agent_id: string`

          The agent's ID, such as "cagt_01HX...".

      - `AdminAPIKeyActor object`

        - `type: optional "admin_api_key_actor"`

          default: admin_api_key_actor

        - `admin_api_key_id: string`

        - `ip_address: string`

        - `user_agent: string`

      - `ServiceAccountActor object`

        - `type: optional "service_account_actor"`

          default: service_account_actor

        - `ip_address: string`

        - `service_account_id: string`

        - `user_agent: string`

      - `ScimDirectorySyncActor object`

        - `type: optional "scim_directory_sync_actor"`

          default: scim_directory_sync_actor

        - `directory_id: string`

        - `workos_event_id: string`

        - `idp_connection_type: optional string or null`

      - `FederatedIdentityActor object`

        A federated external workload authenticated via a verified OIDC token.

        Carries the verified issuer, subject, and audience claims from the
        presented JWT.

        - `type: optional "federated_identity_actor"`

          default: federated_identity_actor

        - `issuer: string`

        - `subject: string`

        - `audience: optional array of string`

        - `ip_address: optional string or null`

        - `user_agent: optional string or null`

      - `FederatedActor object`

        An external identity asserted by a trusted provider — a cloud-provider
        gateway or a customer-registered federation issuer — acting without an
        Anthropic-provisioned account or service account.

        - `type: optional "federated_actor"`

          default: federated_actor

        - `provider: Aws or Azure or Gcp or Oidc`

          - `Aws object`

            Asserting party: the AWS account the organization is bound to.

            - `type: optional "aws"`

              default: aws

            - `account_id: string`

            - `signed_principal: string`

              The AWS-signed ARN of the IAM principal that requested the token.

          - `Azure object`

            Asserting party: the Azure subscription the organization is bound to.

            - `type: optional "azure"`

              default: azure

            - `subscription_id: string`

          - `Gcp object`

            Asserting party: the GCP project the organization is bound to.

            - `type: optional "gcp"`

              default: gcp

            - `project_number: string`

          - `Oidc object`

            Asserting party: a customer-registered OIDC federation issuer.

            - `type: optional "oidc"`

              default: oidc

            - `issuer: optional string or null`

              The federation issuer's URL. Null when the presented credential failed verification.

        - `ip_address: optional string or null`

        - `subject: optional string or null`

          The provider's verified identifier for the caller; its form depends on the provider.

        - `user_agent: optional string or null`

      - `AttestedDeviceActor object`

        An attested mobile device authenticated via Apple App Attest.

        - `type: optional "attested_device_actor"`

          default: attested_device_actor

        - `external_client_id: string`

        - `kid_hash: string`

        - `ip_address: optional string or null`

        - `user_agent: optional string or null`

    - `telemetry_destination_id: string`

      Tagged telemetry destination ID, e.g. "tdst_01HX...".

    - `id: optional string`

      Unique identifier for the activity e.g. 'activity_abcd1234'

    - `created_at: optional string`

      When this activity occurred.

      format: date-time

    - `organization_id: optional string or null`

      Organization ID this activity is associated with

    - `organization_uuid: optional string or null`

      Organization UUID where the activity occurred. Null when the activity is not tied to an organization (for example, login and logout events or calls to the Compliance API).

  - `PlatformTelemetryDestinationUpdated object`

    A telemetry destination's configuration was updated. State changes and changes of its workspace scope (the type, or the list through an update's workspace_ids) are included; the workspaces an update took off or put on the list are also recorded as workspace_removed and workspace_added activities. Previous and current values are recorded only for the endpoint URL, the traces URL, the content mode and the workspaces type.

    - `type: optional "platform_telemetry_destination_updated"`

      default: platform_telemetry_destination_updated

    - `actor: APIActor or UserActor or UnauthenticatedUserActor or 9 more`

      - `APIActor object`

        - `type: optional "api_actor"`

          default: api_actor

        - `api_key_id: string`

        - `ip_address: string`

        - `user_agent: string`

      - `UserActor object`

        - `type: optional "user_actor"`

          default: user_actor

        - `email_address: string`

          format: email

        - `ip_address: string`

        - `user_agent: string`

        - `user_id: string`

      - `UnauthenticatedUserActor object`

        - `type: optional "unauthenticated_user_actor"`

          default: unauthenticated_user_actor

        - `ip_address: string`

        - `user_agent: string`

        - `unauthenticated_email_address: optional string or null`

          format: email

      - `AnthropicActor object`

        - `type: optional "anthropic_actor"`

          default: anthropic_actor

        - `email_address: optional string or null`

          format: email

      - `SystemActor object`

        Automated background processing performed by Anthropic systems, acting
        without a user or customer credential.

        - `type: optional "system_actor"`

          default: system_actor

        - `service: optional string or null`

          Name of the automated process that performed the action, when known.

      - `AgentActor object`

        An agent acting under its own identity rather than a user's.

        - `type: optional "agent_actor"`

          default: agent_actor

        - `agent_id: string`

          The agent's ID, such as "cagt_01HX...".

      - `AdminAPIKeyActor object`

        - `type: optional "admin_api_key_actor"`

          default: admin_api_key_actor

        - `admin_api_key_id: string`

        - `ip_address: string`

        - `user_agent: string`

      - `ServiceAccountActor object`

        - `type: optional "service_account_actor"`

          default: service_account_actor

        - `ip_address: string`

        - `service_account_id: string`

        - `user_agent: string`

      - `ScimDirectorySyncActor object`

        - `type: optional "scim_directory_sync_actor"`

          default: scim_directory_sync_actor

        - `directory_id: string`

        - `workos_event_id: string`

        - `idp_connection_type: optional string or null`

      - `FederatedIdentityActor object`

        A federated external workload authenticated via a verified OIDC token.

        Carries the verified issuer, subject, and audience claims from the
        presented JWT.

        - `type: optional "federated_identity_actor"`

          default: federated_identity_actor

        - `issuer: string`

        - `subject: string`

        - `audience: optional array of string`

        - `ip_address: optional string or null`

        - `user_agent: optional string or null`

      - `FederatedActor object`

        An external identity asserted by a trusted provider — a cloud-provider
        gateway or a customer-registered federation issuer — acting without an
        Anthropic-provisioned account or service account.

        - `type: optional "federated_actor"`

          default: federated_actor

        - `provider: Aws or Azure or Gcp or Oidc`

          - `Aws object`

            Asserting party: the AWS account the organization is bound to.

            - `type: optional "aws"`

              default: aws

            - `account_id: string`

            - `signed_principal: string`

              The AWS-signed ARN of the IAM principal that requested the token.

          - `Azure object`

            Asserting party: the Azure subscription the organization is bound to.

            - `type: optional "azure"`

              default: azure

            - `subscription_id: string`

          - `Gcp object`

            Asserting party: the GCP project the organization is bound to.

            - `type: optional "gcp"`

              default: gcp

            - `project_number: string`

          - `Oidc object`

            Asserting party: a customer-registered OIDC federation issuer.

            - `type: optional "oidc"`

              default: oidc

            - `issuer: optional string or null`

              The federation issuer's URL. Null when the presented credential failed verification.

        - `ip_address: optional string or null`

        - `subject: optional string or null`

          The provider's verified identifier for the caller; its form depends on the provider.

        - `user_agent: optional string or null`

      - `AttestedDeviceActor object`

        An attested mobile device authenticated via Apple App Attest.

        - `type: optional "attested_device_actor"`

          default: attested_device_actor

        - `external_client_id: string`

        - `kid_hash: string`

        - `ip_address: optional string or null`

        - `user_agent: optional string or null`

    - `telemetry_destination_id: string`

      Tagged telemetry destination ID, e.g. "tdst_01HX...".

    - `id: optional string`

      Unique identifier for the activity e.g. 'activity_abcd1234'

    - `created_at: optional string`

      When this activity occurred.

      format: date-time

    - `organization_id: optional string or null`

      Organization ID this activity is associated with

    - `organization_uuid: optional string or null`

      Organization UUID where the activity occurred. Null when the activity is not tied to an organization (for example, login and logout events or calls to the Compliance API).

    - `updated_fields: optional array of string`

      Names of the configuration fields whose value changed, e.g. "endpoint_url", "headers", "state"; "traces" when any setting for traces changed. Header names and values are never included.

    - `updates: optional array of object`

      The field-level value changes in this update, in this order: an "endpoint_url" entry when the endpoint URL changed, a "traces_endpoint_url" entry when the traces URL changed, a "traces_content_mode" entry when the content mode changed, and a "workspaces" entry ("all", "include" or "exclude") when the workspaces type changed; empty otherwise.

      - `type: "endpoint_url" or "traces_content_mode" or "traces_endpoint_url" or 2 more`

        The destination field that changed

        - `"endpoint_url"`

        - `"traces_content_mode"`

        - `"traces_endpoint_url"`

        - `"unspecified"`

        - `"workspaces"`

      - `current_value: string`

        Field value immediately after this change

      - `previous_value: string`

        Field value immediately before this change

  - `PlatformTelemetryDestinationWorkspaceAdded object`

    A workspace was added to the workspace list of a telemetry destination. When the list type is "include", the destination starts to receive the spans of that workspace; when it is "exclude", the destination stops receiving them.

    - `type: optional "platform_telemetry_destination_workspace_added"`

      default: platform_telemetry_destination_workspace_added

    - `actor: APIActor or UserActor or UnauthenticatedUserActor or 9 more`

      - `APIActor object`

        - `type: optional "api_actor"`

          default: api_actor

        - `api_key_id: string`

        - `ip_address: string`

        - `user_agent: string`

      - `UserActor object`

        - `type: optional "user_actor"`

          default: user_actor

        - `email_address: string`

          format: email

        - `ip_address: string`

        - `user_agent: string`

        - `user_id: string`

      - `UnauthenticatedUserActor object`

        - `type: optional "unauthenticated_user_actor"`

          default: unauthenticated_user_actor

        - `ip_address: string`

        - `user_agent: string`

        - `unauthenticated_email_address: optional string or null`

          format: email

      - `AnthropicActor object`

        - `type: optional "anthropic_actor"`

          default: anthropic_actor

        - `email_address: optional string or null`

          format: email

      - `SystemActor object`

        Automated background processing performed by Anthropic systems, acting
        without a user or customer credential.

        - `type: optional "system_actor"`

          default: system_actor

        - `service: optional string or null`

          Name of the automated process that performed the action, when known.

      - `AgentActor object`

        An agent acting under its own identity rather than a user's.

        - `type: optional "agent_actor"`

          default: agent_actor

        - `agent_id: string`

          The agent's ID, such as "cagt_01HX...".

      - `AdminAPIKeyActor object`

        - `type: optional "admin_api_key_actor"`

          default: admin_api_key_actor

        - `admin_api_key_id: string`

        - `ip_address: string`

        - `user_agent: string`

      - `ServiceAccountActor object`

        - `type: optional "service_account_actor"`

          default: service_account_actor

        - `ip_address: string`

        - `service_account_id: string`

        - `user_agent: string`

      - `ScimDirectorySyncActor object`

        - `type: optional "scim_directory_sync_actor"`

          default: scim_directory_sync_actor

        - `directory_id: string`

        - `workos_event_id: string`

        - `idp_connection_type: optional string or null`

      - `FederatedIdentityActor object`

        A federated external workload authenticated via a verified OIDC token.

        Carries the verified issuer, subject, and audience claims from the
        presented JWT.

        - `type: optional "federated_identity_actor"`

          default: federated_identity_actor

        - `issuer: string`

        - `subject: string`

        - `audience: optional array of string`

        - `ip_address: optional string or null`

        - `user_agent: optional string or null`

      - `FederatedActor object`

        An external identity asserted by a trusted provider — a cloud-provider
        gateway or a customer-registered federation issuer — acting without an
        Anthropic-provisioned account or service account.

        - `type: optional "federated_actor"`

          default: federated_actor

        - `provider: Aws or Azure or Gcp or Oidc`

          - `Aws object`

            Asserting party: the AWS account the organization is bound to.

            - `type: optional "aws"`

              default: aws

            - `account_id: string`

            - `signed_principal: string`

              The AWS-signed ARN of the IAM principal that requested the token.

          - `Azure object`

            Asserting party: the Azure subscription the organization is bound to.

            - `type: optional "azure"`

              default: azure

            - `subscription_id: string`

          - `Gcp object`

            Asserting party: the GCP project the organization is bound to.

            - `type: optional "gcp"`

              default: gcp

            - `project_number: string`

          - `Oidc object`

            Asserting party: a customer-registered OIDC federation issuer.

            - `type: optional "oidc"`

              default: oidc

            - `issuer: optional string or null`

              The federation issuer's URL. Null when the presented credential failed verification.

        - `ip_address: optional string or null`

        - `subject: optional string or null`

          The provider's verified identifier for the caller; its form depends on the provider.

        - `user_agent: optional string or null`

      - `AttestedDeviceActor object`

        An attested mobile device authenticated via Apple App Attest.

        - `type: optional "attested_device_actor"`

          default: attested_device_actor

        - `external_client_id: string`

        - `kid_hash: string`

        - `ip_address: optional string or null`

        - `user_agent: optional string or null`

    - `telemetry_destination_id: string`

      Tagged telemetry destination ID, e.g. "tdst_01HX...".

    - `workspace_id: string`

      Tagged ID of the workspace put on the list, e.g. "wrkspc_01HX...".

    - `id: optional string`

      Unique identifier for the activity e.g. 'activity_abcd1234'

    - `created_at: optional string`

      When this activity occurred.

      format: date-time

    - `organization_id: optional string or null`

      Organization ID this activity is associated with

    - `organization_uuid: optional string or null`

      Organization UUID where the activity occurred. Null when the activity is not tied to an organization (for example, login and logout events or calls to the Compliance API).

  - `PlatformTelemetryDestinationWorkspaceRemoved object`

    A workspace was removed from the workspace list of a telemetry destination, by a change to the list or because the destination was deleted. When the list type is "include", the destination stops receiving the spans of that workspace; when it is "exclude", the destination receives them again unless the destination was deleted.

    - `type: optional "platform_telemetry_destination_workspace_removed"`

      default: platform_telemetry_destination_workspace_removed

    - `actor: APIActor or UserActor or UnauthenticatedUserActor or 9 more`

      - `APIActor object`

        - `type: optional "api_actor"`

          default: api_actor

        - `api_key_id: string`

        - `ip_address: string`

        - `user_agent: string`

      - `UserActor object`

        - `type: optional "user_actor"`

          default: user_actor

        - `email_address: string`

          format: email

        - `ip_address: string`

        - `user_agent: string`

        - `user_id: string`

      - `UnauthenticatedUserActor object`

        - `type: optional "unauthenticated_user_actor"`

          default: unauthenticated_user_actor

        - `ip_address: string`

        - `user_agent: string`

        - `unauthenticated_email_address: optional string or null`

          format: email

      - `AnthropicActor object`

        - `type: optional "anthropic_actor"`

          default: anthropic_actor

        - `email_address: optional string or null`

          format: email

      - `SystemActor object`

        Automated background processing performed by Anthropic systems, acting
        without a user or customer credential.

        - `type: optional "system_actor"`

          default: system_actor

        - `service: optional string or null`

          Name of the automated process that performed the action, when known.

      - `AgentActor object`

        An agent acting under its own identity rather than a user's.

        - `type: optional "agent_actor"`

          default: agent_actor

        - `agent_id: string`

          The agent's ID, such as "cagt_01HX...".

      - `AdminAPIKeyActor object`

        - `type: optional "admin_api_key_actor"`

          default: admin_api_key_actor

        - `admin_api_key_id: string`

        - `ip_address: string`

        - `user_agent: string`

      - `ServiceAccountActor object`

        - `type: optional "service_account_actor"`

          default: service_account_actor

        - `ip_address: string`

        - `service_account_id: string`

        - `user_agent: string`

      - `ScimDirectorySyncActor object`

        - `type: optional "scim_directory_sync_actor"`

          default: scim_directory_sync_actor

        - `directory_id: string`

        - `workos_event_id: string`

        - `idp_connection_type: optional string or null`

      - `FederatedIdentityActor object`

        A federated external workload authenticated via a verified OIDC token.

        Carries the verified issuer, subject, and audience claims from the
        presented JWT.

        - `type: optional "federated_identity_actor"`

          default: federated_identity_actor

        - `issuer: string`

        - `subject: string`

        - `audience: optional array of string`

        - `ip_address: optional string or null`

        - `user_agent: optional string or null`

      - `FederatedActor object`

        An external identity asserted by a trusted provider — a cloud-provider
        gateway or a customer-registered federation issuer — acting without an
        Anthropic-provisioned account or service account.

        - `type: optional "federated_actor"`

          default: federated_actor

        - `provider: Aws or Azure or Gcp or Oidc`

          - `Aws object`

            Asserting party: the AWS account the organization is bound to.

            - `type: optional "aws"`

              default: aws

            - `account_id: string`

            - `signed_principal: string`

              The AWS-signed ARN of the IAM principal that requested the token.

          - `Azure object`

            Asserting party: the Azure subscription the organization is bound to.

            - `type: optional "azure"`

              default: azure

            - `subscription_id: string`

          - `Gcp object`

            Asserting party: the GCP project the organization is bound to.

            - `type: optional "gcp"`

              default: gcp

            - `project_number: string`

          - `Oidc object`

            Asserting party: a customer-registered OIDC federation issuer.

            - `type: optional "oidc"`

              default: oidc

            - `issuer: optional string or null`

              The federation issuer's URL. Null when the presented credential failed verification.

        - `ip_address: optional string or null`

        - `subject: optional string or null`

          The provider's verified identifier for the caller; its form depends on the provider.

        - `user_agent: optional string or null`

      - `AttestedDeviceActor object`

        An attested mobile device authenticated via Apple App Attest.

        - `type: optional "attested_device_actor"`

          default: attested_device_actor

        - `external_client_id: string`

        - `kid_hash: string`

        - `ip_address: optional string or null`

        - `user_agent: optional string or null`

    - `telemetry_destination_id: string`

      Tagged telemetry destination ID, e.g. "tdst_01HX...".

    - `workspace_id: string`

      Tagged ID of the workspace taken off the list, e.g. "wrkspc_01HX...".

    - `id: optional string`

      Unique identifier for the activity e.g. 'activity_abcd1234'

    - `created_at: optional string`

      When this activity occurred.

      format: date-time

    - `organization_id: optional string or null`

      Organization ID this activity is associated with

    - `organization_uuid: optional string or null`

      Organization UUID where the activity occurred. Null when the activity is not tied to an organization (for example, login and logout events or calls to the Compliance API).

  - `PlatformUsageReportClaudeCodeViewed object`

    The Claude Code usage report was viewed.

    - `type: optional "platform_usage_report_claude_code_viewed"`

      default: platform_usage_report_claude_code_viewed

    - `actor: APIActor or UserActor or UnauthenticatedUserActor or 9 more`

      - `APIActor object`

        - `type: optional "api_actor"`

          default: api_actor

        - `api_key_id: string`

        - `ip_address: string`

        - `user_agent: string`

      - `UserActor object`

        - `type: optional "user_actor"`

          default: user_actor

        - `email_address: string`

          format: email

        - `ip_address: string`

        - `user_agent: string`

        - `user_id: string`

      - `UnauthenticatedUserActor object`

        - `type: optional "unauthenticated_user_actor"`

          default: unauthenticated_user_actor

        - `ip_address: string`

        - `user_agent: string`

        - `unauthenticated_email_address: optional string or null`

          format: email

      - `AnthropicActor object`

        - `type: optional "anthropic_actor"`

          default: anthropic_actor

        - `email_address: optional string or null`

          format: email

      - `SystemActor object`

        Automated background processing performed by Anthropic systems, acting
        without a user or customer credential.

        - `type: optional "system_actor"`

          default: system_actor

        - `service: optional string or null`

          Name of the automated process that performed the action, when known.

      - `AgentActor object`

        An agent acting under its own identity rather than a user's.

        - `type: optional "agent_actor"`

          default: agent_actor

        - `agent_id: string`

          The agent's ID, such as "cagt_01HX...".

      - `AdminAPIKeyActor object`

        - `type: optional "admin_api_key_actor"`

          default: admin_api_key_actor

        - `admin_api_key_id: string`

        - `ip_address: string`

        - `user_agent: string`

      - `ServiceAccountActor object`

        - `type: optional "service_account_actor"`

          default: service_account_actor

        - `ip_address: string`

        - `service_account_id: string`

        - `user_agent: string`

      - `ScimDirectorySyncActor object`

        - `type: optional "scim_directory_sync_actor"`

          default: scim_directory_sync_actor

        - `directory_id: string`

        - `workos_event_id: string`

        - `idp_connection_type: optional string or null`

      - `FederatedIdentityActor object`

        A federated external workload authenticated via a verified OIDC token.

        Carries the verified issuer, subject, and audience claims from the
        presented JWT.

        - `type: optional "federated_identity_actor"`

          default: federated_identity_actor

        - `issuer: string`

        - `subject: string`

        - `audience: optional array of string`

        - `ip_address: optional string or null`

        - `user_agent: optional string or null`

      - `FederatedActor object`

        An external identity asserted by a trusted provider — a cloud-provider
        gateway or a customer-registered federation issuer — acting without an
        Anthropic-provisioned account or service account.

        - `type: optional "federated_actor"`

          default: federated_actor

        - `provider: Aws or Azure or Gcp or Oidc`

          - `Aws object`

            Asserting party: the AWS account the organization is bound to.

            - `type: optional "aws"`

              default: aws

            - `account_id: string`

            - `signed_principal: string`

              The AWS-signed ARN of the IAM principal that requested the token.

          - `Azure object`

            Asserting party: the Azure subscription the organization is bound to.

            - `type: optional "azure"`

              default: azure

            - `subscription_id: string`

          - `Gcp object`

            Asserting party: the GCP project the organization is bound to.

            - `type: optional "gcp"`

              default: gcp

            - `project_number: string`

          - `Oidc object`

            Asserting party: a customer-registered OIDC federation issuer.

            - `type: optional "oidc"`

              default: oidc

            - `issuer: optional string or null`

              The federation issuer's URL. Null when the presented credential failed verification.

        - `ip_address: optional string or null`

        - `subject: optional string or null`

          The provider's verified identifier for the caller; its form depends on the provider.

        - `user_agent: optional string or null`

      - `AttestedDeviceActor object`

        An attested mobile device authenticated via Apple App Attest.

        - `type: optional "attested_device_actor"`

          default: attested_device_actor

        - `external_client_id: string`

        - `kid_hash: string`

        - `ip_address: optional string or null`

        - `user_agent: optional string or null`

    - `id: optional string`

      Unique identifier for the activity e.g. 'activity_abcd1234'

    - `created_at: optional string`

      When this activity occurred.

      format: date-time

    - `organization_id: optional string or null`

      Organization ID this activity is associated with

    - `organization_uuid: optional string or null`

      Organization UUID where the activity occurred. Null when the activity is not tied to an organization (for example, login and logout events or calls to the Compliance API).

  - `PlatformUsageReportMessagesViewed object`

    The messages usage report was viewed.

    - `type: optional "platform_usage_report_messages_viewed"`

      default: platform_usage_report_messages_viewed

    - `actor: APIActor or UserActor or UnauthenticatedUserActor or 9 more`

      - `APIActor object`

        - `type: optional "api_actor"`

          default: api_actor

        - `api_key_id: string`

        - `ip_address: string`

        - `user_agent: string`

      - `UserActor object`

        - `type: optional "user_actor"`

          default: user_actor

        - `email_address: string`

          format: email

        - `ip_address: string`

        - `user_agent: string`

        - `user_id: string`

      - `UnauthenticatedUserActor object`

        - `type: optional "unauthenticated_user_actor"`

          default: unauthenticated_user_actor

        - `ip_address: string`

        - `user_agent: string`

        - `unauthenticated_email_address: optional string or null`

          format: email

      - `AnthropicActor object`

        - `type: optional "anthropic_actor"`

          default: anthropic_actor

        - `email_address: optional string or null`

          format: email

      - `SystemActor object`

        Automated background processing performed by Anthropic systems, acting
        without a user or customer credential.

        - `type: optional "system_actor"`

          default: system_actor

        - `service: optional string or null`

          Name of the automated process that performed the action, when known.

      - `AgentActor object`

        An agent acting under its own identity rather than a user's.

        - `type: optional "agent_actor"`

          default: agent_actor

        - `agent_id: string`

          The agent's ID, such as "cagt_01HX...".

      - `AdminAPIKeyActor object`

        - `type: optional "admin_api_key_actor"`

          default: admin_api_key_actor

        - `admin_api_key_id: string`

        - `ip_address: string`

        - `user_agent: string`

      - `ServiceAccountActor object`

        - `type: optional "service_account_actor"`

          default: service_account_actor

        - `ip_address: string`

        - `service_account_id: string`

        - `user_agent: string`

      - `ScimDirectorySyncActor object`

        - `type: optional "scim_directory_sync_actor"`

          default: scim_directory_sync_actor

        - `directory_id: string`

        - `workos_event_id: string`

        - `idp_connection_type: optional string or null`

      - `FederatedIdentityActor object`

        A federated external workload authenticated via a verified OIDC token.

        Carries the verified issuer, subject, and audience claims from the
        presented JWT.

        - `type: optional "federated_identity_actor"`

          default: federated_identity_actor

        - `issuer: string`

        - `subject: string`

        - `audience: optional array of string`

        - `ip_address: optional string or null`

        - `user_agent: optional string or null`

      - `FederatedActor object`

        An external identity asserted by a trusted provider — a cloud-provider
        gateway or a customer-registered federation issuer — acting without an
        Anthropic-provisioned account or service account.

        - `type: optional "federated_actor"`

          default: federated_actor

        - `provider: Aws or Azure or Gcp or Oidc`

          - `Aws object`

            Asserting party: the AWS account the organization is bound to.

            - `type: optional "aws"`

              default: aws

            - `account_id: string`

            - `signed_principal: string`

              The AWS-signed ARN of the IAM principal that requested the token.

          - `Azure object`

            Asserting party: the Azure subscription the organization is bound to.

            - `type: optional "azure"`

              default: azure

            - `subscription_id: string`

          - `Gcp object`

            Asserting party: the GCP project the organization is bound to.

            - `type: optional "gcp"`

              default: gcp

            - `project_number: string`

          - `Oidc object`

            Asserting party: a customer-registered OIDC federation issuer.

            - `type: optional "oidc"`

              default: oidc

            - `issuer: optional string or null`

              The federation issuer's URL. Null when the presented credential failed verification.

        - `ip_address: optional string or null`

        - `subject: optional string or null`

          The provider's verified identifier for the caller; its form depends on the provider.

        - `user_agent: optional string or null`

      - `AttestedDeviceActor object`

        An attested mobile device authenticated via Apple App Attest.

        - `type: optional "attested_device_actor"`

          default: attested_device_actor

        - `external_client_id: string`

        - `kid_hash: string`

        - `ip_address: optional string or null`

        - `user_agent: optional string or null`

    - `id: optional string`

      Unique identifier for the activity e.g. 'activity_abcd1234'

    - `created_at: optional string`

      When this activity occurred.

      format: date-time

    - `organization_id: optional string or null`

      Organization ID this activity is associated with

    - `organization_uuid: optional string or null`

      Organization UUID where the activity occurred. Null when the activity is not tied to an organization (for example, login and logout events or calls to the Compliance API).

  - `PlatformUserProfileDeleted object`

    A user profile was deleted.

    - `type: optional "platform_user_profile_deleted"`

      default: platform_user_profile_deleted

    - `actor: APIActor or UserActor or UnauthenticatedUserActor or 9 more`

      - `APIActor object`

        - `type: optional "api_actor"`

          default: api_actor

        - `api_key_id: string`

        - `ip_address: string`

        - `user_agent: string`

      - `UserActor object`

        - `type: optional "user_actor"`

          default: user_actor

        - `email_address: string`

          format: email

        - `ip_address: string`

        - `user_agent: string`

        - `user_id: string`

      - `UnauthenticatedUserActor object`

        - `type: optional "unauthenticated_user_actor"`

          default: unauthenticated_user_actor

        - `ip_address: string`

        - `user_agent: string`

        - `unauthenticated_email_address: optional string or null`

          format: email

      - `AnthropicActor object`

        - `type: optional "anthropic_actor"`

          default: anthropic_actor

        - `email_address: optional string or null`

          format: email

      - `SystemActor object`

        Automated background processing performed by Anthropic systems, acting
        without a user or customer credential.

        - `type: optional "system_actor"`

          default: system_actor

        - `service: optional string or null`

          Name of the automated process that performed the action, when known.

      - `AgentActor object`

        An agent acting under its own identity rather than a user's.

        - `type: optional "agent_actor"`

          default: agent_actor

        - `agent_id: string`

          The agent's ID, such as "cagt_01HX...".

      - `AdminAPIKeyActor object`

        - `type: optional "admin_api_key_actor"`

          default: admin_api_key_actor

        - `admin_api_key_id: string`

        - `ip_address: string`

        - `user_agent: string`

      - `ServiceAccountActor object`

        - `type: optional "service_account_actor"`

          default: service_account_actor

        - `ip_address: string`

        - `service_account_id: string`

        - `user_agent: string`

      - `ScimDirectorySyncActor object`

        - `type: optional "scim_directory_sync_actor"`

          default: scim_directory_sync_actor

        - `directory_id: string`

        - `workos_event_id: string`

        - `idp_connection_type: optional string or null`

      - `FederatedIdentityActor object`

        A federated external workload authenticated via a verified OIDC token.

        Carries the verified issuer, subject, and audience claims from the
        presented JWT.

        - `type: optional "federated_identity_actor"`

          default: federated_identity_actor

        - `issuer: string`

        - `subject: string`

        - `audience: optional array of string`

        - `ip_address: optional string or null`

        - `user_agent: optional string or null`

      - `FederatedActor object`

        An external identity asserted by a trusted provider — a cloud-provider
        gateway or a customer-registered federation issuer — acting without an
        Anthropic-provisioned account or service account.

        - `type: optional "federated_actor"`

          default: federated_actor

        - `provider: Aws or Azure or Gcp or Oidc`

          - `Aws object`

            Asserting party: the AWS account the organization is bound to.

            - `type: optional "aws"`

              default: aws

            - `account_id: string`

            - `signed_principal: string`

              The AWS-signed ARN of the IAM principal that requested the token.

          - `Azure object`

            Asserting party: the Azure subscription the organization is bound to.

            - `type: optional "azure"`

              default: azure

            - `subscription_id: string`

          - `Gcp object`

            Asserting party: the GCP project the organization is bound to.

            - `type: optional "gcp"`

              default: gcp

            - `project_number: string`

          - `Oidc object`

            Asserting party: a customer-registered OIDC federation issuer.

            - `type: optional "oidc"`

              default: oidc

            - `issuer: optional string or null`

              The federation issuer's URL. Null when the presented credential failed verification.

        - `ip_address: optional string or null`

        - `subject: optional string or null`

          The provider's verified identifier for the caller; its form depends on the provider.

        - `user_agent: optional string or null`

      - `AttestedDeviceActor object`

        An attested mobile device authenticated via Apple App Attest.

        - `type: optional "attested_device_actor"`

          default: attested_device_actor

        - `external_client_id: string`

        - `kid_hash: string`

        - `ip_address: optional string or null`

        - `user_agent: optional string or null`

    - `user_profile_id: string`

      Tagged ID of the deleted user profile

    - `id: optional string`

      Unique identifier for the activity e.g. 'activity_abcd1234'

    - `created_at: optional string`

      When this activity occurred.

      format: date-time

    - `organization_id: optional string or null`

      Organization ID this activity is associated with

    - `organization_uuid: optional string or null`

      Organization UUID where the activity occurred. Null when the activity is not tied to an organization (for example, login and logout events or calls to the Compliance API).

  - `PlatformUserProfileGoogleManagedDataControlsUpdated object`

    The Google-managed data controls of a user profile were updated.

    - `type: optional "platform_user_profile_google_managed_data_controls_updated"`

      default: platform_user_profile_google_managed_data_controls_updated

    - `actor: APIActor or UserActor or UnauthenticatedUserActor or 9 more`

      - `APIActor object`

        - `type: optional "api_actor"`

          default: api_actor

        - `api_key_id: string`

        - `ip_address: string`

        - `user_agent: string`

      - `UserActor object`

        - `type: optional "user_actor"`

          default: user_actor

        - `email_address: string`

          format: email

        - `ip_address: string`

        - `user_agent: string`

        - `user_id: string`

      - `UnauthenticatedUserActor object`

        - `type: optional "unauthenticated_user_actor"`

          default: unauthenticated_user_actor

        - `ip_address: string`

        - `user_agent: string`

        - `unauthenticated_email_address: optional string or null`

          format: email

      - `AnthropicActor object`

        - `type: optional "anthropic_actor"`

          default: anthropic_actor

        - `email_address: optional string or null`

          format: email

      - `SystemActor object`

        Automated background processing performed by Anthropic systems, acting
        without a user or customer credential.

        - `type: optional "system_actor"`

          default: system_actor

        - `service: optional string or null`

          Name of the automated process that performed the action, when known.

      - `AgentActor object`

        An agent acting under its own identity rather than a user's.

        - `type: optional "agent_actor"`

          default: agent_actor

        - `agent_id: string`

          The agent's ID, such as "cagt_01HX...".

      - `AdminAPIKeyActor object`

        - `type: optional "admin_api_key_actor"`

          default: admin_api_key_actor

        - `admin_api_key_id: string`

        - `ip_address: string`

        - `user_agent: string`

      - `ServiceAccountActor object`

        - `type: optional "service_account_actor"`

          default: service_account_actor

        - `ip_address: string`

        - `service_account_id: string`

        - `user_agent: string`

      - `ScimDirectorySyncActor object`

        - `type: optional "scim_directory_sync_actor"`

          default: scim_directory_sync_actor

        - `directory_id: string`

        - `workos_event_id: string`

        - `idp_connection_type: optional string or null`

      - `FederatedIdentityActor object`

        A federated external workload authenticated via a verified OIDC token.

        Carries the verified issuer, subject, and audience claims from the
        presented JWT.

        - `type: optional "federated_identity_actor"`

          default: federated_identity_actor

        - `issuer: string`

        - `subject: string`

        - `audience: optional array of string`

        - `ip_address: optional string or null`

        - `user_agent: optional string or null`

      - `FederatedActor object`

        An external identity asserted by a trusted provider — a cloud-provider
        gateway or a customer-registered federation issuer — acting without an
        Anthropic-provisioned account or service account.

        - `type: optional "federated_actor"`

          default: federated_actor

        - `provider: Aws or Azure or Gcp or Oidc`

          - `Aws object`

            Asserting party: the AWS account the organization is bound to.

            - `type: optional "aws"`

              default: aws

            - `account_id: string`

            - `signed_principal: string`

              The AWS-signed ARN of the IAM principal that requested the token.

          - `Azure object`

            Asserting party: the Azure subscription the organization is bound to.

            - `type: optional "azure"`

              default: azure

            - `subscription_id: string`

          - `Gcp object`

            Asserting party: the GCP project the organization is bound to.

            - `type: optional "gcp"`

              default: gcp

            - `project_number: string`

          - `Oidc object`

            Asserting party: a customer-registered OIDC federation issuer.

            - `type: optional "oidc"`

              default: oidc

            - `issuer: optional string or null`

              The federation issuer's URL. Null when the presented credential failed verification.

        - `ip_address: optional string or null`

        - `subject: optional string or null`

          The provider's verified identifier for the caller; its form depends on the provider.

        - `user_agent: optional string or null`

      - `AttestedDeviceActor object`

        An attested mobile device authenticated via Apple App Attest.

        - `type: optional "attested_device_actor"`

          default: attested_device_actor

        - `external_client_id: string`

        - `kid_hash: string`

        - `ip_address: optional string or null`

        - `user_agent: optional string or null`

    - `user_profile_id: string`

      Tagged ID of the user profile

    - `id: optional string`

      Unique identifier for the activity e.g. 'activity_abcd1234'

    - `created_at: optional string`

      When this activity occurred.

      format: date-time

    - `organization_id: optional string or null`

      Organization ID this activity is associated with

    - `organization_uuid: optional string or null`

      Organization UUID where the activity occurred. Null when the activity is not tied to an organization (for example, login and logout events or calls to the Compliance API).

    - `updates: optional array of object`

      The changes applied in this update

      - `type: "cmek_external_key_id" or "storage_bucket" or "unspecified"`

        The setting that changed

        - `"cmek_external_key_id"`

          The customer-managed encryption key configured for the region changed. `previous_value` and `current_value` are the IDs of the old and new External Keys.

        - `"storage_bucket"`

          The Cloud Storage bucket configured for the region changed. `previous_value` and `current_value` are the numbers of the Google Cloud projects that hold the old and new buckets, and are equal when both buckets are in one project.

        - `"unspecified"`

          Not used. No activity is recorded with this value.

      - `region: string`

        Region code the setting applies to, for example `us`

      - `current_value: optional string or null`

        Setting value immediately after this change; absent when the region has no value

      - `previous_value: optional string or null`

        Setting value immediately before this change; absent when the region had no value

  - `PlatformVaultArchived object`

    A vault was archived on the API platform. Credentials stored in the vault were archived with it.

    - `type: optional "platform_vault_archived"`

      default: platform_vault_archived

    - `actor: APIActor or UserActor or UnauthenticatedUserActor or 9 more`

      - `APIActor object`

        - `type: optional "api_actor"`

          default: api_actor

        - `api_key_id: string`

        - `ip_address: string`

        - `user_agent: string`

      - `UserActor object`

        - `type: optional "user_actor"`

          default: user_actor

        - `email_address: string`

          format: email

        - `ip_address: string`

        - `user_agent: string`

        - `user_id: string`

      - `UnauthenticatedUserActor object`

        - `type: optional "unauthenticated_user_actor"`

          default: unauthenticated_user_actor

        - `ip_address: string`

        - `user_agent: string`

        - `unauthenticated_email_address: optional string or null`

          format: email

      - `AnthropicActor object`

        - `type: optional "anthropic_actor"`

          default: anthropic_actor

        - `email_address: optional string or null`

          format: email

      - `SystemActor object`

        Automated background processing performed by Anthropic systems, acting
        without a user or customer credential.

        - `type: optional "system_actor"`

          default: system_actor

        - `service: optional string or null`

          Name of the automated process that performed the action, when known.

      - `AgentActor object`

        An agent acting under its own identity rather than a user's.

        - `type: optional "agent_actor"`

          default: agent_actor

        - `agent_id: string`

          The agent's ID, such as "cagt_01HX...".

      - `AdminAPIKeyActor object`

        - `type: optional "admin_api_key_actor"`

          default: admin_api_key_actor

        - `admin_api_key_id: string`

        - `ip_address: string`

        - `user_agent: string`

      - `ServiceAccountActor object`

        - `type: optional "service_account_actor"`

          default: service_account_actor

        - `ip_address: string`

        - `service_account_id: string`

        - `user_agent: string`

      - `ScimDirectorySyncActor object`

        - `type: optional "scim_directory_sync_actor"`

          default: scim_directory_sync_actor

        - `directory_id: string`

        - `workos_event_id: string`

        - `idp_connection_type: optional string or null`

      - `FederatedIdentityActor object`

        A federated external workload authenticated via a verified OIDC token.

        Carries the verified issuer, subject, and audience claims from the
        presented JWT.

        - `type: optional "federated_identity_actor"`

          default: federated_identity_actor

        - `issuer: string`

        - `subject: string`

        - `audience: optional array of string`

        - `ip_address: optional string or null`

        - `user_agent: optional string or null`

      - `FederatedActor object`

        An external identity asserted by a trusted provider — a cloud-provider
        gateway or a customer-registered federation issuer — acting without an
        Anthropic-provisioned account or service account.

        - `type: optional "federated_actor"`

          default: federated_actor

        - `provider: Aws or Azure or Gcp or Oidc`

          - `Aws object`

            Asserting party: the AWS account the organization is bound to.

            - `type: optional "aws"`

              default: aws

            - `account_id: string`

            - `signed_principal: string`

              The AWS-signed ARN of the IAM principal that requested the token.

          - `Azure object`

            Asserting party: the Azure subscription the organization is bound to.

            - `type: optional "azure"`

              default: azure

            - `subscription_id: string`

          - `Gcp object`

            Asserting party: the GCP project the organization is bound to.

            - `type: optional "gcp"`

              default: gcp

            - `project_number: string`

          - `Oidc object`

            Asserting party: a customer-registered OIDC federation issuer.

            - `type: optional "oidc"`

              default: oidc

            - `issuer: optional string or null`

              The federation issuer's URL. Null when the presented credential failed verification.

        - `ip_address: optional string or null`

        - `subject: optional string or null`

          The provider's verified identifier for the caller; its form depends on the provider.

        - `user_agent: optional string or null`

      - `AttestedDeviceActor object`

        An attested mobile device authenticated via Apple App Attest.

        - `type: optional "attested_device_actor"`

          default: attested_device_actor

        - `external_client_id: string`

        - `kid_hash: string`

        - `ip_address: optional string or null`

        - `user_agent: optional string or null`

    - `vault_id: string`

      The vault that was archived, e.g. "vlt_01HX...".

    - `id: optional string`

      Unique identifier for the activity e.g. 'activity_abcd1234'

    - `created_at: optional string`

      When this activity occurred.

      format: date-time

    - `organization_id: optional string or null`

      Organization ID this activity is associated with

    - `organization_uuid: optional string or null`

      Organization UUID where the activity occurred. Null when the activity is not tied to an organization (for example, login and logout events or calls to the Compliance API).

    - `workspace_id: optional string or null`

      Tagged ID of the workspace the vault belongs to, e.g. "wrkspc_01HX...".

  - `PlatformVaultCreated object`

    A vault was created on the API platform. Vaults are workspace-scoped containers that store credentials that agents use to access external tools.

    - `type: optional "platform_vault_created"`

      default: platform_vault_created

    - `actor: APIActor or UserActor or UnauthenticatedUserActor or 9 more`

      - `APIActor object`

        - `type: optional "api_actor"`

          default: api_actor

        - `api_key_id: string`

        - `ip_address: string`

        - `user_agent: string`

      - `UserActor object`

        - `type: optional "user_actor"`

          default: user_actor

        - `email_address: string`

          format: email

        - `ip_address: string`

        - `user_agent: string`

        - `user_id: string`

      - `UnauthenticatedUserActor object`

        - `type: optional "unauthenticated_user_actor"`

          default: unauthenticated_user_actor

        - `ip_address: string`

        - `user_agent: string`

        - `unauthenticated_email_address: optional string or null`

          format: email

      - `AnthropicActor object`

        - `type: optional "anthropic_actor"`

          default: anthropic_actor

        - `email_address: optional string or null`

          format: email

      - `SystemActor object`

        Automated background processing performed by Anthropic systems, acting
        without a user or customer credential.

        - `type: optional "system_actor"`

          default: system_actor

        - `service: optional string or null`

          Name of the automated process that performed the action, when known.

      - `AgentActor object`

        An agent acting under its own identity rather than a user's.

        - `type: optional "agent_actor"`

          default: agent_actor

        - `agent_id: string`

          The agent's ID, such as "cagt_01HX...".

      - `AdminAPIKeyActor object`

        - `type: optional "admin_api_key_actor"`

          default: admin_api_key_actor

        - `admin_api_key_id: string`

        - `ip_address: string`

        - `user_agent: string`

      - `ServiceAccountActor object`

        - `type: optional "service_account_actor"`

          default: service_account_actor

        - `ip_address: string`

        - `service_account_id: string`

        - `user_agent: string`

      - `ScimDirectorySyncActor object`

        - `type: optional "scim_directory_sync_actor"`

          default: scim_directory_sync_actor

        - `directory_id: string`

        - `workos_event_id: string`

        - `idp_connection_type: optional string or null`

      - `FederatedIdentityActor object`

        A federated external workload authenticated via a verified OIDC token.

        Carries the verified issuer, subject, and audience claims from the
        presented JWT.

        - `type: optional "federated_identity_actor"`

          default: federated_identity_actor

        - `issuer: string`

        - `subject: string`

        - `audience: optional array of string`

        - `ip_address: optional string or null`

        - `user_agent: optional string or null`

      - `FederatedActor object`

        An external identity asserted by a trusted provider — a cloud-provider
        gateway or a customer-registered federation issuer — acting without an
        Anthropic-provisioned account or service account.

        - `type: optional "federated_actor"`

          default: federated_actor

        - `provider: Aws or Azure or Gcp or Oidc`

          - `Aws object`

            Asserting party: the AWS account the organization is bound to.

            - `type: optional "aws"`

              default: aws

            - `account_id: string`

            - `signed_principal: string`

              The AWS-signed ARN of the IAM principal that requested the token.

          - `Azure object`

            Asserting party: the Azure subscription the organization is bound to.

            - `type: optional "azure"`

              default: azure

            - `subscription_id: string`

          - `Gcp object`

            Asserting party: the GCP project the organization is bound to.

            - `type: optional "gcp"`

              default: gcp

            - `project_number: string`

          - `Oidc object`

            Asserting party: a customer-registered OIDC federation issuer.

            - `type: optional "oidc"`

              default: oidc

            - `issuer: optional string or null`

              The federation issuer's URL. Null when the presented credential failed verification.

        - `ip_address: optional string or null`

        - `subject: optional string or null`

          The provider's verified identifier for the caller; its form depends on the provider.

        - `user_agent: optional string or null`

      - `AttestedDeviceActor object`

        An attested mobile device authenticated via Apple App Attest.

        - `type: optional "attested_device_actor"`

          default: attested_device_actor

        - `external_client_id: string`

        - `kid_hash: string`

        - `ip_address: optional string or null`

        - `user_agent: optional string or null`

    - `vault_id: string`

      The vault that was created, e.g. "vlt_01HX...".

    - `id: optional string`

      Unique identifier for the activity e.g. 'activity_abcd1234'

    - `created_at: optional string`

      When this activity occurred.

      format: date-time

    - `organization_id: optional string or null`

      Organization ID this activity is associated with

    - `organization_uuid: optional string or null`

      Organization UUID where the activity occurred. Null when the activity is not tied to an organization (for example, login and logout events or calls to the Compliance API).

    - `workspace_id: optional string or null`

      Tagged ID of the workspace the vault belongs to, e.g. "wrkspc_01HX...".

  - `PlatformVaultCredentialArchived object`

    A vault credential was archived on the API platform.

    - `type: optional "platform_vault_credential_archived"`

      default: platform_vault_credential_archived

    - `actor: APIActor or UserActor or UnauthenticatedUserActor or 9 more`

      - `APIActor object`

        - `type: optional "api_actor"`

          default: api_actor

        - `api_key_id: string`

        - `ip_address: string`

        - `user_agent: string`

      - `UserActor object`

        - `type: optional "user_actor"`

          default: user_actor

        - `email_address: string`

          format: email

        - `ip_address: string`

        - `user_agent: string`

        - `user_id: string`

      - `UnauthenticatedUserActor object`

        - `type: optional "unauthenticated_user_actor"`

          default: unauthenticated_user_actor

        - `ip_address: string`

        - `user_agent: string`

        - `unauthenticated_email_address: optional string or null`

          format: email

      - `AnthropicActor object`

        - `type: optional "anthropic_actor"`

          default: anthropic_actor

        - `email_address: optional string or null`

          format: email

      - `SystemActor object`

        Automated background processing performed by Anthropic systems, acting
        without a user or customer credential.

        - `type: optional "system_actor"`

          default: system_actor

        - `service: optional string or null`

          Name of the automated process that performed the action, when known.

      - `AgentActor object`

        An agent acting under its own identity rather than a user's.

        - `type: optional "agent_actor"`

          default: agent_actor

        - `agent_id: string`

          The agent's ID, such as "cagt_01HX...".

      - `AdminAPIKeyActor object`

        - `type: optional "admin_api_key_actor"`

          default: admin_api_key_actor

        - `admin_api_key_id: string`

        - `ip_address: string`

        - `user_agent: string`

      - `ServiceAccountActor object`

        - `type: optional "service_account_actor"`

          default: service_account_actor

        - `ip_address: string`

        - `service_account_id: string`

        - `user_agent: string`

      - `ScimDirectorySyncActor object`

        - `type: optional "scim_directory_sync_actor"`

          default: scim_directory_sync_actor

        - `directory_id: string`

        - `workos_event_id: string`

        - `idp_connection_type: optional string or null`

      - `FederatedIdentityActor object`

        A federated external workload authenticated via a verified OIDC token.

        Carries the verified issuer, subject, and audience claims from the
        presented JWT.

        - `type: optional "federated_identity_actor"`

          default: federated_identity_actor

        - `issuer: string`

        - `subject: string`

        - `audience: optional array of string`

        - `ip_address: optional string or null`

        - `user_agent: optional string or null`

      - `FederatedActor object`

        An external identity asserted by a trusted provider — a cloud-provider
        gateway or a customer-registered federation issuer — acting without an
        Anthropic-provisioned account or service account.

        - `type: optional "federated_actor"`

          default: federated_actor

        - `provider: Aws or Azure or Gcp or Oidc`

          - `Aws object`

            Asserting party: the AWS account the organization is bound to.

            - `type: optional "aws"`

              default: aws

            - `account_id: string`

            - `signed_principal: string`

              The AWS-signed ARN of the IAM principal that requested the token.

          - `Azure object`

            Asserting party: the Azure subscription the organization is bound to.

            - `type: optional "azure"`

              default: azure

            - `subscription_id: string`

          - `Gcp object`

            Asserting party: the GCP project the organization is bound to.

            - `type: optional "gcp"`

              default: gcp

            - `project_number: string`

          - `Oidc object`

            Asserting party: a customer-registered OIDC federation issuer.

            - `type: optional "oidc"`

              default: oidc

            - `issuer: optional string or null`

              The federation issuer's URL. Null when the presented credential failed verification.

        - `ip_address: optional string or null`

        - `subject: optional string or null`

          The provider's verified identifier for the caller; its form depends on the provider.

        - `user_agent: optional string or null`

      - `AttestedDeviceActor object`

        An attested mobile device authenticated via Apple App Attest.

        - `type: optional "attested_device_actor"`

          default: attested_device_actor

        - `external_client_id: string`

        - `kid_hash: string`

        - `ip_address: optional string or null`

        - `user_agent: optional string or null`

    - `credential_id: string`

      The credential that was archived, e.g. "vcrd_01HX...".

    - `vault_id: string`

      The vault the credential belongs to, e.g. "vlt_01HX...".

    - `id: optional string`

      Unique identifier for the activity e.g. 'activity_abcd1234'

    - `created_at: optional string`

      When this activity occurred.

      format: date-time

    - `organization_id: optional string or null`

      Organization ID this activity is associated with

    - `organization_uuid: optional string or null`

      Organization UUID where the activity occurred. Null when the activity is not tied to an organization (for example, login and logout events or calls to the Compliance API).

    - `workspace_id: optional string or null`

      Tagged ID of the workspace the vault belongs to, e.g. "wrkspc_01HX...".

  - `PlatformVaultCredentialCreated object`

    A credential was added to a vault on the API platform.

    - `type: optional "platform_vault_credential_created"`

      default: platform_vault_credential_created

    - `actor: APIActor or UserActor or UnauthenticatedUserActor or 9 more`

      - `APIActor object`

        - `type: optional "api_actor"`

          default: api_actor

        - `api_key_id: string`

        - `ip_address: string`

        - `user_agent: string`

      - `UserActor object`

        - `type: optional "user_actor"`

          default: user_actor

        - `email_address: string`

          format: email

        - `ip_address: string`

        - `user_agent: string`

        - `user_id: string`

      - `UnauthenticatedUserActor object`

        - `type: optional "unauthenticated_user_actor"`

          default: unauthenticated_user_actor

        - `ip_address: string`

        - `user_agent: string`

        - `unauthenticated_email_address: optional string or null`

          format: email

      - `AnthropicActor object`

        - `type: optional "anthropic_actor"`

          default: anthropic_actor

        - `email_address: optional string or null`

          format: email

      - `SystemActor object`

        Automated background processing performed by Anthropic systems, acting
        without a user or customer credential.

        - `type: optional "system_actor"`

          default: system_actor

        - `service: optional string or null`

          Name of the automated process that performed the action, when known.

      - `AgentActor object`

        An agent acting under its own identity rather than a user's.

        - `type: optional "agent_actor"`

          default: agent_actor

        - `agent_id: string`

          The agent's ID, such as "cagt_01HX...".

      - `AdminAPIKeyActor object`

        - `type: optional "admin_api_key_actor"`

          default: admin_api_key_actor

        - `admin_api_key_id: string`

        - `ip_address: string`

        - `user_agent: string`

      - `ServiceAccountActor object`

        - `type: optional "service_account_actor"`

          default: service_account_actor

        - `ip_address: string`

        - `service_account_id: string`

        - `user_agent: string`

      - `ScimDirectorySyncActor object`

        - `type: optional "scim_directory_sync_actor"`

          default: scim_directory_sync_actor

        - `directory_id: string`

        - `workos_event_id: string`

        - `idp_connection_type: optional string or null`

      - `FederatedIdentityActor object`

        A federated external workload authenticated via a verified OIDC token.

        Carries the verified issuer, subject, and audience claims from the
        presented JWT.

        - `type: optional "federated_identity_actor"`

          default: federated_identity_actor

        - `issuer: string`

        - `subject: string`

        - `audience: optional array of string`

        - `ip_address: optional string or null`

        - `user_agent: optional string or null`

      - `FederatedActor object`

        An external identity asserted by a trusted provider — a cloud-provider
        gateway or a customer-registered federation issuer — acting without an
        Anthropic-provisioned account or service account.

        - `type: optional "federated_actor"`

          default: federated_actor

        - `provider: Aws or Azure or Gcp or Oidc`

          - `Aws object`

            Asserting party: the AWS account the organization is bound to.

            - `type: optional "aws"`

              default: aws

            - `account_id: string`

            - `signed_principal: string`

              The AWS-signed ARN of the IAM principal that requested the token.

          - `Azure object`

            Asserting party: the Azure subscription the organization is bound to.

            - `type: optional "azure"`

              default: azure

            - `subscription_id: string`

          - `Gcp object`

            Asserting party: the GCP project the organization is bound to.

            - `type: optional "gcp"`

              default: gcp

            - `project_number: string`

          - `Oidc object`

            Asserting party: a customer-registered OIDC federation issuer.

            - `type: optional "oidc"`

              default: oidc

            - `issuer: optional string or null`

              The federation issuer's URL. Null when the presented credential failed verification.

        - `ip_address: optional string or null`

        - `subject: optional string or null`

          The provider's verified identifier for the caller; its form depends on the provider.

        - `user_agent: optional string or null`

      - `AttestedDeviceActor object`

        An attested mobile device authenticated via Apple App Attest.

        - `type: optional "attested_device_actor"`

          default: attested_device_actor

        - `external_client_id: string`

        - `kid_hash: string`

        - `ip_address: optional string or null`

        - `user_agent: optional string or null`

    - `credential_id: string`

      The credential that was created, e.g. "vcrd_01HX...".

    - `vault_id: string`

      The vault the credential belongs to, e.g. "vlt_01HX...".

    - `id: optional string`

      Unique identifier for the activity e.g. 'activity_abcd1234'

    - `created_at: optional string`

      When this activity occurred.

      format: date-time

    - `organization_id: optional string or null`

      Organization ID this activity is associated with

    - `organization_uuid: optional string or null`

      Organization UUID where the activity occurred. Null when the activity is not tied to an organization (for example, login and logout events or calls to the Compliance API).

    - `workspace_id: optional string or null`

      Tagged ID of the workspace the vault belongs to, e.g. "wrkspc_01HX...".

  - `PlatformVaultCredentialDeleted object`

    A vault credential was permanently deleted on the API platform.

    - `type: optional "platform_vault_credential_deleted"`

      default: platform_vault_credential_deleted

    - `actor: APIActor or UserActor or UnauthenticatedUserActor or 9 more`

      - `APIActor object`

        - `type: optional "api_actor"`

          default: api_actor

        - `api_key_id: string`

        - `ip_address: string`

        - `user_agent: string`

      - `UserActor object`

        - `type: optional "user_actor"`

          default: user_actor

        - `email_address: string`

          format: email

        - `ip_address: string`

        - `user_agent: string`

        - `user_id: string`

      - `UnauthenticatedUserActor object`

        - `type: optional "unauthenticated_user_actor"`

          default: unauthenticated_user_actor

        - `ip_address: string`

        - `user_agent: string`

        - `unauthenticated_email_address: optional string or null`

          format: email

      - `AnthropicActor object`

        - `type: optional "anthropic_actor"`

          default: anthropic_actor

        - `email_address: optional string or null`

          format: email

      - `SystemActor object`

        Automated background processing performed by Anthropic systems, acting
        without a user or customer credential.

        - `type: optional "system_actor"`

          default: system_actor

        - `service: optional string or null`

          Name of the automated process that performed the action, when known.

      - `AgentActor object`

        An agent acting under its own identity rather than a user's.

        - `type: optional "agent_actor"`

          default: agent_actor

        - `agent_id: string`

          The agent's ID, such as "cagt_01HX...".

      - `AdminAPIKeyActor object`

        - `type: optional "admin_api_key_actor"`

          default: admin_api_key_actor

        - `admin_api_key_id: string`

        - `ip_address: string`

        - `user_agent: string`

      - `ServiceAccountActor object`

        - `type: optional "service_account_actor"`

          default: service_account_actor

        - `ip_address: string`

        - `service_account_id: string`

        - `user_agent: string`

      - `ScimDirectorySyncActor object`

        - `type: optional "scim_directory_sync_actor"`

          default: scim_directory_sync_actor

        - `directory_id: string`

        - `workos_event_id: string`

        - `idp_connection_type: optional string or null`

      - `FederatedIdentityActor object`

        A federated external workload authenticated via a verified OIDC token.

        Carries the verified issuer, subject, and audience claims from the
        presented JWT.

        - `type: optional "federated_identity_actor"`

          default: federated_identity_actor

        - `issuer: string`

        - `subject: string`

        - `audience: optional array of string`

        - `ip_address: optional string or null`

        - `user_agent: optional string or null`

      - `FederatedActor object`

        An external identity asserted by a trusted provider — a cloud-provider
        gateway or a customer-registered federation issuer — acting without an
        Anthropic-provisioned account or service account.

        - `type: optional "federated_actor"`

          default: federated_actor

        - `provider: Aws or Azure or Gcp or Oidc`

          - `Aws object`

            Asserting party: the AWS account the organization is bound to.

            - `type: optional "aws"`

              default: aws

            - `account_id: string`

            - `signed_principal: string`

              The AWS-signed ARN of the IAM principal that requested the token.

          - `Azure object`

            Asserting party: the Azure subscription the organization is bound to.

            - `type: optional "azure"`

              default: azure

            - `subscription_id: string`

          - `Gcp object`

            Asserting party: the GCP project the organization is bound to.

            - `type: optional "gcp"`

              default: gcp

            - `project_number: string`

          - `Oidc object`

            Asserting party: a customer-registered OIDC federation issuer.

            - `type: optional "oidc"`

              default: oidc

            - `issuer: optional string or null`

              The federation issuer's URL. Null when the presented credential failed verification.

        - `ip_address: optional string or null`

        - `subject: optional string or null`

          The provider's verified identifier for the caller; its form depends on the provider.

        - `user_agent: optional string or null`

      - `AttestedDeviceActor object`

        An attested mobile device authenticated via Apple App Attest.

        - `type: optional "attested_device_actor"`

          default: attested_device_actor

        - `external_client_id: string`

        - `kid_hash: string`

        - `ip_address: optional string or null`

        - `user_agent: optional string or null`

    - `credential_id: string`

      The credential that was deleted, e.g. "vcrd_01HX...".

    - `vault_id: string`

      The vault the credential belonged to, e.g. "vlt_01HX...".

    - `id: optional string`

      Unique identifier for the activity e.g. 'activity_abcd1234'

    - `created_at: optional string`

      When this activity occurred.

      format: date-time

    - `organization_id: optional string or null`

      Organization ID this activity is associated with

    - `organization_uuid: optional string or null`

      Organization UUID where the activity occurred. Null when the activity is not tied to an organization (for example, login and logout events or calls to the Compliance API).

    - `workspace_id: optional string or null`

      Tagged ID of the workspace the vault belongs to, e.g. "wrkspc_01HX...".

  - `PlatformVaultCredentialUpdated object`

    A vault credential's settings were updated on the API platform.

    - `type: optional "platform_vault_credential_updated"`

      default: platform_vault_credential_updated

    - `actor: APIActor or UserActor or UnauthenticatedUserActor or 9 more`

      - `APIActor object`

        - `type: optional "api_actor"`

          default: api_actor

        - `api_key_id: string`

        - `ip_address: string`

        - `user_agent: string`

      - `UserActor object`

        - `type: optional "user_actor"`

          default: user_actor

        - `email_address: string`

          format: email

        - `ip_address: string`

        - `user_agent: string`

        - `user_id: string`

      - `UnauthenticatedUserActor object`

        - `type: optional "unauthenticated_user_actor"`

          default: unauthenticated_user_actor

        - `ip_address: string`

        - `user_agent: string`

        - `unauthenticated_email_address: optional string or null`

          format: email

      - `AnthropicActor object`

        - `type: optional "anthropic_actor"`

          default: anthropic_actor

        - `email_address: optional string or null`

          format: email

      - `SystemActor object`

        Automated background processing performed by Anthropic systems, acting
        without a user or customer credential.

        - `type: optional "system_actor"`

          default: system_actor

        - `service: optional string or null`

          Name of the automated process that performed the action, when known.

      - `AgentActor object`

        An agent acting under its own identity rather than a user's.

        - `type: optional "agent_actor"`

          default: agent_actor

        - `agent_id: string`

          The agent's ID, such as "cagt_01HX...".

      - `AdminAPIKeyActor object`

        - `type: optional "admin_api_key_actor"`

          default: admin_api_key_actor

        - `admin_api_key_id: string`

        - `ip_address: string`

        - `user_agent: string`

      - `ServiceAccountActor object`

        - `type: optional "service_account_actor"`

          default: service_account_actor

        - `ip_address: string`

        - `service_account_id: string`

        - `user_agent: string`

      - `ScimDirectorySyncActor object`

        - `type: optional "scim_directory_sync_actor"`

          default: scim_directory_sync_actor

        - `directory_id: string`

        - `workos_event_id: string`

        - `idp_connection_type: optional string or null`

      - `FederatedIdentityActor object`

        A federated external workload authenticated via a verified OIDC token.

        Carries the verified issuer, subject, and audience claims from the
        presented JWT.

        - `type: optional "federated_identity_actor"`

          default: federated_identity_actor

        - `issuer: string`

        - `subject: string`

        - `audience: optional array of string`

        - `ip_address: optional string or null`

        - `user_agent: optional string or null`

      - `FederatedActor object`

        An external identity asserted by a trusted provider — a cloud-provider
        gateway or a customer-registered federation issuer — acting without an
        Anthropic-provisioned account or service account.

        - `type: optional "federated_actor"`

          default: federated_actor

        - `provider: Aws or Azure or Gcp or Oidc`

          - `Aws object`

            Asserting party: the AWS account the organization is bound to.

            - `type: optional "aws"`

              default: aws

            - `account_id: string`

            - `signed_principal: string`

              The AWS-signed ARN of the IAM principal that requested the token.

          - `Azure object`

            Asserting party: the Azure subscription the organization is bound to.

            - `type: optional "azure"`

              default: azure

            - `subscription_id: string`

          - `Gcp object`

            Asserting party: the GCP project the organization is bound to.

            - `type: optional "gcp"`

              default: gcp

            - `project_number: string`

          - `Oidc object`

            Asserting party: a customer-registered OIDC federation issuer.

            - `type: optional "oidc"`

              default: oidc

            - `issuer: optional string or null`

              The federation issuer's URL. Null when the presented credential failed verification.

        - `ip_address: optional string or null`

        - `subject: optional string or null`

          The provider's verified identifier for the caller; its form depends on the provider.

        - `user_agent: optional string or null`

      - `AttestedDeviceActor object`

        An attested mobile device authenticated via Apple App Attest.

        - `type: optional "attested_device_actor"`

          default: attested_device_actor

        - `external_client_id: string`

        - `kid_hash: string`

        - `ip_address: optional string or null`

        - `user_agent: optional string or null`

    - `credential_id: string`

      The credential that was updated, e.g. "vcrd_01HX...".

    - `vault_id: string`

      The vault the credential belongs to, e.g. "vlt_01HX...".

    - `id: optional string`

      Unique identifier for the activity e.g. 'activity_abcd1234'

    - `created_at: optional string`

      When this activity occurred.

      format: date-time

    - `organization_id: optional string or null`

      Organization ID this activity is associated with

    - `organization_uuid: optional string or null`

      Organization UUID where the activity occurred. Null when the activity is not tied to an organization (for example, login and logout events or calls to the Compliance API).

    - `updated_fields: optional array of string`

      Names of the settings included in the update, e.g. "display_name", "metadata", "auth". Values are not recorded.

    - `workspace_id: optional string or null`

      Tagged ID of the workspace the vault belongs to, e.g. "wrkspc_01HX...".

  - `PlatformVaultDeleted object`

    A vault was permanently deleted on the API platform. Credentials stored in the vault were deleted with it.

    - `type: optional "platform_vault_deleted"`

      default: platform_vault_deleted

    - `actor: APIActor or UserActor or UnauthenticatedUserActor or 9 more`

      - `APIActor object`

        - `type: optional "api_actor"`

          default: api_actor

        - `api_key_id: string`

        - `ip_address: string`

        - `user_agent: string`

      - `UserActor object`

        - `type: optional "user_actor"`

          default: user_actor

        - `email_address: string`

          format: email

        - `ip_address: string`

        - `user_agent: string`

        - `user_id: string`

      - `UnauthenticatedUserActor object`

        - `type: optional "unauthenticated_user_actor"`

          default: unauthenticated_user_actor

        - `ip_address: string`

        - `user_agent: string`

        - `unauthenticated_email_address: optional string or null`

          format: email

      - `AnthropicActor object`

        - `type: optional "anthropic_actor"`

          default: anthropic_actor

        - `email_address: optional string or null`

          format: email

      - `SystemActor object`

        Automated background processing performed by Anthropic systems, acting
        without a user or customer credential.

        - `type: optional "system_actor"`

          default: system_actor

        - `service: optional string or null`

          Name of the automated process that performed the action, when known.

      - `AgentActor object`

        An agent acting under its own identity rather than a user's.

        - `type: optional "agent_actor"`

          default: agent_actor

        - `agent_id: string`

          The agent's ID, such as "cagt_01HX...".

      - `AdminAPIKeyActor object`

        - `type: optional "admin_api_key_actor"`

          default: admin_api_key_actor

        - `admin_api_key_id: string`

        - `ip_address: string`

        - `user_agent: string`

      - `ServiceAccountActor object`

        - `type: optional "service_account_actor"`

          default: service_account_actor

        - `ip_address: string`

        - `service_account_id: string`

        - `user_agent: string`

      - `ScimDirectorySyncActor object`

        - `type: optional "scim_directory_sync_actor"`

          default: scim_directory_sync_actor

        - `directory_id: string`

        - `workos_event_id: string`

        - `idp_connection_type: optional string or null`

      - `FederatedIdentityActor object`

        A federated external workload authenticated via a verified OIDC token.

        Carries the verified issuer, subject, and audience claims from the
        presented JWT.

        - `type: optional "federated_identity_actor"`

          default: federated_identity_actor

        - `issuer: string`

        - `subject: string`

        - `audience: optional array of string`

        - `ip_address: optional string or null`

        - `user_agent: optional string or null`

      - `FederatedActor object`

        An external identity asserted by a trusted provider — a cloud-provider
        gateway or a customer-registered federation issuer — acting without an
        Anthropic-provisioned account or service account.

        - `type: optional "federated_actor"`

          default: federated_actor

        - `provider: Aws or Azure or Gcp or Oidc`

          - `Aws object`

            Asserting party: the AWS account the organization is bound to.

            - `type: optional "aws"`

              default: aws

            - `account_id: string`

            - `signed_principal: string`

              The AWS-signed ARN of the IAM principal that requested the token.

          - `Azure object`

            Asserting party: the Azure subscription the organization is bound to.

            - `type: optional "azure"`

              default: azure

            - `subscription_id: string`

          - `Gcp object`

            Asserting party: the GCP project the organization is bound to.

            - `type: optional "gcp"`

              default: gcp

            - `project_number: string`

          - `Oidc object`

            Asserting party: a customer-registered OIDC federation issuer.

            - `type: optional "oidc"`

              default: oidc

            - `issuer: optional string or null`

              The federation issuer's URL. Null when the presented credential failed verification.

        - `ip_address: optional string or null`

        - `subject: optional string or null`

          The provider's verified identifier for the caller; its form depends on the provider.

        - `user_agent: optional string or null`

      - `AttestedDeviceActor object`

        An attested mobile device authenticated via Apple App Attest.

        - `type: optional "attested_device_actor"`

          default: attested_device_actor

        - `external_client_id: string`

        - `kid_hash: string`

        - `ip_address: optional string or null`

        - `user_agent: optional string or null`

    - `vault_id: string`

      The vault that was deleted, e.g. "vlt_01HX...".

    - `id: optional string`

      Unique identifier for the activity e.g. 'activity_abcd1234'

    - `created_at: optional string`

      When this activity occurred.

      format: date-time

    - `organization_id: optional string or null`

      Organization ID this activity is associated with

    - `organization_uuid: optional string or null`

      Organization UUID where the activity occurred. Null when the activity is not tied to an organization (for example, login and logout events or calls to the Compliance API).

    - `workspace_id: optional string or null`

      Tagged ID of the workspace the vault belongs to, e.g. "wrkspc_01HX...".

  - `PlatformVaultUpdated object`

    A vault's settings were updated on the API platform.

    - `type: optional "platform_vault_updated"`

      default: platform_vault_updated

    - `actor: APIActor or UserActor or UnauthenticatedUserActor or 9 more`

      - `APIActor object`

        - `type: optional "api_actor"`

          default: api_actor

        - `api_key_id: string`

        - `ip_address: string`

        - `user_agent: string`

      - `UserActor object`

        - `type: optional "user_actor"`

          default: user_actor

        - `email_address: string`

          format: email

        - `ip_address: string`

        - `user_agent: string`

        - `user_id: string`

      - `UnauthenticatedUserActor object`

        - `type: optional "unauthenticated_user_actor"`

          default: unauthenticated_user_actor

        - `ip_address: string`

        - `user_agent: string`

        - `unauthenticated_email_address: optional string or null`

          format: email

      - `AnthropicActor object`

        - `type: optional "anthropic_actor"`

          default: anthropic_actor

        - `email_address: optional string or null`

          format: email

      - `SystemActor object`

        Automated background processing performed by Anthropic systems, acting
        without a user or customer credential.

        - `type: optional "system_actor"`

          default: system_actor

        - `service: optional string or null`

          Name of the automated process that performed the action, when known.

      - `AgentActor object`

        An agent acting under its own identity rather than a user's.

        - `type: optional "agent_actor"`

          default: agent_actor

        - `agent_id: string`

          The agent's ID, such as "cagt_01HX...".

      - `AdminAPIKeyActor object`

        - `type: optional "admin_api_key_actor"`

          default: admin_api_key_actor

        - `admin_api_key_id: string`

        - `ip_address: string`

        - `user_agent: string`

      - `ServiceAccountActor object`

        - `type: optional "service_account_actor"`

          default: service_account_actor

        - `ip_address: string`

        - `service_account_id: string`

        - `user_agent: string`

      - `ScimDirectorySyncActor object`

        - `type: optional "scim_directory_sync_actor"`

          default: scim_directory_sync_actor

        - `directory_id: string`

        - `workos_event_id: string`

        - `idp_connection_type: optional string or null`

      - `FederatedIdentityActor object`

        A federated external workload authenticated via a verified OIDC token.

        Carries the verified issuer, subject, and audience claims from the
        presented JWT.

        - `type: optional "federated_identity_actor"`

          default: federated_identity_actor

        - `issuer: string`

        - `subject: string`

        - `audience: optional array of string`

        - `ip_address: optional string or null`

        - `user_agent: optional string or null`

      - `FederatedActor object`

        An external identity asserted by a trusted provider — a cloud-provider
        gateway or a customer-registered federation issuer — acting without an
        Anthropic-provisioned account or service account.

        - `type: optional "federated_actor"`

          default: federated_actor

        - `provider: Aws or Azure or Gcp or Oidc`

          - `Aws object`

            Asserting party: the AWS account the organization is bound to.

            - `type: optional "aws"`

              default: aws

            - `account_id: string`

            - `signed_principal: string`

              The AWS-signed ARN of the IAM principal that requested the token.

          - `Azure object`

            Asserting party: the Azure subscription the organization is bound to.

            - `type: optional "azure"`

              default: azure

            - `subscription_id: string`

          - `Gcp object`

            Asserting party: the GCP project the organization is bound to.

            - `type: optional "gcp"`

              default: gcp

            - `project_number: string`

          - `Oidc object`

            Asserting party: a customer-registered OIDC federation issuer.

            - `type: optional "oidc"`

              default: oidc

            - `issuer: optional string or null`

              The federation issuer's URL. Null when the presented credential failed verification.

        - `ip_address: optional string or null`

        - `subject: optional string or null`

          The provider's verified identifier for the caller; its form depends on the provider.

        - `user_agent: optional string or null`

      - `AttestedDeviceActor object`

        An attested mobile device authenticated via Apple App Attest.

        - `type: optional "attested_device_actor"`

          default: attested_device_actor

        - `external_client_id: string`

        - `kid_hash: string`

        - `ip_address: optional string or null`

        - `user_agent: optional string or null`

    - `vault_id: string`

      The vault that was updated, e.g. "vlt_01HX...".

    - `id: optional string`

      Unique identifier for the activity e.g. 'activity_abcd1234'

    - `created_at: optional string`

      When this activity occurred.

      format: date-time

    - `organization_id: optional string or null`

      Organization ID this activity is associated with

    - `organization_uuid: optional string or null`

      Organization UUID where the activity occurred. Null when the activity is not tied to an organization (for example, login and logout events or calls to the Compliance API).

    - `updated_fields: optional array of string`

      Names of the settings included in the update, e.g. "display_name", "metadata". Values are not recorded.

    - `workspace_id: optional string or null`

      Tagged ID of the workspace the vault belongs to, e.g. "wrkspc_01HX...".

  - `PlatformWebhookEndpointCreated object`

    A webhook endpoint was created.

    - `type: optional "platform_webhook_endpoint_created"`

      default: platform_webhook_endpoint_created

    - `actor: APIActor or UserActor or UnauthenticatedUserActor or 9 more`

      - `APIActor object`

        - `type: optional "api_actor"`

          default: api_actor

        - `api_key_id: string`

        - `ip_address: string`

        - `user_agent: string`

      - `UserActor object`

        - `type: optional "user_actor"`

          default: user_actor

        - `email_address: string`

          format: email

        - `ip_address: string`

        - `user_agent: string`

        - `user_id: string`

      - `UnauthenticatedUserActor object`

        - `type: optional "unauthenticated_user_actor"`

          default: unauthenticated_user_actor

        - `ip_address: string`

        - `user_agent: string`

        - `unauthenticated_email_address: optional string or null`

          format: email

      - `AnthropicActor object`

        - `type: optional "anthropic_actor"`

          default: anthropic_actor

        - `email_address: optional string or null`

          format: email

      - `SystemActor object`

        Automated background processing performed by Anthropic systems, acting
        without a user or customer credential.

        - `type: optional "system_actor"`

          default: system_actor

        - `service: optional string or null`

          Name of the automated process that performed the action, when known.

      - `AgentActor object`

        An agent acting under its own identity rather than a user's.

        - `type: optional "agent_actor"`

          default: agent_actor

        - `agent_id: string`

          The agent's ID, such as "cagt_01HX...".

      - `AdminAPIKeyActor object`

        - `type: optional "admin_api_key_actor"`

          default: admin_api_key_actor

        - `admin_api_key_id: string`

        - `ip_address: string`

        - `user_agent: string`

      - `ServiceAccountActor object`

        - `type: optional "service_account_actor"`

          default: service_account_actor

        - `ip_address: string`

        - `service_account_id: string`

        - `user_agent: string`

      - `ScimDirectorySyncActor object`

        - `type: optional "scim_directory_sync_actor"`

          default: scim_directory_sync_actor

        - `directory_id: string`

        - `workos_event_id: string`

        - `idp_connection_type: optional string or null`

      - `FederatedIdentityActor object`

        A federated external workload authenticated via a verified OIDC token.

        Carries the verified issuer, subject, and audience claims from the
        presented JWT.

        - `type: optional "federated_identity_actor"`

          default: federated_identity_actor

        - `issuer: string`

        - `subject: string`

        - `audience: optional array of string`

        - `ip_address: optional string or null`

        - `user_agent: optional string or null`

      - `FederatedActor object`

        An external identity asserted by a trusted provider — a cloud-provider
        gateway or a customer-registered federation issuer — acting without an
        Anthropic-provisioned account or service account.

        - `type: optional "federated_actor"`

          default: federated_actor

        - `provider: Aws or Azure or Gcp or Oidc`

          - `Aws object`

            Asserting party: the AWS account the organization is bound to.

            - `type: optional "aws"`

              default: aws

            - `account_id: string`

            - `signed_principal: string`

              The AWS-signed ARN of the IAM principal that requested the token.

          - `Azure object`

            Asserting party: the Azure subscription the organization is bound to.

            - `type: optional "azure"`

              default: azure

            - `subscription_id: string`

          - `Gcp object`

            Asserting party: the GCP project the organization is bound to.

            - `type: optional "gcp"`

              default: gcp

            - `project_number: string`

          - `Oidc object`

            Asserting party: a customer-registered OIDC federation issuer.

            - `type: optional "oidc"`

              default: oidc

            - `issuer: optional string or null`

              The federation issuer's URL. Null when the presented credential failed verification.

        - `ip_address: optional string or null`

        - `subject: optional string or null`

          The provider's verified identifier for the caller; its form depends on the provider.

        - `user_agent: optional string or null`

      - `AttestedDeviceActor object`

        An attested mobile device authenticated via Apple App Attest.

        - `type: optional "attested_device_actor"`

          default: attested_device_actor

        - `external_client_id: string`

        - `kid_hash: string`

        - `ip_address: optional string or null`

        - `user_agent: optional string or null`

    - `url: string`

      Always empty: the endpoint's destination URL is not recorded. Use `webhook_endpoint_id` to identify the endpoint.

    - `webhook_endpoint_id: string`

      Tagged webhook endpoint ID, e.g. "wep_01HX...".

    - `id: optional string`

      Unique identifier for the activity e.g. 'activity_abcd1234'

    - `created_at: optional string`

      When this activity occurred.

      format: date-time

    - `organization_id: optional string or null`

      Organization ID this activity is associated with

    - `organization_uuid: optional string or null`

      Organization UUID where the activity occurred. Null when the activity is not tied to an organization (for example, login and logout events or calls to the Compliance API).

    - `workspace_id: optional string or null`

      Tagged ID of the workspace the endpoint belongs to, e.g. "wrkspc_01HX...". Omitted when no workspace was recorded, as for an organization webhook endpoint, which belongs to the organization rather than a workspace.

  - `PlatformWebhookEndpointDeleted object`

    A webhook endpoint was deleted.

    - `type: optional "platform_webhook_endpoint_deleted"`

      default: platform_webhook_endpoint_deleted

    - `actor: APIActor or UserActor or UnauthenticatedUserActor or 9 more`

      - `APIActor object`

        - `type: optional "api_actor"`

          default: api_actor

        - `api_key_id: string`

        - `ip_address: string`

        - `user_agent: string`

      - `UserActor object`

        - `type: optional "user_actor"`

          default: user_actor

        - `email_address: string`

          format: email

        - `ip_address: string`

        - `user_agent: string`

        - `user_id: string`

      - `UnauthenticatedUserActor object`

        - `type: optional "unauthenticated_user_actor"`

          default: unauthenticated_user_actor

        - `ip_address: string`

        - `user_agent: string`

        - `unauthenticated_email_address: optional string or null`

          format: email

      - `AnthropicActor object`

        - `type: optional "anthropic_actor"`

          default: anthropic_actor

        - `email_address: optional string or null`

          format: email

      - `SystemActor object`

        Automated background processing performed by Anthropic systems, acting
        without a user or customer credential.

        - `type: optional "system_actor"`

          default: system_actor

        - `service: optional string or null`

          Name of the automated process that performed the action, when known.

      - `AgentActor object`

        An agent acting under its own identity rather than a user's.

        - `type: optional "agent_actor"`

          default: agent_actor

        - `agent_id: string`

          The agent's ID, such as "cagt_01HX...".

      - `AdminAPIKeyActor object`

        - `type: optional "admin_api_key_actor"`

          default: admin_api_key_actor

        - `admin_api_key_id: string`

        - `ip_address: string`

        - `user_agent: string`

      - `ServiceAccountActor object`

        - `type: optional "service_account_actor"`

          default: service_account_actor

        - `ip_address: string`

        - `service_account_id: string`

        - `user_agent: string`

      - `ScimDirectorySyncActor object`

        - `type: optional "scim_directory_sync_actor"`

          default: scim_directory_sync_actor

        - `directory_id: string`

        - `workos_event_id: string`

        - `idp_connection_type: optional string or null`

      - `FederatedIdentityActor object`

        A federated external workload authenticated via a verified OIDC token.

        Carries the verified issuer, subject, and audience claims from the
        presented JWT.

        - `type: optional "federated_identity_actor"`

          default: federated_identity_actor

        - `issuer: string`

        - `subject: string`

        - `audience: optional array of string`

        - `ip_address: optional string or null`

        - `user_agent: optional string or null`

      - `FederatedActor object`

        An external identity asserted by a trusted provider — a cloud-provider
        gateway or a customer-registered federation issuer — acting without an
        Anthropic-provisioned account or service account.

        - `type: optional "federated_actor"`

          default: federated_actor

        - `provider: Aws or Azure or Gcp or Oidc`

          - `Aws object`

            Asserting party: the AWS account the organization is bound to.

            - `type: optional "aws"`

              default: aws

            - `account_id: string`

            - `signed_principal: string`

              The AWS-signed ARN of the IAM principal that requested the token.

          - `Azure object`

            Asserting party: the Azure subscription the organization is bound to.

            - `type: optional "azure"`

              default: azure

            - `subscription_id: string`

          - `Gcp object`

            Asserting party: the GCP project the organization is bound to.

            - `type: optional "gcp"`

              default: gcp

            - `project_number: string`

          - `Oidc object`

            Asserting party: a customer-registered OIDC federation issuer.

            - `type: optional "oidc"`

              default: oidc

            - `issuer: optional string or null`

              The federation issuer's URL. Null when the presented credential failed verification.

        - `ip_address: optional string or null`

        - `subject: optional string or null`

          The provider's verified identifier for the caller; its form depends on the provider.

        - `user_agent: optional string or null`

      - `AttestedDeviceActor object`

        An attested mobile device authenticated via Apple App Attest.

        - `type: optional "attested_device_actor"`

          default: attested_device_actor

        - `external_client_id: string`

        - `kid_hash: string`

        - `ip_address: optional string or null`

        - `user_agent: optional string or null`

    - `webhook_endpoint_id: string`

      Tagged webhook endpoint ID, e.g. "wep_01HX...".

    - `id: optional string`

      Unique identifier for the activity e.g. 'activity_abcd1234'

    - `created_at: optional string`

      When this activity occurred.

      format: date-time

    - `organization_id: optional string or null`

      Organization ID this activity is associated with

    - `organization_uuid: optional string or null`

      Organization UUID where the activity occurred. Null when the activity is not tied to an organization (for example, login and logout events or calls to the Compliance API).

    - `workspace_id: optional string or null`

      Tagged ID of the workspace the endpoint belongs to, e.g. "wrkspc_01HX...". Omitted when no workspace was recorded, as for an organization webhook endpoint, which belongs to the organization rather than a workspace.

  - `PlatformWebhookEndpointSecretUpdated object`

    A webhook endpoint's signing secret was rotated. The previous secret was invalidated immediately.

    - `type: optional "platform_webhook_endpoint_secret_updated"`

      default: platform_webhook_endpoint_secret_updated

    - `actor: APIActor or UserActor or UnauthenticatedUserActor or 9 more`

      - `APIActor object`

        - `type: optional "api_actor"`

          default: api_actor

        - `api_key_id: string`

        - `ip_address: string`

        - `user_agent: string`

      - `UserActor object`

        - `type: optional "user_actor"`

          default: user_actor

        - `email_address: string`

          format: email

        - `ip_address: string`

        - `user_agent: string`

        - `user_id: string`

      - `UnauthenticatedUserActor object`

        - `type: optional "unauthenticated_user_actor"`

          default: unauthenticated_user_actor

        - `ip_address: string`

        - `user_agent: string`

        - `unauthenticated_email_address: optional string or null`

          format: email

      - `AnthropicActor object`

        - `type: optional "anthropic_actor"`

          default: anthropic_actor

        - `email_address: optional string or null`

          format: email

      - `SystemActor object`

        Automated background processing performed by Anthropic systems, acting
        without a user or customer credential.

        - `type: optional "system_actor"`

          default: system_actor

        - `service: optional string or null`

          Name of the automated process that performed the action, when known.

      - `AgentActor object`

        An agent acting under its own identity rather than a user's.

        - `type: optional "agent_actor"`

          default: agent_actor

        - `agent_id: string`

          The agent's ID, such as "cagt_01HX...".

      - `AdminAPIKeyActor object`

        - `type: optional "admin_api_key_actor"`

          default: admin_api_key_actor

        - `admin_api_key_id: string`

        - `ip_address: string`

        - `user_agent: string`

      - `ServiceAccountActor object`

        - `type: optional "service_account_actor"`

          default: service_account_actor

        - `ip_address: string`

        - `service_account_id: string`

        - `user_agent: string`

      - `ScimDirectorySyncActor object`

        - `type: optional "scim_directory_sync_actor"`

          default: scim_directory_sync_actor

        - `directory_id: string`

        - `workos_event_id: string`

        - `idp_connection_type: optional string or null`

      - `FederatedIdentityActor object`

        A federated external workload authenticated via a verified OIDC token.

        Carries the verified issuer, subject, and audience claims from the
        presented JWT.

        - `type: optional "federated_identity_actor"`

          default: federated_identity_actor

        - `issuer: string`

        - `subject: string`

        - `audience: optional array of string`

        - `ip_address: optional string or null`

        - `user_agent: optional string or null`

      - `FederatedActor object`

        An external identity asserted by a trusted provider — a cloud-provider
        gateway or a customer-registered federation issuer — acting without an
        Anthropic-provisioned account or service account.

        - `type: optional "federated_actor"`

          default: federated_actor

        - `provider: Aws or Azure or Gcp or Oidc`

          - `Aws object`

            Asserting party: the AWS account the organization is bound to.

            - `type: optional "aws"`

              default: aws

            - `account_id: string`

            - `signed_principal: string`

              The AWS-signed ARN of the IAM principal that requested the token.

          - `Azure object`

            Asserting party: the Azure subscription the organization is bound to.

            - `type: optional "azure"`

              default: azure

            - `subscription_id: string`

          - `Gcp object`

            Asserting party: the GCP project the organization is bound to.

            - `type: optional "gcp"`

              default: gcp

            - `project_number: string`

          - `Oidc object`

            Asserting party: a customer-registered OIDC federation issuer.

            - `type: optional "oidc"`

              default: oidc

            - `issuer: optional string or null`

              The federation issuer's URL. Null when the presented credential failed verification.

        - `ip_address: optional string or null`

        - `subject: optional string or null`

          The provider's verified identifier for the caller; its form depends on the provider.

        - `user_agent: optional string or null`

      - `AttestedDeviceActor object`

        An attested mobile device authenticated via Apple App Attest.

        - `type: optional "attested_device_actor"`

          default: attested_device_actor

        - `external_client_id: string`

        - `kid_hash: string`

        - `ip_address: optional string or null`

        - `user_agent: optional string or null`

    - `webhook_endpoint_id: string`

      Tagged webhook endpoint ID, e.g. "wep_01HX...".

    - `id: optional string`

      Unique identifier for the activity e.g. 'activity_abcd1234'

    - `created_at: optional string`

      When this activity occurred.

      format: date-time

    - `organization_id: optional string or null`

      Organization ID this activity is associated with

    - `organization_uuid: optional string or null`

      Organization UUID where the activity occurred. Null when the activity is not tied to an organization (for example, login and logout events or calls to the Compliance API).

    - `workspace_id: optional string or null`

      Tagged ID of the workspace the endpoint belongs to, e.g. "wrkspc_01HX...". Omitted when no workspace was recorded, as for an organization webhook endpoint, which belongs to the organization rather than a workspace.

  - `PlatformWebhookEndpointUpdated object`

    A webhook endpoint's configuration was updated.

    - `type: optional "platform_webhook_endpoint_updated"`

      default: platform_webhook_endpoint_updated

    - `actor: APIActor or UserActor or UnauthenticatedUserActor or 9 more`

      - `APIActor object`

        - `type: optional "api_actor"`

          default: api_actor

        - `api_key_id: string`

        - `ip_address: string`

        - `user_agent: string`

      - `UserActor object`

        - `type: optional "user_actor"`

          default: user_actor

        - `email_address: string`

          format: email

        - `ip_address: string`

        - `user_agent: string`

        - `user_id: string`

      - `UnauthenticatedUserActor object`

        - `type: optional "unauthenticated_user_actor"`

          default: unauthenticated_user_actor

        - `ip_address: string`

        - `user_agent: string`

        - `unauthenticated_email_address: optional string or null`

          format: email

      - `AnthropicActor object`

        - `type: optional "anthropic_actor"`

          default: anthropic_actor

        - `email_address: optional string or null`

          format: email

      - `SystemActor object`

        Automated background processing performed by Anthropic systems, acting
        without a user or customer credential.

        - `type: optional "system_actor"`

          default: system_actor

        - `service: optional string or null`

          Name of the automated process that performed the action, when known.

      - `AgentActor object`

        An agent acting under its own identity rather than a user's.

        - `type: optional "agent_actor"`

          default: agent_actor

        - `agent_id: string`

          The agent's ID, such as "cagt_01HX...".

      - `AdminAPIKeyActor object`

        - `type: optional "admin_api_key_actor"`

          default: admin_api_key_actor

        - `admin_api_key_id: string`

        - `ip_address: string`

        - `user_agent: string`

      - `ServiceAccountActor object`

        - `type: optional "service_account_actor"`

          default: service_account_actor

        - `ip_address: string`

        - `service_account_id: string`

        - `user_agent: string`

      - `ScimDirectorySyncActor object`

        - `type: optional "scim_directory_sync_actor"`

          default: scim_directory_sync_actor

        - `directory_id: string`

        - `workos_event_id: string`

        - `idp_connection_type: optional string or null`

      - `FederatedIdentityActor object`

        A federated external workload authenticated via a verified OIDC token.

        Carries the verified issuer, subject, and audience claims from the
        presented JWT.

        - `type: optional "federated_identity_actor"`

          default: federated_identity_actor

        - `issuer: string`

        - `subject: string`

        - `audience: optional array of string`

        - `ip_address: optional string or null`

        - `user_agent: optional string or null`

      - `FederatedActor object`

        An external identity asserted by a trusted provider — a cloud-provider
        gateway or a customer-registered federation issuer — acting without an
        Anthropic-provisioned account or service account.

        - `type: optional "federated_actor"`

          default: federated_actor

        - `provider: Aws or Azure or Gcp or Oidc`

          - `Aws object`

            Asserting party: the AWS account the organization is bound to.

            - `type: optional "aws"`

              default: aws

            - `account_id: string`

            - `signed_principal: string`

              The AWS-signed ARN of the IAM principal that requested the token.

          - `Azure object`

            Asserting party: the Azure subscription the organization is bound to.

            - `type: optional "azure"`

              default: azure

            - `subscription_id: string`

          - `Gcp object`

            Asserting party: the GCP project the organization is bound to.

            - `type: optional "gcp"`

              default: gcp

            - `project_number: string`

          - `Oidc object`

            Asserting party: a customer-registered OIDC federation issuer.

            - `type: optional "oidc"`

              default: oidc

            - `issuer: optional string or null`

              The federation issuer's URL. Null when the presented credential failed verification.

        - `ip_address: optional string or null`

        - `subject: optional string or null`

          The provider's verified identifier for the caller; its form depends on the provider.

        - `user_agent: optional string or null`

      - `AttestedDeviceActor object`

        An attested mobile device authenticated via Apple App Attest.

        - `type: optional "attested_device_actor"`

          default: attested_device_actor

        - `external_client_id: string`

        - `kid_hash: string`

        - `ip_address: optional string or null`

        - `user_agent: optional string or null`

    - `webhook_endpoint_id: string`

      Tagged webhook endpoint ID, e.g. "wep_01HX...".

    - `id: optional string`

      Unique identifier for the activity e.g. 'activity_abcd1234'

    - `created_at: optional string`

      When this activity occurred.

      format: date-time

    - `organization_id: optional string or null`

      Organization ID this activity is associated with

    - `organization_uuid: optional string or null`

      Organization UUID where the activity occurred. Null when the activity is not tied to an organization (for example, login and logout events or calls to the Compliance API).

    - `workspace_id: optional string or null`

      Tagged ID of the workspace the endpoint belongs to, e.g. "wrkspc_01HX...". Omitted when no workspace was recorded, as for an organization webhook endpoint, which belongs to the organization rather than a workspace.

  - `PlatformWorkspaceAnthropicHumanReviewUpdated object`

    The Anthropic human review setting of a workspace was enabled or disabled.

    - `type: optional "platform_workspace_anthropic_human_review_updated"`

      default: platform_workspace_anthropic_human_review_updated

    - `actor: APIActor or UserActor or UnauthenticatedUserActor or 9 more`

      - `APIActor object`

        - `type: optional "api_actor"`

          default: api_actor

        - `api_key_id: string`

        - `ip_address: string`

        - `user_agent: string`

      - `UserActor object`

        - `type: optional "user_actor"`

          default: user_actor

        - `email_address: string`

          format: email

        - `ip_address: string`

        - `user_agent: string`

        - `user_id: string`

      - `UnauthenticatedUserActor object`

        - `type: optional "unauthenticated_user_actor"`

          default: unauthenticated_user_actor

        - `ip_address: string`

        - `user_agent: string`

        - `unauthenticated_email_address: optional string or null`

          format: email

      - `AnthropicActor object`

        - `type: optional "anthropic_actor"`

          default: anthropic_actor

        - `email_address: optional string or null`

          format: email

      - `SystemActor object`

        Automated background processing performed by Anthropic systems, acting
        without a user or customer credential.

        - `type: optional "system_actor"`

          default: system_actor

        - `service: optional string or null`

          Name of the automated process that performed the action, when known.

      - `AgentActor object`

        An agent acting under its own identity rather than a user's.

        - `type: optional "agent_actor"`

          default: agent_actor

        - `agent_id: string`

          The agent's ID, such as "cagt_01HX...".

      - `AdminAPIKeyActor object`

        - `type: optional "admin_api_key_actor"`

          default: admin_api_key_actor

        - `admin_api_key_id: string`

        - `ip_address: string`

        - `user_agent: string`

      - `ServiceAccountActor object`

        - `type: optional "service_account_actor"`

          default: service_account_actor

        - `ip_address: string`

        - `service_account_id: string`

        - `user_agent: string`

      - `ScimDirectorySyncActor object`

        - `type: optional "scim_directory_sync_actor"`

          default: scim_directory_sync_actor

        - `directory_id: string`

        - `workos_event_id: string`

        - `idp_connection_type: optional string or null`

      - `FederatedIdentityActor object`

        A federated external workload authenticated via a verified OIDC token.

        Carries the verified issuer, subject, and audience claims from the
        presented JWT.

        - `type: optional "federated_identity_actor"`

          default: federated_identity_actor

        - `issuer: string`

        - `subject: string`

        - `audience: optional array of string`

        - `ip_address: optional string or null`

        - `user_agent: optional string or null`

      - `FederatedActor object`

        An external identity asserted by a trusted provider — a cloud-provider
        gateway or a customer-registered federation issuer — acting without an
        Anthropic-provisioned account or service account.

        - `type: optional "federated_actor"`

          default: federated_actor

        - `provider: Aws or Azure or Gcp or Oidc`

          - `Aws object`

            Asserting party: the AWS account the organization is bound to.

            - `type: optional "aws"`

              default: aws

            - `account_id: string`

            - `signed_principal: string`

              The AWS-signed ARN of the IAM principal that requested the token.

          - `Azure object`

            Asserting party: the Azure subscription the organization is bound to.

            - `type: optional "azure"`

              default: azure

            - `subscription_id: string`

          - `Gcp object`

            Asserting party: the GCP project the organization is bound to.

            - `type: optional "gcp"`

              default: gcp

            - `project_number: string`

          - `Oidc object`

            Asserting party: a customer-registered OIDC federation issuer.

            - `type: optional "oidc"`

              default: oidc

            - `issuer: optional string or null`

              The federation issuer's URL. Null when the presented credential failed verification.

        - `ip_address: optional string or null`

        - `subject: optional string or null`

          The provider's verified identifier for the caller; its form depends on the provider.

        - `user_agent: optional string or null`

      - `AttestedDeviceActor object`

        An attested mobile device authenticated via Apple App Attest.

        - `type: optional "attested_device_actor"`

          default: attested_device_actor

        - `external_client_id: string`

        - `kid_hash: string`

        - `ip_address: optional string or null`

        - `user_agent: optional string or null`

    - `workspace_id: string`

      Tagged ID of the workspace

    - `id: optional string`

      Unique identifier for the activity e.g. 'activity_abcd1234'

    - `created_at: optional string`

      When this activity occurred.

      format: date-time

    - `current_value: optional boolean or null`

      Whether the workspace's Anthropic human review setting is enabled immediately after this change

    - `organization_id: optional string or null`

      Organization ID this activity is associated with

    - `organization_uuid: optional string or null`

      Organization UUID where the activity occurred. Null when the activity is not tied to an organization (for example, login and logout events or calls to the Compliance API).

    - `previous_value: optional boolean or null`

      Whether the workspace's Anthropic human review setting was enabled immediately before this change

  - `PlatformWorkspaceArchived object`

    A workspace was archived.

    - `type: optional "platform_workspace_archived"`

      default: platform_workspace_archived

    - `actor: APIActor or UserActor or UnauthenticatedUserActor or 9 more`

      - `APIActor object`

        - `type: optional "api_actor"`

          default: api_actor

        - `api_key_id: string`

        - `ip_address: string`

        - `user_agent: string`

      - `UserActor object`

        - `type: optional "user_actor"`

          default: user_actor

        - `email_address: string`

          format: email

        - `ip_address: string`

        - `user_agent: string`

        - `user_id: string`

      - `UnauthenticatedUserActor object`

        - `type: optional "unauthenticated_user_actor"`

          default: unauthenticated_user_actor

        - `ip_address: string`

        - `user_agent: string`

        - `unauthenticated_email_address: optional string or null`

          format: email

      - `AnthropicActor object`

        - `type: optional "anthropic_actor"`

          default: anthropic_actor

        - `email_address: optional string or null`

          format: email

      - `SystemActor object`

        Automated background processing performed by Anthropic systems, acting
        without a user or customer credential.

        - `type: optional "system_actor"`

          default: system_actor

        - `service: optional string or null`

          Name of the automated process that performed the action, when known.

      - `AgentActor object`

        An agent acting under its own identity rather than a user's.

        - `type: optional "agent_actor"`

          default: agent_actor

        - `agent_id: string`

          The agent's ID, such as "cagt_01HX...".

      - `AdminAPIKeyActor object`

        - `type: optional "admin_api_key_actor"`

          default: admin_api_key_actor

        - `admin_api_key_id: string`

        - `ip_address: string`

        - `user_agent: string`

      - `ServiceAccountActor object`

        - `type: optional "service_account_actor"`

          default: service_account_actor

        - `ip_address: string`

        - `service_account_id: string`

        - `user_agent: string`

      - `ScimDirectorySyncActor object`

        - `type: optional "scim_directory_sync_actor"`

          default: scim_directory_sync_actor

        - `directory_id: string`

        - `workos_event_id: string`

        - `idp_connection_type: optional string or null`

      - `FederatedIdentityActor object`

        A federated external workload authenticated via a verified OIDC token.

        Carries the verified issuer, subject, and audience claims from the
        presented JWT.

        - `type: optional "federated_identity_actor"`

          default: federated_identity_actor

        - `issuer: string`

        - `subject: string`

        - `audience: optional array of string`

        - `ip_address: optional string or null`

        - `user_agent: optional string or null`

      - `FederatedActor object`

        An external identity asserted by a trusted provider — a cloud-provider
        gateway or a customer-registered federation issuer — acting without an
        Anthropic-provisioned account or service account.

        - `type: optional "federated_actor"`

          default: federated_actor

        - `provider: Aws or Azure or Gcp or Oidc`

          - `Aws object`

            Asserting party: the AWS account the organization is bound to.

            - `type: optional "aws"`

              default: aws

            - `account_id: string`

            - `signed_principal: string`

              The AWS-signed ARN of the IAM principal that requested the token.

          - `Azure object`

            Asserting party: the Azure subscription the organization is bound to.

            - `type: optional "azure"`

              default: azure

            - `subscription_id: string`

          - `Gcp object`

            Asserting party: the GCP project the organization is bound to.

            - `type: optional "gcp"`

              default: gcp

            - `project_number: string`

          - `Oidc object`

            Asserting party: a customer-registered OIDC federation issuer.

            - `type: optional "oidc"`

              default: oidc

            - `issuer: optional string or null`

              The federation issuer's URL. Null when the presented credential failed verification.

        - `ip_address: optional string or null`

        - `subject: optional string or null`

          The provider's verified identifier for the caller; its form depends on the provider.

        - `user_agent: optional string or null`

      - `AttestedDeviceActor object`

        An attested mobile device authenticated via Apple App Attest.

        - `type: optional "attested_device_actor"`

          default: attested_device_actor

        - `external_client_id: string`

        - `kid_hash: string`

        - `ip_address: optional string or null`

        - `user_agent: optional string or null`

    - `workspace_id: string`

      Tagged ID of the archived workspace

    - `id: optional string`

      Unique identifier for the activity e.g. 'activity_abcd1234'

    - `created_at: optional string`

      When this activity occurred.

      format: date-time

    - `organization_id: optional string or null`

      Organization ID this activity is associated with

    - `organization_uuid: optional string or null`

      Organization UUID where the activity occurred. Null when the activity is not tied to an organization (for example, login and logout events or calls to the Compliance API).

  - `PlatformWorkspaceCreated object`

    A workspace was created.

    - `type: optional "platform_workspace_created"`

      default: platform_workspace_created

    - `actor: APIActor or UserActor or UnauthenticatedUserActor or 9 more`

      - `APIActor object`

        - `type: optional "api_actor"`

          default: api_actor

        - `api_key_id: string`

        - `ip_address: string`

        - `user_agent: string`

      - `UserActor object`

        - `type: optional "user_actor"`

          default: user_actor

        - `email_address: string`

          format: email

        - `ip_address: string`

        - `user_agent: string`

        - `user_id: string`

      - `UnauthenticatedUserActor object`

        - `type: optional "unauthenticated_user_actor"`

          default: unauthenticated_user_actor

        - `ip_address: string`

        - `user_agent: string`

        - `unauthenticated_email_address: optional string or null`

          format: email

      - `AnthropicActor object`

        - `type: optional "anthropic_actor"`

          default: anthropic_actor

        - `email_address: optional string or null`

          format: email

      - `SystemActor object`

        Automated background processing performed by Anthropic systems, acting
        without a user or customer credential.

        - `type: optional "system_actor"`

          default: system_actor

        - `service: optional string or null`

          Name of the automated process that performed the action, when known.

      - `AgentActor object`

        An agent acting under its own identity rather than a user's.

        - `type: optional "agent_actor"`

          default: agent_actor

        - `agent_id: string`

          The agent's ID, such as "cagt_01HX...".

      - `AdminAPIKeyActor object`

        - `type: optional "admin_api_key_actor"`

          default: admin_api_key_actor

        - `admin_api_key_id: string`

        - `ip_address: string`

        - `user_agent: string`

      - `ServiceAccountActor object`

        - `type: optional "service_account_actor"`

          default: service_account_actor

        - `ip_address: string`

        - `service_account_id: string`

        - `user_agent: string`

      - `ScimDirectorySyncActor object`

        - `type: optional "scim_directory_sync_actor"`

          default: scim_directory_sync_actor

        - `directory_id: string`

        - `workos_event_id: string`

        - `idp_connection_type: optional string or null`

      - `FederatedIdentityActor object`

        A federated external workload authenticated via a verified OIDC token.

        Carries the verified issuer, subject, and audience claims from the
        presented JWT.

        - `type: optional "federated_identity_actor"`

          default: federated_identity_actor

        - `issuer: string`

        - `subject: string`

        - `audience: optional array of string`

        - `ip_address: optional string or null`

        - `user_agent: optional string or null`

      - `FederatedActor object`

        An external identity asserted by a trusted provider — a cloud-provider
        gateway or a customer-registered federation issuer — acting without an
        Anthropic-provisioned account or service account.

        - `type: optional "federated_actor"`

          default: federated_actor

        - `provider: Aws or Azure or Gcp or Oidc`

          - `Aws object`

            Asserting party: the AWS account the organization is bound to.

            - `type: optional "aws"`

              default: aws

            - `account_id: string`

            - `signed_principal: string`

              The AWS-signed ARN of the IAM principal that requested the token.

          - `Azure object`

            Asserting party: the Azure subscription the organization is bound to.

            - `type: optional "azure"`

              default: azure

            - `subscription_id: string`

          - `Gcp object`

            Asserting party: the GCP project the organization is bound to.

            - `type: optional "gcp"`

              default: gcp

            - `project_number: string`

          - `Oidc object`

            Asserting party: a customer-registered OIDC federation issuer.

            - `type: optional "oidc"`

              default: oidc

            - `issuer: optional string or null`

              The federation issuer's URL. Null when the presented credential failed verification.

        - `ip_address: optional string or null`

        - `subject: optional string or null`

          The provider's verified identifier for the caller; its form depends on the provider.

        - `user_agent: optional string or null`

      - `AttestedDeviceActor object`

        An attested mobile device authenticated via Apple App Attest.

        - `type: optional "attested_device_actor"`

          default: attested_device_actor

        - `external_client_id: string`

        - `kid_hash: string`

        - `ip_address: optional string or null`

        - `user_agent: optional string or null`

    - `workspace_id: string`

      Tagged ID of the created workspace

    - `id: optional string`

      Unique identifier for the activity e.g. 'activity_abcd1234'

    - `allowed_inference_geos: optional string or null`

      Inference geos the workspace allows, as a comma-separated list such as "global,us", or "unrestricted" when every geo is allowed

    - `created_at: optional string`

      When this activity occurred.

      format: date-time

    - `default_inference_geo: optional string or null`

      Inference geo the workspace uses when a request does not specify one

    - `display_color: optional string or null`

      Display color of the workspace, as a hex code such as "#ACA1CC"

    - `external_key_id: optional string or null`

      Tagged ID of the customer-managed encryption key the workspace uses; absent when it has none

    - `name: optional string or null`

      Name of the workspace

    - `organization_id: optional string or null`

      Organization ID this activity is associated with

    - `organization_uuid: optional string or null`

      Organization UUID where the activity occurred. Null when the activity is not tied to an organization (for example, login and logout events or calls to the Compliance API).

    - `source: optional "claude_code_sign_in" or "unspecified" or null`

      `claude_code_sign_in` when the workspace was created automatically because the actor signed in to Claude Code; absent otherwise

      - `"claude_code_sign_in"`

      - `"unspecified"`

    - `tag_count: optional number or null`

      Number of tags the workspace was created with; tag keys and values are never recorded

  - `PlatformWorkspaceExternalStorageAttached object`

    External Storage was attached to a workspace. Once the attach takes effect, the prompts and completions Anthropic retains from the workspace go to the storage's bucket.

    - `type: optional "platform_workspace_external_storage_attached"`

      default: platform_workspace_external_storage_attached

    - `actor: APIActor or UserActor or UnauthenticatedUserActor or 9 more`

      - `APIActor object`

        - `type: optional "api_actor"`

          default: api_actor

        - `api_key_id: string`

        - `ip_address: string`

        - `user_agent: string`

      - `UserActor object`

        - `type: optional "user_actor"`

          default: user_actor

        - `email_address: string`

          format: email

        - `ip_address: string`

        - `user_agent: string`

        - `user_id: string`

      - `UnauthenticatedUserActor object`

        - `type: optional "unauthenticated_user_actor"`

          default: unauthenticated_user_actor

        - `ip_address: string`

        - `user_agent: string`

        - `unauthenticated_email_address: optional string or null`

          format: email

      - `AnthropicActor object`

        - `type: optional "anthropic_actor"`

          default: anthropic_actor

        - `email_address: optional string or null`

          format: email

      - `SystemActor object`

        Automated background processing performed by Anthropic systems, acting
        without a user or customer credential.

        - `type: optional "system_actor"`

          default: system_actor

        - `service: optional string or null`

          Name of the automated process that performed the action, when known.

      - `AgentActor object`

        An agent acting under its own identity rather than a user's.

        - `type: optional "agent_actor"`

          default: agent_actor

        - `agent_id: string`

          The agent's ID, such as "cagt_01HX...".

      - `AdminAPIKeyActor object`

        - `type: optional "admin_api_key_actor"`

          default: admin_api_key_actor

        - `admin_api_key_id: string`

        - `ip_address: string`

        - `user_agent: string`

      - `ServiceAccountActor object`

        - `type: optional "service_account_actor"`

          default: service_account_actor

        - `ip_address: string`

        - `service_account_id: string`

        - `user_agent: string`

      - `ScimDirectorySyncActor object`

        - `type: optional "scim_directory_sync_actor"`

          default: scim_directory_sync_actor

        - `directory_id: string`

        - `workos_event_id: string`

        - `idp_connection_type: optional string or null`

      - `FederatedIdentityActor object`

        A federated external workload authenticated via a verified OIDC token.

        Carries the verified issuer, subject, and audience claims from the
        presented JWT.

        - `type: optional "federated_identity_actor"`

          default: federated_identity_actor

        - `issuer: string`

        - `subject: string`

        - `audience: optional array of string`

        - `ip_address: optional string or null`

        - `user_agent: optional string or null`

      - `FederatedActor object`

        An external identity asserted by a trusted provider — a cloud-provider
        gateway or a customer-registered federation issuer — acting without an
        Anthropic-provisioned account or service account.

        - `type: optional "federated_actor"`

          default: federated_actor

        - `provider: Aws or Azure or Gcp or Oidc`

          - `Aws object`

            Asserting party: the AWS account the organization is bound to.

            - `type: optional "aws"`

              default: aws

            - `account_id: string`

            - `signed_principal: string`

              The AWS-signed ARN of the IAM principal that requested the token.

          - `Azure object`

            Asserting party: the Azure subscription the organization is bound to.

            - `type: optional "azure"`

              default: azure

            - `subscription_id: string`

          - `Gcp object`

            Asserting party: the GCP project the organization is bound to.

            - `type: optional "gcp"`

              default: gcp

            - `project_number: string`

          - `Oidc object`

            Asserting party: a customer-registered OIDC federation issuer.

            - `type: optional "oidc"`

              default: oidc

            - `issuer: optional string or null`

              The federation issuer's URL. Null when the presented credential failed verification.

        - `ip_address: optional string or null`

        - `subject: optional string or null`

          The provider's verified identifier for the caller; its form depends on the provider.

        - `user_agent: optional string or null`

      - `AttestedDeviceActor object`

        An attested mobile device authenticated via Apple App Attest.

        - `type: optional "attested_device_actor"`

          default: attested_device_actor

        - `external_client_id: string`

        - `kid_hash: string`

        - `ip_address: optional string or null`

        - `user_agent: optional string or null`

    - `external_storage_id: string`

      Tagged ID of the attached External Storage

    - `workspace_id: string`

      Tagged ID of the workspace

    - `id: optional string`

      Unique identifier for the activity e.g. 'activity_abcd1234'

    - `created_at: optional string`

      When this activity occurred.

      format: date-time

    - `organization_id: optional string or null`

      Organization ID this activity is associated with

    - `organization_uuid: optional string or null`

      Organization UUID where the activity occurred. Null when the activity is not tied to an organization (for example, login and logout events or calls to the Compliance API).

  - `PlatformWorkspaceExternalStorageDetached object`

    External Storage was detached from a workspace, by an update that cleared or changed the workspace's storage, or by archiving the workspace.

    - `type: optional "platform_workspace_external_storage_detached"`

      default: platform_workspace_external_storage_detached

    - `actor: APIActor or UserActor or UnauthenticatedUserActor or 9 more`

      - `APIActor object`

        - `type: optional "api_actor"`

          default: api_actor

        - `api_key_id: string`

        - `ip_address: string`

        - `user_agent: string`

      - `UserActor object`

        - `type: optional "user_actor"`

          default: user_actor

        - `email_address: string`

          format: email

        - `ip_address: string`

        - `user_agent: string`

        - `user_id: string`

      - `UnauthenticatedUserActor object`

        - `type: optional "unauthenticated_user_actor"`

          default: unauthenticated_user_actor

        - `ip_address: string`

        - `user_agent: string`

        - `unauthenticated_email_address: optional string or null`

          format: email

      - `AnthropicActor object`

        - `type: optional "anthropic_actor"`

          default: anthropic_actor

        - `email_address: optional string or null`

          format: email

      - `SystemActor object`

        Automated background processing performed by Anthropic systems, acting
        without a user or customer credential.

        - `type: optional "system_actor"`

          default: system_actor

        - `service: optional string or null`

          Name of the automated process that performed the action, when known.

      - `AgentActor object`

        An agent acting under its own identity rather than a user's.

        - `type: optional "agent_actor"`

          default: agent_actor

        - `agent_id: string`

          The agent's ID, such as "cagt_01HX...".

      - `AdminAPIKeyActor object`

        - `type: optional "admin_api_key_actor"`

          default: admin_api_key_actor

        - `admin_api_key_id: string`

        - `ip_address: string`

        - `user_agent: string`

      - `ServiceAccountActor object`

        - `type: optional "service_account_actor"`

          default: service_account_actor

        - `ip_address: string`

        - `service_account_id: string`

        - `user_agent: string`

      - `ScimDirectorySyncActor object`

        - `type: optional "scim_directory_sync_actor"`

          default: scim_directory_sync_actor

        - `directory_id: string`

        - `workos_event_id: string`

        - `idp_connection_type: optional string or null`

      - `FederatedIdentityActor object`

        A federated external workload authenticated via a verified OIDC token.

        Carries the verified issuer, subject, and audience claims from the
        presented JWT.

        - `type: optional "federated_identity_actor"`

          default: federated_identity_actor

        - `issuer: string`

        - `subject: string`

        - `audience: optional array of string`

        - `ip_address: optional string or null`

        - `user_agent: optional string or null`

      - `FederatedActor object`

        An external identity asserted by a trusted provider — a cloud-provider
        gateway or a customer-registered federation issuer — acting without an
        Anthropic-provisioned account or service account.

        - `type: optional "federated_actor"`

          default: federated_actor

        - `provider: Aws or Azure or Gcp or Oidc`

          - `Aws object`

            Asserting party: the AWS account the organization is bound to.

            - `type: optional "aws"`

              default: aws

            - `account_id: string`

            - `signed_principal: string`

              The AWS-signed ARN of the IAM principal that requested the token.

          - `Azure object`

            Asserting party: the Azure subscription the organization is bound to.

            - `type: optional "azure"`

              default: azure

            - `subscription_id: string`

          - `Gcp object`

            Asserting party: the GCP project the organization is bound to.

            - `type: optional "gcp"`

              default: gcp

            - `project_number: string`

          - `Oidc object`

            Asserting party: a customer-registered OIDC federation issuer.

            - `type: optional "oidc"`

              default: oidc

            - `issuer: optional string or null`

              The federation issuer's URL. Null when the presented credential failed verification.

        - `ip_address: optional string or null`

        - `subject: optional string or null`

          The provider's verified identifier for the caller; its form depends on the provider.

        - `user_agent: optional string or null`

      - `AttestedDeviceActor object`

        An attested mobile device authenticated via Apple App Attest.

        - `type: optional "attested_device_actor"`

          default: attested_device_actor

        - `external_client_id: string`

        - `kid_hash: string`

        - `ip_address: optional string or null`

        - `user_agent: optional string or null`

    - `external_storage_id: string`

      Tagged ID of the detached External Storage

    - `workspace_id: string`

      Tagged ID of the workspace

    - `id: optional string`

      Unique identifier for the activity e.g. 'activity_abcd1234'

    - `created_at: optional string`

      When this activity occurred.

      format: date-time

    - `organization_id: optional string or null`

      Organization ID this activity is associated with

    - `organization_uuid: optional string or null`

      Organization UUID where the activity occurred. Null when the activity is not tied to an organization (for example, login and logout events or calls to the Compliance API).

  - `PlatformWorkspaceInferenceDataRetentionDisabled object`

    The zero data retention override was disabled for a workspace.

    - `type: optional "platform_workspace_inference_data_retention_disabled"`

      default: platform_workspace_inference_data_retention_disabled

    - `actor: APIActor or UserActor or UnauthenticatedUserActor or 9 more`

      - `APIActor object`

        - `type: optional "api_actor"`

          default: api_actor

        - `api_key_id: string`

        - `ip_address: string`

        - `user_agent: string`

      - `UserActor object`

        - `type: optional "user_actor"`

          default: user_actor

        - `email_address: string`

          format: email

        - `ip_address: string`

        - `user_agent: string`

        - `user_id: string`

      - `UnauthenticatedUserActor object`

        - `type: optional "unauthenticated_user_actor"`

          default: unauthenticated_user_actor

        - `ip_address: string`

        - `user_agent: string`

        - `unauthenticated_email_address: optional string or null`

          format: email

      - `AnthropicActor object`

        - `type: optional "anthropic_actor"`

          default: anthropic_actor

        - `email_address: optional string or null`

          format: email

      - `SystemActor object`

        Automated background processing performed by Anthropic systems, acting
        without a user or customer credential.

        - `type: optional "system_actor"`

          default: system_actor

        - `service: optional string or null`

          Name of the automated process that performed the action, when known.

      - `AgentActor object`

        An agent acting under its own identity rather than a user's.

        - `type: optional "agent_actor"`

          default: agent_actor

        - `agent_id: string`

          The agent's ID, such as "cagt_01HX...".

      - `AdminAPIKeyActor object`

        - `type: optional "admin_api_key_actor"`

          default: admin_api_key_actor

        - `admin_api_key_id: string`

        - `ip_address: string`

        - `user_agent: string`

      - `ServiceAccountActor object`

        - `type: optional "service_account_actor"`

          default: service_account_actor

        - `ip_address: string`

        - `service_account_id: string`

        - `user_agent: string`

      - `ScimDirectorySyncActor object`

        - `type: optional "scim_directory_sync_actor"`

          default: scim_directory_sync_actor

        - `directory_id: string`

        - `workos_event_id: string`

        - `idp_connection_type: optional string or null`

      - `FederatedIdentityActor object`

        A federated external workload authenticated via a verified OIDC token.

        Carries the verified issuer, subject, and audience claims from the
        presented JWT.

        - `type: optional "federated_identity_actor"`

          default: federated_identity_actor

        - `issuer: string`

        - `subject: string`

        - `audience: optional array of string`

        - `ip_address: optional string or null`

        - `user_agent: optional string or null`

      - `FederatedActor object`

        An external identity asserted by a trusted provider — a cloud-provider
        gateway or a customer-registered federation issuer — acting without an
        Anthropic-provisioned account or service account.

        - `type: optional "federated_actor"`

          default: federated_actor

        - `provider: Aws or Azure or Gcp or Oidc`

          - `Aws object`

            Asserting party: the AWS account the organization is bound to.

            - `type: optional "aws"`

              default: aws

            - `account_id: string`

            - `signed_principal: string`

              The AWS-signed ARN of the IAM principal that requested the token.

          - `Azure object`

            Asserting party: the Azure subscription the organization is bound to.

            - `type: optional "azure"`

              default: azure

            - `subscription_id: string`

          - `Gcp object`

            Asserting party: the GCP project the organization is bound to.

            - `type: optional "gcp"`

              default: gcp

            - `project_number: string`

          - `Oidc object`

            Asserting party: a customer-registered OIDC federation issuer.

            - `type: optional "oidc"`

              default: oidc

            - `issuer: optional string or null`

              The federation issuer's URL. Null when the presented credential failed verification.

        - `ip_address: optional string or null`

        - `subject: optional string or null`

          The provider's verified identifier for the caller; its form depends on the provider.

        - `user_agent: optional string or null`

      - `AttestedDeviceActor object`

        An attested mobile device authenticated via Apple App Attest.

        - `type: optional "attested_device_actor"`

          default: attested_device_actor

        - `external_client_id: string`

        - `kid_hash: string`

        - `ip_address: optional string or null`

        - `user_agent: optional string or null`

    - `workspace_id: string`

      Tagged ID of the workspace

    - `id: optional string`

      Unique identifier for the activity e.g. 'activity_abcd1234'

    - `created_at: optional string`

      When this activity occurred.

      format: date-time

    - `organization_id: optional string or null`

      Organization ID this activity is associated with

    - `organization_uuid: optional string or null`

      Organization UUID where the activity occurred. Null when the activity is not tied to an organization (for example, login and logout events or calls to the Compliance API).

    - `previous_value: optional boolean or null`

      Override state immediately before this change

  - `PlatformWorkspaceInferenceDataRetentionEnabled object`

    The zero data retention override was enabled for a workspace.

    - `type: optional "platform_workspace_inference_data_retention_enabled"`

      default: platform_workspace_inference_data_retention_enabled

    - `actor: APIActor or UserActor or UnauthenticatedUserActor or 9 more`

      - `APIActor object`

        - `type: optional "api_actor"`

          default: api_actor

        - `api_key_id: string`

        - `ip_address: string`

        - `user_agent: string`

      - `UserActor object`

        - `type: optional "user_actor"`

          default: user_actor

        - `email_address: string`

          format: email

        - `ip_address: string`

        - `user_agent: string`

        - `user_id: string`

      - `UnauthenticatedUserActor object`

        - `type: optional "unauthenticated_user_actor"`

          default: unauthenticated_user_actor

        - `ip_address: string`

        - `user_agent: string`

        - `unauthenticated_email_address: optional string or null`

          format: email

      - `AnthropicActor object`

        - `type: optional "anthropic_actor"`

          default: anthropic_actor

        - `email_address: optional string or null`

          format: email

      - `SystemActor object`

        Automated background processing performed by Anthropic systems, acting
        without a user or customer credential.

        - `type: optional "system_actor"`

          default: system_actor

        - `service: optional string or null`

          Name of the automated process that performed the action, when known.

      - `AgentActor object`

        An agent acting under its own identity rather than a user's.

        - `type: optional "agent_actor"`

          default: agent_actor

        - `agent_id: string`

          The agent's ID, such as "cagt_01HX...".

      - `AdminAPIKeyActor object`

        - `type: optional "admin_api_key_actor"`

          default: admin_api_key_actor

        - `admin_api_key_id: string`

        - `ip_address: string`

        - `user_agent: string`

      - `ServiceAccountActor object`

        - `type: optional "service_account_actor"`

          default: service_account_actor

        - `ip_address: string`

        - `service_account_id: string`

        - `user_agent: string`

      - `ScimDirectorySyncActor object`

        - `type: optional "scim_directory_sync_actor"`

          default: scim_directory_sync_actor

        - `directory_id: string`

        - `workos_event_id: string`

        - `idp_connection_type: optional string or null`

      - `FederatedIdentityActor object`

        A federated external workload authenticated via a verified OIDC token.

        Carries the verified issuer, subject, and audience claims from the
        presented JWT.

        - `type: optional "federated_identity_actor"`

          default: federated_identity_actor

        - `issuer: string`

        - `subject: string`

        - `audience: optional array of string`

        - `ip_address: optional string or null`

        - `user_agent: optional string or null`

      - `FederatedActor object`

        An external identity asserted by a trusted provider — a cloud-provider
        gateway or a customer-registered federation issuer — acting without an
        Anthropic-provisioned account or service account.

        - `type: optional "federated_actor"`

          default: federated_actor

        - `provider: Aws or Azure or Gcp or Oidc`

          - `Aws object`

            Asserting party: the AWS account the organization is bound to.

            - `type: optional "aws"`

              default: aws

            - `account_id: string`

            - `signed_principal: string`

              The AWS-signed ARN of the IAM principal that requested the token.

          - `Azure object`

            Asserting party: the Azure subscription the organization is bound to.

            - `type: optional "azure"`

              default: azure

            - `subscription_id: string`

          - `Gcp object`

            Asserting party: the GCP project the organization is bound to.

            - `type: optional "gcp"`

              default: gcp

            - `project_number: string`

          - `Oidc object`

            Asserting party: a customer-registered OIDC federation issuer.

            - `type: optional "oidc"`

              default: oidc

            - `issuer: optional string or null`

              The federation issuer's URL. Null when the presented credential failed verification.

        - `ip_address: optional string or null`

        - `subject: optional string or null`

          The provider's verified identifier for the caller; its form depends on the provider.

        - `user_agent: optional string or null`

      - `AttestedDeviceActor object`

        An attested mobile device authenticated via Apple App Attest.

        - `type: optional "attested_device_actor"`

          default: attested_device_actor

        - `external_client_id: string`

        - `kid_hash: string`

        - `ip_address: optional string or null`

        - `user_agent: optional string or null`

    - `workspace_id: string`

      Tagged ID of the workspace

    - `id: optional string`

      Unique identifier for the activity e.g. 'activity_abcd1234'

    - `created_at: optional string`

      When this activity occurred.

      format: date-time

    - `organization_id: optional string or null`

      Organization ID this activity is associated with

    - `organization_uuid: optional string or null`

      Organization UUID where the activity occurred. Null when the activity is not tied to an organization (for example, login and logout events or calls to the Compliance API).

    - `previous_value: optional boolean or null`

      Override state immediately before this change

  - `PlatformWorkspaceMemberAdded object`

    A member was added to a workspace.

    - `type: optional "platform_workspace_member_added"`

      default: platform_workspace_member_added

    - `actor: APIActor or UserActor or UnauthenticatedUserActor or 9 more`

      - `APIActor object`

        - `type: optional "api_actor"`

          default: api_actor

        - `api_key_id: string`

        - `ip_address: string`

        - `user_agent: string`

      - `UserActor object`

        - `type: optional "user_actor"`

          default: user_actor

        - `email_address: string`

          format: email

        - `ip_address: string`

        - `user_agent: string`

        - `user_id: string`

      - `UnauthenticatedUserActor object`

        - `type: optional "unauthenticated_user_actor"`

          default: unauthenticated_user_actor

        - `ip_address: string`

        - `user_agent: string`

        - `unauthenticated_email_address: optional string or null`

          format: email

      - `AnthropicActor object`

        - `type: optional "anthropic_actor"`

          default: anthropic_actor

        - `email_address: optional string or null`

          format: email

      - `SystemActor object`

        Automated background processing performed by Anthropic systems, acting
        without a user or customer credential.

        - `type: optional "system_actor"`

          default: system_actor

        - `service: optional string or null`

          Name of the automated process that performed the action, when known.

      - `AgentActor object`

        An agent acting under its own identity rather than a user's.

        - `type: optional "agent_actor"`

          default: agent_actor

        - `agent_id: string`

          The agent's ID, such as "cagt_01HX...".

      - `AdminAPIKeyActor object`

        - `type: optional "admin_api_key_actor"`

          default: admin_api_key_actor

        - `admin_api_key_id: string`

        - `ip_address: string`

        - `user_agent: string`

      - `ServiceAccountActor object`

        - `type: optional "service_account_actor"`

          default: service_account_actor

        - `ip_address: string`

        - `service_account_id: string`

        - `user_agent: string`

      - `ScimDirectorySyncActor object`

        - `type: optional "scim_directory_sync_actor"`

          default: scim_directory_sync_actor

        - `directory_id: string`

        - `workos_event_id: string`

        - `idp_connection_type: optional string or null`

      - `FederatedIdentityActor object`

        A federated external workload authenticated via a verified OIDC token.

        Carries the verified issuer, subject, and audience claims from the
        presented JWT.

        - `type: optional "federated_identity_actor"`

          default: federated_identity_actor

        - `issuer: string`

        - `subject: string`

        - `audience: optional array of string`

        - `ip_address: optional string or null`

        - `user_agent: optional string or null`

      - `FederatedActor object`

        An external identity asserted by a trusted provider — a cloud-provider
        gateway or a customer-registered federation issuer — acting without an
        Anthropic-provisioned account or service account.

        - `type: optional "federated_actor"`

          default: federated_actor

        - `provider: Aws or Azure or Gcp or Oidc`

          - `Aws object`

            Asserting party: the AWS account the organization is bound to.

            - `type: optional "aws"`

              default: aws

            - `account_id: string`

            - `signed_principal: string`

              The AWS-signed ARN of the IAM principal that requested the token.

          - `Azure object`

            Asserting party: the Azure subscription the organization is bound to.

            - `type: optional "azure"`

              default: azure

            - `subscription_id: string`

          - `Gcp object`

            Asserting party: the GCP project the organization is bound to.

            - `type: optional "gcp"`

              default: gcp

            - `project_number: string`

          - `Oidc object`

            Asserting party: a customer-registered OIDC federation issuer.

            - `type: optional "oidc"`

              default: oidc

            - `issuer: optional string or null`

              The federation issuer's URL. Null when the presented credential failed verification.

        - `ip_address: optional string or null`

        - `subject: optional string or null`

          The provider's verified identifier for the caller; its form depends on the provider.

        - `user_agent: optional string or null`

      - `AttestedDeviceActor object`

        An attested mobile device authenticated via Apple App Attest.

        - `type: optional "attested_device_actor"`

          default: attested_device_actor

        - `external_client_id: string`

        - `kid_hash: string`

        - `ip_address: optional string or null`

        - `user_agent: optional string or null`

    - `user_id: string`

      Tagged ID of the added member

    - `workspace_id: string`

      Tagged ID of the workspace

    - `id: optional string`

      Unique identifier for the activity e.g. 'activity_abcd1234'

    - `created_at: optional string`

      When this activity occurred.

      format: date-time

    - `organization_id: optional string or null`

      Organization ID this activity is associated with

    - `organization_uuid: optional string or null`

      Organization UUID where the activity occurred. Null when the activity is not tied to an organization (for example, login and logout events or calls to the Compliance API).

    - `source: optional "claude_code_sign_in" or "unspecified" or null`

      `claude_code_sign_in` when the member was added automatically because they signed in to Claude Code; absent otherwise

      - `"claude_code_sign_in"`

      - `"unspecified"`

  - `PlatformWorkspaceMemberRemoved object`

    A member was removed from a workspace.

    - `type: optional "platform_workspace_member_removed"`

      default: platform_workspace_member_removed

    - `actor: APIActor or UserActor or UnauthenticatedUserActor or 9 more`

      - `APIActor object`

        - `type: optional "api_actor"`

          default: api_actor

        - `api_key_id: string`

        - `ip_address: string`

        - `user_agent: string`

      - `UserActor object`

        - `type: optional "user_actor"`

          default: user_actor

        - `email_address: string`

          format: email

        - `ip_address: string`

        - `user_agent: string`

        - `user_id: string`

      - `UnauthenticatedUserActor object`

        - `type: optional "unauthenticated_user_actor"`

          default: unauthenticated_user_actor

        - `ip_address: string`

        - `user_agent: string`

        - `unauthenticated_email_address: optional string or null`

          format: email

      - `AnthropicActor object`

        - `type: optional "anthropic_actor"`

          default: anthropic_actor

        - `email_address: optional string or null`

          format: email

      - `SystemActor object`

        Automated background processing performed by Anthropic systems, acting
        without a user or customer credential.

        - `type: optional "system_actor"`

          default: system_actor

        - `service: optional string or null`

          Name of the automated process that performed the action, when known.

      - `AgentActor object`

        An agent acting under its own identity rather than a user's.

        - `type: optional "agent_actor"`

          default: agent_actor

        - `agent_id: string`

          The agent's ID, such as "cagt_01HX...".

      - `AdminAPIKeyActor object`

        - `type: optional "admin_api_key_actor"`

          default: admin_api_key_actor

        - `admin_api_key_id: string`

        - `ip_address: string`

        - `user_agent: string`

      - `ServiceAccountActor object`

        - `type: optional "service_account_actor"`

          default: service_account_actor

        - `ip_address: string`

        - `service_account_id: string`

        - `user_agent: string`

      - `ScimDirectorySyncActor object`

        - `type: optional "scim_directory_sync_actor"`

          default: scim_directory_sync_actor

        - `directory_id: string`

        - `workos_event_id: string`

        - `idp_connection_type: optional string or null`

      - `FederatedIdentityActor object`

        A federated external workload authenticated via a verified OIDC token.

        Carries the verified issuer, subject, and audience claims from the
        presented JWT.

        - `type: optional "federated_identity_actor"`

          default: federated_identity_actor

        - `issuer: string`

        - `subject: string`

        - `audience: optional array of string`

        - `ip_address: optional string or null`

        - `user_agent: optional string or null`

      - `FederatedActor object`

        An external identity asserted by a trusted provider — a cloud-provider
        gateway or a customer-registered federation issuer — acting without an
        Anthropic-provisioned account or service account.

        - `type: optional "federated_actor"`

          default: federated_actor

        - `provider: Aws or Azure or Gcp or Oidc`

          - `Aws object`

            Asserting party: the AWS account the organization is bound to.

            - `type: optional "aws"`

              default: aws

            - `account_id: string`

            - `signed_principal: string`

              The AWS-signed ARN of the IAM principal that requested the token.

          - `Azure object`

            Asserting party: the Azure subscription the organization is bound to.

            - `type: optional "azure"`

              default: azure

            - `subscription_id: string`

          - `Gcp object`

            Asserting party: the GCP project the organization is bound to.

            - `type: optional "gcp"`

              default: gcp

            - `project_number: string`

          - `Oidc object`

            Asserting party: a customer-registered OIDC federation issuer.

            - `type: optional "oidc"`

              default: oidc

            - `issuer: optional string or null`

              The federation issuer's URL. Null when the presented credential failed verification.

        - `ip_address: optional string or null`

        - `subject: optional string or null`

          The provider's verified identifier for the caller; its form depends on the provider.

        - `user_agent: optional string or null`

      - `AttestedDeviceActor object`

        An attested mobile device authenticated via Apple App Attest.

        - `type: optional "attested_device_actor"`

          default: attested_device_actor

        - `external_client_id: string`

        - `kid_hash: string`

        - `ip_address: optional string or null`

        - `user_agent: optional string or null`

    - `user_id: string`

      Tagged ID of the removed member

    - `workspace_id: string`

      Tagged ID of the workspace

    - `id: optional string`

      Unique identifier for the activity e.g. 'activity_abcd1234'

    - `created_at: optional string`

      When this activity occurred.

      format: date-time

    - `organization_id: optional string or null`

      Organization ID this activity is associated with

    - `organization_uuid: optional string or null`

      Organization UUID where the activity occurred. Null when the activity is not tied to an organization (for example, login and logout events or calls to the Compliance API).

  - `PlatformWorkspaceMemberUpdated object`

    A workspace member was updated.

    - `type: optional "platform_workspace_member_updated"`

      default: platform_workspace_member_updated

    - `actor: APIActor or UserActor or UnauthenticatedUserActor or 9 more`

      - `APIActor object`

        - `type: optional "api_actor"`

          default: api_actor

        - `api_key_id: string`

        - `ip_address: string`

        - `user_agent: string`

      - `UserActor object`

        - `type: optional "user_actor"`

          default: user_actor

        - `email_address: string`

          format: email

        - `ip_address: string`

        - `user_agent: string`

        - `user_id: string`

      - `UnauthenticatedUserActor object`

        - `type: optional "unauthenticated_user_actor"`

          default: unauthenticated_user_actor

        - `ip_address: string`

        - `user_agent: string`

        - `unauthenticated_email_address: optional string or null`

          format: email

      - `AnthropicActor object`

        - `type: optional "anthropic_actor"`

          default: anthropic_actor

        - `email_address: optional string or null`

          format: email

      - `SystemActor object`

        Automated background processing performed by Anthropic systems, acting
        without a user or customer credential.

        - `type: optional "system_actor"`

          default: system_actor

        - `service: optional string or null`

          Name of the automated process that performed the action, when known.

      - `AgentActor object`

        An agent acting under its own identity rather than a user's.

        - `type: optional "agent_actor"`

          default: agent_actor

        - `agent_id: string`

          The agent's ID, such as "cagt_01HX...".

      - `AdminAPIKeyActor object`

        - `type: optional "admin_api_key_actor"`

          default: admin_api_key_actor

        - `admin_api_key_id: string`

        - `ip_address: string`

        - `user_agent: string`

      - `ServiceAccountActor object`

        - `type: optional "service_account_actor"`

          default: service_account_actor

        - `ip_address: string`

        - `service_account_id: string`

        - `user_agent: string`

      - `ScimDirectorySyncActor object`

        - `type: optional "scim_directory_sync_actor"`

          default: scim_directory_sync_actor

        - `directory_id: string`

        - `workos_event_id: string`

        - `idp_connection_type: optional string or null`

      - `FederatedIdentityActor object`

        A federated external workload authenticated via a verified OIDC token.

        Carries the verified issuer, subject, and audience claims from the
        presented JWT.

        - `type: optional "federated_identity_actor"`

          default: federated_identity_actor

        - `issuer: string`

        - `subject: string`

        - `audience: optional array of string`

        - `ip_address: optional string or null`

        - `user_agent: optional string or null`

      - `FederatedActor object`

        An external identity asserted by a trusted provider — a cloud-provider
        gateway or a customer-registered federation issuer — acting without an
        Anthropic-provisioned account or service account.

        - `type: optional "federated_actor"`

          default: federated_actor

        - `provider: Aws or Azure or Gcp or Oidc`

          - `Aws object`

            Asserting party: the AWS account the organization is bound to.

            - `type: optional "aws"`

              default: aws

            - `account_id: string`

            - `signed_principal: string`

              The AWS-signed ARN of the IAM principal that requested the token.

          - `Azure object`

            Asserting party: the Azure subscription the organization is bound to.

            - `type: optional "azure"`

              default: azure

            - `subscription_id: string`

          - `Gcp object`

            Asserting party: the GCP project the organization is bound to.

            - `type: optional "gcp"`

              default: gcp

            - `project_number: string`

          - `Oidc object`

            Asserting party: a customer-registered OIDC federation issuer.

            - `type: optional "oidc"`

              default: oidc

            - `issuer: optional string or null`

              The federation issuer's URL. Null when the presented credential failed verification.

        - `ip_address: optional string or null`

        - `subject: optional string or null`

          The provider's verified identifier for the caller; its form depends on the provider.

        - `user_agent: optional string or null`

      - `AttestedDeviceActor object`

        An attested mobile device authenticated via Apple App Attest.

        - `type: optional "attested_device_actor"`

          default: attested_device_actor

        - `external_client_id: string`

        - `kid_hash: string`

        - `ip_address: optional string or null`

        - `user_agent: optional string or null`

    - `user_id: string`

      Tagged ID of the updated member

    - `workspace_id: string`

      Tagged ID of the workspace

    - `id: optional string`

      Unique identifier for the activity e.g. 'activity_abcd1234'

    - `created_at: optional string`

      When this activity occurred.

      format: date-time

    - `organization_id: optional string or null`

      Organization ID this activity is associated with

    - `organization_uuid: optional string or null`

      Organization UUID where the activity occurred. Null when the activity is not tied to an organization (for example, login and logout events or calls to the Compliance API).

    - `updates: optional array of object`

      The field-level changes applied in this update

      - `type: "unspecified" or "workspace_role"`

        The workspace member field that changed

        - `"unspecified"`

        - `"workspace_role"`

      - `current_value: string`

        Field value immediately after this change

      - `previous_value: string`

        Field value immediately before this change

  - `PlatformWorkspaceMemberViewed object`

    A workspace member was viewed.

    - `type: optional "platform_workspace_member_viewed"`

      default: platform_workspace_member_viewed

    - `actor: APIActor or UserActor or UnauthenticatedUserActor or 9 more`

      - `APIActor object`

        - `type: optional "api_actor"`

          default: api_actor

        - `api_key_id: string`

        - `ip_address: string`

        - `user_agent: string`

      - `UserActor object`

        - `type: optional "user_actor"`

          default: user_actor

        - `email_address: string`

          format: email

        - `ip_address: string`

        - `user_agent: string`

        - `user_id: string`

      - `UnauthenticatedUserActor object`

        - `type: optional "unauthenticated_user_actor"`

          default: unauthenticated_user_actor

        - `ip_address: string`

        - `user_agent: string`

        - `unauthenticated_email_address: optional string or null`

          format: email

      - `AnthropicActor object`

        - `type: optional "anthropic_actor"`

          default: anthropic_actor

        - `email_address: optional string or null`

          format: email

      - `SystemActor object`

        Automated background processing performed by Anthropic systems, acting
        without a user or customer credential.

        - `type: optional "system_actor"`

          default: system_actor

        - `service: optional string or null`

          Name of the automated process that performed the action, when known.

      - `AgentActor object`

        An agent acting under its own identity rather than a user's.

        - `type: optional "agent_actor"`

          default: agent_actor

        - `agent_id: string`

          The agent's ID, such as "cagt_01HX...".

      - `AdminAPIKeyActor object`

        - `type: optional "admin_api_key_actor"`

          default: admin_api_key_actor

        - `admin_api_key_id: string`

        - `ip_address: string`

        - `user_agent: string`

      - `ServiceAccountActor object`

        - `type: optional "service_account_actor"`

          default: service_account_actor

        - `ip_address: string`

        - `service_account_id: string`

        - `user_agent: string`

      - `ScimDirectorySyncActor object`

        - `type: optional "scim_directory_sync_actor"`

          default: scim_directory_sync_actor

        - `directory_id: string`

        - `workos_event_id: string`

        - `idp_connection_type: optional string or null`

      - `FederatedIdentityActor object`

        A federated external workload authenticated via a verified OIDC token.

        Carries the verified issuer, subject, and audience claims from the
        presented JWT.

        - `type: optional "federated_identity_actor"`

          default: federated_identity_actor

        - `issuer: string`

        - `subject: string`

        - `audience: optional array of string`

        - `ip_address: optional string or null`

        - `user_agent: optional string or null`

      - `FederatedActor object`

        An external identity asserted by a trusted provider — a cloud-provider
        gateway or a customer-registered federation issuer — acting without an
        Anthropic-provisioned account or service account.

        - `type: optional "federated_actor"`

          default: federated_actor

        - `provider: Aws or Azure or Gcp or Oidc`

          - `Aws object`

            Asserting party: the AWS account the organization is bound to.

            - `type: optional "aws"`

              default: aws

            - `account_id: string`

            - `signed_principal: string`

              The AWS-signed ARN of the IAM principal that requested the token.

          - `Azure object`

            Asserting party: the Azure subscription the organization is bound to.

            - `type: optional "azure"`

              default: azure

            - `subscription_id: string`

          - `Gcp object`

            Asserting party: the GCP project the organization is bound to.

            - `type: optional "gcp"`

              default: gcp

            - `project_number: string`

          - `Oidc object`

            Asserting party: a customer-registered OIDC federation issuer.

            - `type: optional "oidc"`

              default: oidc

            - `issuer: optional string or null`

              The federation issuer's URL. Null when the presented credential failed verification.

        - `ip_address: optional string or null`

        - `subject: optional string or null`

          The provider's verified identifier for the caller; its form depends on the provider.

        - `user_agent: optional string or null`

      - `AttestedDeviceActor object`

        An attested mobile device authenticated via Apple App Attest.

        - `type: optional "attested_device_actor"`

          default: attested_device_actor

        - `external_client_id: string`

        - `kid_hash: string`

        - `ip_address: optional string or null`

        - `user_agent: optional string or null`

    - `user_id: string`

      Tagged ID of the viewed member

    - `workspace_id: string`

      Tagged ID of the workspace

    - `id: optional string`

      Unique identifier for the activity e.g. 'activity_abcd1234'

    - `created_at: optional string`

      When this activity occurred.

      format: date-time

    - `organization_id: optional string or null`

      Organization ID this activity is associated with

    - `organization_uuid: optional string or null`

      Organization UUID where the activity occurred. Null when the activity is not tied to an organization (for example, login and logout events or calls to the Compliance API).

  - `PlatformWorkspaceMembersListed object`

    Workspace members were listed.

    - `type: optional "platform_workspace_members_listed"`

      default: platform_workspace_members_listed

    - `actor: APIActor or UserActor or UnauthenticatedUserActor or 9 more`

      - `APIActor object`

        - `type: optional "api_actor"`

          default: api_actor

        - `api_key_id: string`

        - `ip_address: string`

        - `user_agent: string`

      - `UserActor object`

        - `type: optional "user_actor"`

          default: user_actor

        - `email_address: string`

          format: email

        - `ip_address: string`

        - `user_agent: string`

        - `user_id: string`

      - `UnauthenticatedUserActor object`

        - `type: optional "unauthenticated_user_actor"`

          default: unauthenticated_user_actor

        - `ip_address: string`

        - `user_agent: string`

        - `unauthenticated_email_address: optional string or null`

          format: email

      - `AnthropicActor object`

        - `type: optional "anthropic_actor"`

          default: anthropic_actor

        - `email_address: optional string or null`

          format: email

      - `SystemActor object`

        Automated background processing performed by Anthropic systems, acting
        without a user or customer credential.

        - `type: optional "system_actor"`

          default: system_actor

        - `service: optional string or null`

          Name of the automated process that performed the action, when known.

      - `AgentActor object`

        An agent acting under its own identity rather than a user's.

        - `type: optional "agent_actor"`

          default: agent_actor

        - `agent_id: string`

          The agent's ID, such as "cagt_01HX...".

      - `AdminAPIKeyActor object`

        - `type: optional "admin_api_key_actor"`

          default: admin_api_key_actor

        - `admin_api_key_id: string`

        - `ip_address: string`

        - `user_agent: string`

      - `ServiceAccountActor object`

        - `type: optional "service_account_actor"`

          default: service_account_actor

        - `ip_address: string`

        - `service_account_id: string`

        - `user_agent: string`

      - `ScimDirectorySyncActor object`

        - `type: optional "scim_directory_sync_actor"`

          default: scim_directory_sync_actor

        - `directory_id: string`

        - `workos_event_id: string`

        - `idp_connection_type: optional string or null`

      - `FederatedIdentityActor object`

        A federated external workload authenticated via a verified OIDC token.

        Carries the verified issuer, subject, and audience claims from the
        presented JWT.

        - `type: optional "federated_identity_actor"`

          default: federated_identity_actor

        - `issuer: string`

        - `subject: string`

        - `audience: optional array of string`

        - `ip_address: optional string or null`

        - `user_agent: optional string or null`

      - `FederatedActor object`

        An external identity asserted by a trusted provider — a cloud-provider
        gateway or a customer-registered federation issuer — acting without an
        Anthropic-provisioned account or service account.

        - `type: optional "federated_actor"`

          default: federated_actor

        - `provider: Aws or Azure or Gcp or Oidc`

          - `Aws object`

            Asserting party: the AWS account the organization is bound to.

            - `type: optional "aws"`

              default: aws

            - `account_id: string`

            - `signed_principal: string`

              The AWS-signed ARN of the IAM principal that requested the token.

          - `Azure object`

            Asserting party: the Azure subscription the organization is bound to.

            - `type: optional "azure"`

              default: azure

            - `subscription_id: string`

          - `Gcp object`

            Asserting party: the GCP project the organization is bound to.

            - `type: optional "gcp"`

              default: gcp

            - `project_number: string`

          - `Oidc object`

            Asserting party: a customer-registered OIDC federation issuer.

            - `type: optional "oidc"`

              default: oidc

            - `issuer: optional string or null`

              The federation issuer's URL. Null when the presented credential failed verification.

        - `ip_address: optional string or null`

        - `subject: optional string or null`

          The provider's verified identifier for the caller; its form depends on the provider.

        - `user_agent: optional string or null`

      - `AttestedDeviceActor object`

        An attested mobile device authenticated via Apple App Attest.

        - `type: optional "attested_device_actor"`

          default: attested_device_actor

        - `external_client_id: string`

        - `kid_hash: string`

        - `ip_address: optional string or null`

        - `user_agent: optional string or null`

    - `workspace_id: string`

      Tagged ID of the workspace

    - `id: optional string`

      Unique identifier for the activity e.g. 'activity_abcd1234'

    - `created_at: optional string`

      When this activity occurred.

      format: date-time

    - `organization_id: optional string or null`

      Organization ID this activity is associated with

    - `organization_uuid: optional string or null`

      Organization UUID where the activity occurred. Null when the activity is not tied to an organization (for example, login and logout events or calls to the Compliance API).

  - `PlatformWorkspaceRateLimitDeleted object`

    A workspace rate limit was deleted.

    - `type: optional "platform_workspace_rate_limit_deleted"`

      default: platform_workspace_rate_limit_deleted

    - `actor: APIActor or UserActor or UnauthenticatedUserActor or 9 more`

      - `APIActor object`

        - `type: optional "api_actor"`

          default: api_actor

        - `api_key_id: string`

        - `ip_address: string`

        - `user_agent: string`

      - `UserActor object`

        - `type: optional "user_actor"`

          default: user_actor

        - `email_address: string`

          format: email

        - `ip_address: string`

        - `user_agent: string`

        - `user_id: string`

      - `UnauthenticatedUserActor object`

        - `type: optional "unauthenticated_user_actor"`

          default: unauthenticated_user_actor

        - `ip_address: string`

        - `user_agent: string`

        - `unauthenticated_email_address: optional string or null`

          format: email

      - `AnthropicActor object`

        - `type: optional "anthropic_actor"`

          default: anthropic_actor

        - `email_address: optional string or null`

          format: email

      - `SystemActor object`

        Automated background processing performed by Anthropic systems, acting
        without a user or customer credential.

        - `type: optional "system_actor"`

          default: system_actor

        - `service: optional string or null`

          Name of the automated process that performed the action, when known.

      - `AgentActor object`

        An agent acting under its own identity rather than a user's.

        - `type: optional "agent_actor"`

          default: agent_actor

        - `agent_id: string`

          The agent's ID, such as "cagt_01HX...".

      - `AdminAPIKeyActor object`

        - `type: optional "admin_api_key_actor"`

          default: admin_api_key_actor

        - `admin_api_key_id: string`

        - `ip_address: string`

        - `user_agent: string`

      - `ServiceAccountActor object`

        - `type: optional "service_account_actor"`

          default: service_account_actor

        - `ip_address: string`

        - `service_account_id: string`

        - `user_agent: string`

      - `ScimDirectorySyncActor object`

        - `type: optional "scim_directory_sync_actor"`

          default: scim_directory_sync_actor

        - `directory_id: string`

        - `workos_event_id: string`

        - `idp_connection_type: optional string or null`

      - `FederatedIdentityActor object`

        A federated external workload authenticated via a verified OIDC token.

        Carries the verified issuer, subject, and audience claims from the
        presented JWT.

        - `type: optional "federated_identity_actor"`

          default: federated_identity_actor

        - `issuer: string`

        - `subject: string`

        - `audience: optional array of string`

        - `ip_address: optional string or null`

        - `user_agent: optional string or null`

      - `FederatedActor object`

        An external identity asserted by a trusted provider — a cloud-provider
        gateway or a customer-registered federation issuer — acting without an
        Anthropic-provisioned account or service account.

        - `type: optional "federated_actor"`

          default: federated_actor

        - `provider: Aws or Azure or Gcp or Oidc`

          - `Aws object`

            Asserting party: the AWS account the organization is bound to.

            - `type: optional "aws"`

              default: aws

            - `account_id: string`

            - `signed_principal: string`

              The AWS-signed ARN of the IAM principal that requested the token.

          - `Azure object`

            Asserting party: the Azure subscription the organization is bound to.

            - `type: optional "azure"`

              default: azure

            - `subscription_id: string`

          - `Gcp object`

            Asserting party: the GCP project the organization is bound to.

            - `type: optional "gcp"`

              default: gcp

            - `project_number: string`

          - `Oidc object`

            Asserting party: a customer-registered OIDC federation issuer.

            - `type: optional "oidc"`

              default: oidc

            - `issuer: optional string or null`

              The federation issuer's URL. Null when the presented credential failed verification.

        - `ip_address: optional string or null`

        - `subject: optional string or null`

          The provider's verified identifier for the caller; its form depends on the provider.

        - `user_agent: optional string or null`

      - `AttestedDeviceActor object`

        An attested mobile device authenticated via Apple App Attest.

        - `type: optional "attested_device_actor"`

          default: attested_device_actor

        - `external_client_id: string`

        - `kid_hash: string`

        - `ip_address: optional string or null`

        - `user_agent: optional string or null`

    - `limiter_type: string`

      Type of rate limiter

    - `model_group: string`

      Model group the rate limit applied to

    - `workspace_id: string`

      Tagged ID of the workspace

    - `id: optional string`

      Unique identifier for the activity e.g. 'activity_abcd1234'

    - `created_at: optional string`

      When this activity occurred.

      format: date-time

    - `organization_id: optional string or null`

      Organization ID this activity is associated with

    - `organization_uuid: optional string or null`

      Organization UUID where the activity occurred. Null when the activity is not tied to an organization (for example, login and logout events or calls to the Compliance API).

  - `PlatformWorkspaceRateLimitUpdated object`

    A workspace rate limit was created or updated.

    - `type: optional "platform_workspace_rate_limit_updated"`

      default: platform_workspace_rate_limit_updated

    - `actor: APIActor or UserActor or UnauthenticatedUserActor or 9 more`

      - `APIActor object`

        - `type: optional "api_actor"`

          default: api_actor

        - `api_key_id: string`

        - `ip_address: string`

        - `user_agent: string`

      - `UserActor object`

        - `type: optional "user_actor"`

          default: user_actor

        - `email_address: string`

          format: email

        - `ip_address: string`

        - `user_agent: string`

        - `user_id: string`

      - `UnauthenticatedUserActor object`

        - `type: optional "unauthenticated_user_actor"`

          default: unauthenticated_user_actor

        - `ip_address: string`

        - `user_agent: string`

        - `unauthenticated_email_address: optional string or null`

          format: email

      - `AnthropicActor object`

        - `type: optional "anthropic_actor"`

          default: anthropic_actor

        - `email_address: optional string or null`

          format: email

      - `SystemActor object`

        Automated background processing performed by Anthropic systems, acting
        without a user or customer credential.

        - `type: optional "system_actor"`

          default: system_actor

        - `service: optional string or null`

          Name of the automated process that performed the action, when known.

      - `AgentActor object`

        An agent acting under its own identity rather than a user's.

        - `type: optional "agent_actor"`

          default: agent_actor

        - `agent_id: string`

          The agent's ID, such as "cagt_01HX...".

      - `AdminAPIKeyActor object`

        - `type: optional "admin_api_key_actor"`

          default: admin_api_key_actor

        - `admin_api_key_id: string`

        - `ip_address: string`

        - `user_agent: string`

      - `ServiceAccountActor object`

        - `type: optional "service_account_actor"`

          default: service_account_actor

        - `ip_address: string`

        - `service_account_id: string`

        - `user_agent: string`

      - `ScimDirectorySyncActor object`

        - `type: optional "scim_directory_sync_actor"`

          default: scim_directory_sync_actor

        - `directory_id: string`

        - `workos_event_id: string`

        - `idp_connection_type: optional string or null`

      - `FederatedIdentityActor object`

        A federated external workload authenticated via a verified OIDC token.

        Carries the verified issuer, subject, and audience claims from the
        presented JWT.

        - `type: optional "federated_identity_actor"`

          default: federated_identity_actor

        - `issuer: string`

        - `subject: string`

        - `audience: optional array of string`

        - `ip_address: optional string or null`

        - `user_agent: optional string or null`

      - `FederatedActor object`

        An external identity asserted by a trusted provider — a cloud-provider
        gateway or a customer-registered federation issuer — acting without an
        Anthropic-provisioned account or service account.

        - `type: optional "federated_actor"`

          default: federated_actor

        - `provider: Aws or Azure or Gcp or Oidc`

          - `Aws object`

            Asserting party: the AWS account the organization is bound to.

            - `type: optional "aws"`

              default: aws

            - `account_id: string`

            - `signed_principal: string`

              The AWS-signed ARN of the IAM principal that requested the token.

          - `Azure object`

            Asserting party: the Azure subscription the organization is bound to.

            - `type: optional "azure"`

              default: azure

            - `subscription_id: string`

          - `Gcp object`

            Asserting party: the GCP project the organization is bound to.

            - `type: optional "gcp"`

              default: gcp

            - `project_number: string`

          - `Oidc object`

            Asserting party: a customer-registered OIDC federation issuer.

            - `type: optional "oidc"`

              default: oidc

            - `issuer: optional string or null`

              The federation issuer's URL. Null when the presented credential failed verification.

        - `ip_address: optional string or null`

        - `subject: optional string or null`

          The provider's verified identifier for the caller; its form depends on the provider.

        - `user_agent: optional string or null`

      - `AttestedDeviceActor object`

        An attested mobile device authenticated via Apple App Attest.

        - `type: optional "attested_device_actor"`

          default: attested_device_actor

        - `external_client_id: string`

        - `kid_hash: string`

        - `ip_address: optional string or null`

        - `user_agent: optional string or null`

    - `limiter_type: string`

      Type of rate limiter

    - `model_group: string`

      Model group the rate limit applies to

    - `value: number`

      New rate limit value

    - `workspace_id: string`

      Tagged ID of the workspace

    - `id: optional string`

      Unique identifier for the activity e.g. 'activity_abcd1234'

    - `created_at: optional string`

      When this activity occurred.

      format: date-time

    - `organization_id: optional string or null`

      Organization ID this activity is associated with

    - `organization_uuid: optional string or null`

      Organization UUID where the activity occurred. Null when the activity is not tied to an organization (for example, login and logout events or calls to the Compliance API).

  - `PlatformWorkspaceUpdated object`

    A workspace was updated.

    - `type: optional "platform_workspace_updated"`

      default: platform_workspace_updated

    - `actor: APIActor or UserActor or UnauthenticatedUserActor or 9 more`

      - `APIActor object`

        - `type: optional "api_actor"`

          default: api_actor

        - `api_key_id: string`

        - `ip_address: string`

        - `user_agent: string`

      - `UserActor object`

        - `type: optional "user_actor"`

          default: user_actor

        - `email_address: string`

          format: email

        - `ip_address: string`

        - `user_agent: string`

        - `user_id: string`

      - `UnauthenticatedUserActor object`

        - `type: optional "unauthenticated_user_actor"`

          default: unauthenticated_user_actor

        - `ip_address: string`

        - `user_agent: string`

        - `unauthenticated_email_address: optional string or null`

          format: email

      - `AnthropicActor object`

        - `type: optional "anthropic_actor"`

          default: anthropic_actor

        - `email_address: optional string or null`

          format: email

      - `SystemActor object`

        Automated background processing performed by Anthropic systems, acting
        without a user or customer credential.

        - `type: optional "system_actor"`

          default: system_actor

        - `service: optional string or null`

          Name of the automated process that performed the action, when known.

      - `AgentActor object`

        An agent acting under its own identity rather than a user's.

        - `type: optional "agent_actor"`

          default: agent_actor

        - `agent_id: string`

          The agent's ID, such as "cagt_01HX...".

      - `AdminAPIKeyActor object`

        - `type: optional "admin_api_key_actor"`

          default: admin_api_key_actor

        - `admin_api_key_id: string`

        - `ip_address: string`

        - `user_agent: string`

      - `ServiceAccountActor object`

        - `type: optional "service_account_actor"`

          default: service_account_actor

        - `ip_address: string`

        - `service_account_id: string`

        - `user_agent: string`

      - `ScimDirectorySyncActor object`

        - `type: optional "scim_directory_sync_actor"`

          default: scim_directory_sync_actor

        - `directory_id: string`

        - `workos_event_id: string`

        - `idp_connection_type: optional string or null`

      - `FederatedIdentityActor object`

        A federated external workload authenticated via a verified OIDC token.

        Carries the verified issuer, subject, and audience claims from the
        presented JWT.

        - `type: optional "federated_identity_actor"`

          default: federated_identity_actor

        - `issuer: string`

        - `subject: string`

        - `audience: optional array of string`

        - `ip_address: optional string or null`

        - `user_agent: optional string or null`

      - `FederatedActor object`

        An external identity asserted by a trusted provider — a cloud-provider
        gateway or a customer-registered federation issuer — acting without an
        Anthropic-provisioned account or service account.

        - `type: optional "federated_actor"`

          default: federated_actor

        - `provider: Aws or Azure or Gcp or Oidc`

          - `Aws object`

            Asserting party: the AWS account the organization is bound to.

            - `type: optional "aws"`

              default: aws

            - `account_id: string`

            - `signed_principal: string`

              The AWS-signed ARN of the IAM principal that requested the token.

          - `Azure object`

            Asserting party: the Azure subscription the organization is bound to.

            - `type: optional "azure"`

              default: azure

            - `subscription_id: string`

          - `Gcp object`

            Asserting party: the GCP project the organization is bound to.

            - `type: optional "gcp"`

              default: gcp

            - `project_number: string`

          - `Oidc object`

            Asserting party: a customer-registered OIDC federation issuer.

            - `type: optional "oidc"`

              default: oidc

            - `issuer: optional string or null`

              The federation issuer's URL. Null when the presented credential failed verification.

        - `ip_address: optional string or null`

        - `subject: optional string or null`

          The provider's verified identifier for the caller; its form depends on the provider.

        - `user_agent: optional string or null`

      - `AttestedDeviceActor object`

        An attested mobile device authenticated via Apple App Attest.

        - `type: optional "attested_device_actor"`

          default: attested_device_actor

        - `external_client_id: string`

        - `kid_hash: string`

        - `ip_address: optional string or null`

        - `user_agent: optional string or null`

    - `workspace_id: string`

      Tagged ID of the updated workspace

    - `id: optional string`

      Unique identifier for the activity e.g. 'activity_abcd1234'

    - `created_at: optional string`

      When this activity occurred.

      format: date-time

    - `organization_id: optional string or null`

      Organization ID this activity is associated with

    - `organization_uuid: optional string or null`

      Organization UUID where the activity occurred. Null when the activity is not tied to an organization (for example, login and logout events or calls to the Compliance API).

    - `updates: optional array of object`

      The field-level changes applied in this update

      - `type: "allowed_inference_geos" or "default_inference_geo" or "display_color" or 9 more`

        The workspace field that changed. The types that start with `max_` are limits, and an empty value means that the workspace has no such limit.

        - `"allowed_inference_geos"`

        - `"default_inference_geo"`

        - `"display_color"`

        - `"external_key_config_id"`

        - `"inference_data_retention"`

        - `"max_api_key_age_hours"`

        - `"max_api_keys"`

        - `"max_members"`

        - `"max_oauth_apps"`

        - `"name"`

        - `"tag_count"`

        - `"unspecified"`

      - `current_value: string`

        Field value immediately after this change. For tag_count, the number of tags as a decimal string; tag keys and values are never recorded.

      - `previous_value: string`

        Field value immediately before this change. For tag_count, the number of tags as a decimal string; tag keys and values are never recorded.

  - `PlatformWorkspaceUserProfileAttached object`

    A user profile was attached to a workspace, so that inference requests served by the workspace must name that profile.

    - `type: optional "platform_workspace_user_profile_attached"`

      default: platform_workspace_user_profile_attached

    - `actor: APIActor or UserActor or UnauthenticatedUserActor or 9 more`

      - `APIActor object`

        - `type: optional "api_actor"`

          default: api_actor

        - `api_key_id: string`

        - `ip_address: string`

        - `user_agent: string`

      - `UserActor object`

        - `type: optional "user_actor"`

          default: user_actor

        - `email_address: string`

          format: email

        - `ip_address: string`

        - `user_agent: string`

        - `user_id: string`

      - `UnauthenticatedUserActor object`

        - `type: optional "unauthenticated_user_actor"`

          default: unauthenticated_user_actor

        - `ip_address: string`

        - `user_agent: string`

        - `unauthenticated_email_address: optional string or null`

          format: email

      - `AnthropicActor object`

        - `type: optional "anthropic_actor"`

          default: anthropic_actor

        - `email_address: optional string or null`

          format: email

      - `SystemActor object`

        Automated background processing performed by Anthropic systems, acting
        without a user or customer credential.

        - `type: optional "system_actor"`

          default: system_actor

        - `service: optional string or null`

          Name of the automated process that performed the action, when known.

      - `AgentActor object`

        An agent acting under its own identity rather than a user's.

        - `type: optional "agent_actor"`

          default: agent_actor

        - `agent_id: string`

          The agent's ID, such as "cagt_01HX...".

      - `AdminAPIKeyActor object`

        - `type: optional "admin_api_key_actor"`

          default: admin_api_key_actor

        - `admin_api_key_id: string`

        - `ip_address: string`

        - `user_agent: string`

      - `ServiceAccountActor object`

        - `type: optional "service_account_actor"`

          default: service_account_actor

        - `ip_address: string`

        - `service_account_id: string`

        - `user_agent: string`

      - `ScimDirectorySyncActor object`

        - `type: optional "scim_directory_sync_actor"`

          default: scim_directory_sync_actor

        - `directory_id: string`

        - `workos_event_id: string`

        - `idp_connection_type: optional string or null`

      - `FederatedIdentityActor object`

        A federated external workload authenticated via a verified OIDC token.

        Carries the verified issuer, subject, and audience claims from the
        presented JWT.

        - `type: optional "federated_identity_actor"`

          default: federated_identity_actor

        - `issuer: string`

        - `subject: string`

        - `audience: optional array of string`

        - `ip_address: optional string or null`

        - `user_agent: optional string or null`

      - `FederatedActor object`

        An external identity asserted by a trusted provider — a cloud-provider
        gateway or a customer-registered federation issuer — acting without an
        Anthropic-provisioned account or service account.

        - `type: optional "federated_actor"`

          default: federated_actor

        - `provider: Aws or Azure or Gcp or Oidc`

          - `Aws object`

            Asserting party: the AWS account the organization is bound to.

            - `type: optional "aws"`

              default: aws

            - `account_id: string`

            - `signed_principal: string`

              The AWS-signed ARN of the IAM principal that requested the token.

          - `Azure object`

            Asserting party: the Azure subscription the organization is bound to.

            - `type: optional "azure"`

              default: azure

            - `subscription_id: string`

          - `Gcp object`

            Asserting party: the GCP project the organization is bound to.

            - `type: optional "gcp"`

              default: gcp

            - `project_number: string`

          - `Oidc object`

            Asserting party: a customer-registered OIDC federation issuer.

            - `type: optional "oidc"`

              default: oidc

            - `issuer: optional string or null`

              The federation issuer's URL. Null when the presented credential failed verification.

        - `ip_address: optional string or null`

        - `subject: optional string or null`

          The provider's verified identifier for the caller; its form depends on the provider.

        - `user_agent: optional string or null`

      - `AttestedDeviceActor object`

        An attested mobile device authenticated via Apple App Attest.

        - `type: optional "attested_device_actor"`

          default: attested_device_actor

        - `external_client_id: string`

        - `kid_hash: string`

        - `ip_address: optional string or null`

        - `user_agent: optional string or null`

    - `user_profile_id: string`

      Tagged ID of the attached user profile

    - `workspace_id: string`

      Tagged ID of the workspace

    - `id: optional string`

      Unique identifier for the activity e.g. 'activity_abcd1234'

    - `created_at: optional string`

      When this activity occurred.

      format: date-time

    - `organization_id: optional string or null`

      Organization ID this activity is associated with

    - `organization_uuid: optional string or null`

      Organization UUID where the activity occurred. Null when the activity is not tied to an organization (for example, login and logout events or calls to the Compliance API).

  - `ClaudePluginCreated object`

    Plugin was created.

    - `type: optional "claude_plugin_created"`

      default: claude_plugin_created

    - `actor: APIActor or UserActor or UnauthenticatedUserActor or 9 more`

      - `APIActor object`

        - `type: optional "api_actor"`

          default: api_actor

        - `api_key_id: string`

        - `ip_address: string`

        - `user_agent: string`

      - `UserActor object`

        - `type: optional "user_actor"`

          default: user_actor

        - `email_address: string`

          format: email

        - `ip_address: string`

        - `user_agent: string`

        - `user_id: string`

      - `UnauthenticatedUserActor object`

        - `type: optional "unauthenticated_user_actor"`

          default: unauthenticated_user_actor

        - `ip_address: string`

        - `user_agent: string`

        - `unauthenticated_email_address: optional string or null`

          format: email

      - `AnthropicActor object`

        - `type: optional "anthropic_actor"`

          default: anthropic_actor

        - `email_address: optional string or null`

          format: email

      - `SystemActor object`

        Automated background processing performed by Anthropic systems, acting
        without a user or customer credential.

        - `type: optional "system_actor"`

          default: system_actor

        - `service: optional string or null`

          Name of the automated process that performed the action, when known.

      - `AgentActor object`

        An agent acting under its own identity rather than a user's.

        - `type: optional "agent_actor"`

          default: agent_actor

        - `agent_id: string`

          The agent's ID, such as "cagt_01HX...".

      - `AdminAPIKeyActor object`

        - `type: optional "admin_api_key_actor"`

          default: admin_api_key_actor

        - `admin_api_key_id: string`

        - `ip_address: string`

        - `user_agent: string`

      - `ServiceAccountActor object`

        - `type: optional "service_account_actor"`

          default: service_account_actor

        - `ip_address: string`

        - `service_account_id: string`

        - `user_agent: string`

      - `ScimDirectorySyncActor object`

        - `type: optional "scim_directory_sync_actor"`

          default: scim_directory_sync_actor

        - `directory_id: string`

        - `workos_event_id: string`

        - `idp_connection_type: optional string or null`

      - `FederatedIdentityActor object`

        A federated external workload authenticated via a verified OIDC token.

        Carries the verified issuer, subject, and audience claims from the
        presented JWT.

        - `type: optional "federated_identity_actor"`

          default: federated_identity_actor

        - `issuer: string`

        - `subject: string`

        - `audience: optional array of string`

        - `ip_address: optional string or null`

        - `user_agent: optional string or null`

      - `FederatedActor object`

        An external identity asserted by a trusted provider — a cloud-provider
        gateway or a customer-registered federation issuer — acting without an
        Anthropic-provisioned account or service account.

        - `type: optional "federated_actor"`

          default: federated_actor

        - `provider: Aws or Azure or Gcp or Oidc`

          - `Aws object`

            Asserting party: the AWS account the organization is bound to.

            - `type: optional "aws"`

              default: aws

            - `account_id: string`

            - `signed_principal: string`

              The AWS-signed ARN of the IAM principal that requested the token.

          - `Azure object`

            Asserting party: the Azure subscription the organization is bound to.

            - `type: optional "azure"`

              default: azure

            - `subscription_id: string`

          - `Gcp object`

            Asserting party: the GCP project the organization is bound to.

            - `type: optional "gcp"`

              default: gcp

            - `project_number: string`

          - `Oidc object`

            Asserting party: a customer-registered OIDC federation issuer.

            - `type: optional "oidc"`

              default: oidc

            - `issuer: optional string or null`

              The federation issuer's URL. Null when the presented credential failed verification.

        - `ip_address: optional string or null`

        - `subject: optional string or null`

          The provider's verified identifier for the caller; its form depends on the provider.

        - `user_agent: optional string or null`

      - `AttestedDeviceActor object`

        An attested mobile device authenticated via Apple App Attest.

        - `type: optional "attested_device_actor"`

          default: attested_device_actor

        - `external_client_id: string`

        - `kid_hash: string`

        - `ip_address: optional string or null`

        - `user_agent: optional string or null`

    - `id: optional string`

      Unique identifier for the activity e.g. 'activity_abcd1234'

    - `created_at: optional string`

      When this activity occurred.

      format: date-time

    - `organization_id: optional string or null`

      Organization ID this activity is associated with

    - `organization_uuid: optional string or null`

      Organization UUID where the activity occurred. Null when the activity is not tied to an organization (for example, login and logout events or calls to the Compliance API).

    - `plugin_id: optional string or null`

    - `plugin_name: optional string or null`

  - `ClaudePluginDeleted object`

    Plugin was deleted.

    - `type: optional "claude_plugin_deleted"`

      default: claude_plugin_deleted

    - `actor: APIActor or UserActor or UnauthenticatedUserActor or 9 more`

      - `APIActor object`

        - `type: optional "api_actor"`

          default: api_actor

        - `api_key_id: string`

        - `ip_address: string`

        - `user_agent: string`

      - `UserActor object`

        - `type: optional "user_actor"`

          default: user_actor

        - `email_address: string`

          format: email

        - `ip_address: string`

        - `user_agent: string`

        - `user_id: string`

      - `UnauthenticatedUserActor object`

        - `type: optional "unauthenticated_user_actor"`

          default: unauthenticated_user_actor

        - `ip_address: string`

        - `user_agent: string`

        - `unauthenticated_email_address: optional string or null`

          format: email

      - `AnthropicActor object`

        - `type: optional "anthropic_actor"`

          default: anthropic_actor

        - `email_address: optional string or null`

          format: email

      - `SystemActor object`

        Automated background processing performed by Anthropic systems, acting
        without a user or customer credential.

        - `type: optional "system_actor"`

          default: system_actor

        - `service: optional string or null`

          Name of the automated process that performed the action, when known.

      - `AgentActor object`

        An agent acting under its own identity rather than a user's.

        - `type: optional "agent_actor"`

          default: agent_actor

        - `agent_id: string`

          The agent's ID, such as "cagt_01HX...".

      - `AdminAPIKeyActor object`

        - `type: optional "admin_api_key_actor"`

          default: admin_api_key_actor

        - `admin_api_key_id: string`

        - `ip_address: string`

        - `user_agent: string`

      - `ServiceAccountActor object`

        - `type: optional "service_account_actor"`

          default: service_account_actor

        - `ip_address: string`

        - `service_account_id: string`

        - `user_agent: string`

      - `ScimDirectorySyncActor object`

        - `type: optional "scim_directory_sync_actor"`

          default: scim_directory_sync_actor

        - `directory_id: string`

        - `workos_event_id: string`

        - `idp_connection_type: optional string or null`

      - `FederatedIdentityActor object`

        A federated external workload authenticated via a verified OIDC token.

        Carries the verified issuer, subject, and audience claims from the
        presented JWT.

        - `type: optional "federated_identity_actor"`

          default: federated_identity_actor

        - `issuer: string`

        - `subject: string`

        - `audience: optional array of string`

        - `ip_address: optional string or null`

        - `user_agent: optional string or null`

      - `FederatedActor object`

        An external identity asserted by a trusted provider — a cloud-provider
        gateway or a customer-registered federation issuer — acting without an
        Anthropic-provisioned account or service account.

        - `type: optional "federated_actor"`

          default: federated_actor

        - `provider: Aws or Azure or Gcp or Oidc`

          - `Aws object`

            Asserting party: the AWS account the organization is bound to.

            - `type: optional "aws"`

              default: aws

            - `account_id: string`

            - `signed_principal: string`

              The AWS-signed ARN of the IAM principal that requested the token.

          - `Azure object`

            Asserting party: the Azure subscription the organization is bound to.

            - `type: optional "azure"`

              default: azure

            - `subscription_id: string`

          - `Gcp object`

            Asserting party: the GCP project the organization is bound to.

            - `type: optional "gcp"`

              default: gcp

            - `project_number: string`

          - `Oidc object`

            Asserting party: a customer-registered OIDC federation issuer.

            - `type: optional "oidc"`

              default: oidc

            - `issuer: optional string or null`

              The federation issuer's URL. Null when the presented credential failed verification.

        - `ip_address: optional string or null`

        - `subject: optional string or null`

          The provider's verified identifier for the caller; its form depends on the provider.

        - `user_agent: optional string or null`

      - `AttestedDeviceActor object`

        An attested mobile device authenticated via Apple App Attest.

        - `type: optional "attested_device_actor"`

          default: attested_device_actor

        - `external_client_id: string`

        - `kid_hash: string`

        - `ip_address: optional string or null`

        - `user_agent: optional string or null`

    - `id: optional string`

      Unique identifier for the activity e.g. 'activity_abcd1234'

    - `created_at: optional string`

      When this activity occurred.

      format: date-time

    - `organization_id: optional string or null`

      Organization ID this activity is associated with

    - `organization_uuid: optional string or null`

      Organization UUID where the activity occurred. Null when the activity is not tied to an organization (for example, login and logout events or calls to the Compliance API).

    - `plugin_id: optional string or null`

    - `plugin_name: optional string or null`

  - `ClaudePluginDisabled object`

    User disabled a plugin for their account.

    - `type: optional "claude_plugin_disabled"`

      default: claude_plugin_disabled

    - `actor: APIActor or UserActor or UnauthenticatedUserActor or 9 more`

      - `APIActor object`

        - `type: optional "api_actor"`

          default: api_actor

        - `api_key_id: string`

        - `ip_address: string`

        - `user_agent: string`

      - `UserActor object`

        - `type: optional "user_actor"`

          default: user_actor

        - `email_address: string`

          format: email

        - `ip_address: string`

        - `user_agent: string`

        - `user_id: string`

      - `UnauthenticatedUserActor object`

        - `type: optional "unauthenticated_user_actor"`

          default: unauthenticated_user_actor

        - `ip_address: string`

        - `user_agent: string`

        - `unauthenticated_email_address: optional string or null`

          format: email

      - `AnthropicActor object`

        - `type: optional "anthropic_actor"`

          default: anthropic_actor

        - `email_address: optional string or null`

          format: email

      - `SystemActor object`

        Automated background processing performed by Anthropic systems, acting
        without a user or customer credential.

        - `type: optional "system_actor"`

          default: system_actor

        - `service: optional string or null`

          Name of the automated process that performed the action, when known.

      - `AgentActor object`

        An agent acting under its own identity rather than a user's.

        - `type: optional "agent_actor"`

          default: agent_actor

        - `agent_id: string`

          The agent's ID, such as "cagt_01HX...".

      - `AdminAPIKeyActor object`

        - `type: optional "admin_api_key_actor"`

          default: admin_api_key_actor

        - `admin_api_key_id: string`

        - `ip_address: string`

        - `user_agent: string`

      - `ServiceAccountActor object`

        - `type: optional "service_account_actor"`

          default: service_account_actor

        - `ip_address: string`

        - `service_account_id: string`

        - `user_agent: string`

      - `ScimDirectorySyncActor object`

        - `type: optional "scim_directory_sync_actor"`

          default: scim_directory_sync_actor

        - `directory_id: string`

        - `workos_event_id: string`

        - `idp_connection_type: optional string or null`

      - `FederatedIdentityActor object`

        A federated external workload authenticated via a verified OIDC token.

        Carries the verified issuer, subject, and audience claims from the
        presented JWT.

        - `type: optional "federated_identity_actor"`

          default: federated_identity_actor

        - `issuer: string`

        - `subject: string`

        - `audience: optional array of string`

        - `ip_address: optional string or null`

        - `user_agent: optional string or null`

      - `FederatedActor object`

        An external identity asserted by a trusted provider — a cloud-provider
        gateway or a customer-registered federation issuer — acting without an
        Anthropic-provisioned account or service account.

        - `type: optional "federated_actor"`

          default: federated_actor

        - `provider: Aws or Azure or Gcp or Oidc`

          - `Aws object`

            Asserting party: the AWS account the organization is bound to.

            - `type: optional "aws"`

              default: aws

            - `account_id: string`

            - `signed_principal: string`

              The AWS-signed ARN of the IAM principal that requested the token.

          - `Azure object`

            Asserting party: the Azure subscription the organization is bound to.

            - `type: optional "azure"`

              default: azure

            - `subscription_id: string`

          - `Gcp object`

            Asserting party: the GCP project the organization is bound to.

            - `type: optional "gcp"`

              default: gcp

            - `project_number: string`

          - `Oidc object`

            Asserting party: a customer-registered OIDC federation issuer.

            - `type: optional "oidc"`

              default: oidc

            - `issuer: optional string or null`

              The federation issuer's URL. Null when the presented credential failed verification.

        - `ip_address: optional string or null`

        - `subject: optional string or null`

          The provider's verified identifier for the caller; its form depends on the provider.

        - `user_agent: optional string or null`

      - `AttestedDeviceActor object`

        An attested mobile device authenticated via Apple App Attest.

        - `type: optional "attested_device_actor"`

          default: attested_device_actor

        - `external_client_id: string`

        - `kid_hash: string`

        - `ip_address: optional string or null`

        - `user_agent: optional string or null`

    - `id: optional string`

      Unique identifier for the activity e.g. 'activity_abcd1234'

    - `created_at: optional string`

      When this activity occurred.

      format: date-time

    - `marketplace_id: optional string or null`

      Identifier of the marketplace the plugin was installed from.

    - `organization_id: optional string or null`

      Organization ID this activity is associated with

    - `organization_uuid: optional string or null`

      Organization UUID where the activity occurred. Null when the activity is not tied to an organization (for example, login and logout events or calls to the Compliance API).

    - `plugin_id: optional string or null`

      Identifier of the plugin that was disabled.

    - `plugin_name: optional string or null`

      Name of the plugin that was disabled.

  - `ClaudePluginEnabled object`

    User enabled a plugin for their account.

    - `type: optional "claude_plugin_enabled"`

      default: claude_plugin_enabled

    - `actor: APIActor or UserActor or UnauthenticatedUserActor or 9 more`

      - `APIActor object`

        - `type: optional "api_actor"`

          default: api_actor

        - `api_key_id: string`

        - `ip_address: string`

        - `user_agent: string`

      - `UserActor object`

        - `type: optional "user_actor"`

          default: user_actor

        - `email_address: string`

          format: email

        - `ip_address: string`

        - `user_agent: string`

        - `user_id: string`

      - `UnauthenticatedUserActor object`

        - `type: optional "unauthenticated_user_actor"`

          default: unauthenticated_user_actor

        - `ip_address: string`

        - `user_agent: string`

        - `unauthenticated_email_address: optional string or null`

          format: email

      - `AnthropicActor object`

        - `type: optional "anthropic_actor"`

          default: anthropic_actor

        - `email_address: optional string or null`

          format: email

      - `SystemActor object`

        Automated background processing performed by Anthropic systems, acting
        without a user or customer credential.

        - `type: optional "system_actor"`

          default: system_actor

        - `service: optional string or null`

          Name of the automated process that performed the action, when known.

      - `AgentActor object`

        An agent acting under its own identity rather than a user's.

        - `type: optional "agent_actor"`

          default: agent_actor

        - `agent_id: string`

          The agent's ID, such as "cagt_01HX...".

      - `AdminAPIKeyActor object`

        - `type: optional "admin_api_key_actor"`

          default: admin_api_key_actor

        - `admin_api_key_id: string`

        - `ip_address: string`

        - `user_agent: string`

      - `ServiceAccountActor object`

        - `type: optional "service_account_actor"`

          default: service_account_actor

        - `ip_address: string`

        - `service_account_id: string`

        - `user_agent: string`

      - `ScimDirectorySyncActor object`

        - `type: optional "scim_directory_sync_actor"`

          default: scim_directory_sync_actor

        - `directory_id: string`

        - `workos_event_id: string`

        - `idp_connection_type: optional string or null`

      - `FederatedIdentityActor object`

        A federated external workload authenticated via a verified OIDC token.

        Carries the verified issuer, subject, and audience claims from the
        presented JWT.

        - `type: optional "federated_identity_actor"`

          default: federated_identity_actor

        - `issuer: string`

        - `subject: string`

        - `audience: optional array of string`

        - `ip_address: optional string or null`

        - `user_agent: optional string or null`

      - `FederatedActor object`

        An external identity asserted by a trusted provider — a cloud-provider
        gateway or a customer-registered federation issuer — acting without an
        Anthropic-provisioned account or service account.

        - `type: optional "federated_actor"`

          default: federated_actor

        - `provider: Aws or Azure or Gcp or Oidc`

          - `Aws object`

            Asserting party: the AWS account the organization is bound to.

            - `type: optional "aws"`

              default: aws

            - `account_id: string`

            - `signed_principal: string`

              The AWS-signed ARN of the IAM principal that requested the token.

          - `Azure object`

            Asserting party: the Azure subscription the organization is bound to.

            - `type: optional "azure"`

              default: azure

            - `subscription_id: string`

          - `Gcp object`

            Asserting party: the GCP project the organization is bound to.

            - `type: optional "gcp"`

              default: gcp

            - `project_number: string`

          - `Oidc object`

            Asserting party: a customer-registered OIDC federation issuer.

            - `type: optional "oidc"`

              default: oidc

            - `issuer: optional string or null`

              The federation issuer's URL. Null when the presented credential failed verification.

        - `ip_address: optional string or null`

        - `subject: optional string or null`

          The provider's verified identifier for the caller; its form depends on the provider.

        - `user_agent: optional string or null`

      - `AttestedDeviceActor object`

        An attested mobile device authenticated via Apple App Attest.

        - `type: optional "attested_device_actor"`

          default: attested_device_actor

        - `external_client_id: string`

        - `kid_hash: string`

        - `ip_address: optional string or null`

        - `user_agent: optional string or null`

    - `id: optional string`

      Unique identifier for the activity e.g. 'activity_abcd1234'

    - `created_at: optional string`

      When this activity occurred.

      format: date-time

    - `marketplace_id: optional string or null`

      Identifier of the marketplace the plugin was installed from.

    - `organization_id: optional string or null`

      Organization ID this activity is associated with

    - `organization_uuid: optional string or null`

      Organization UUID where the activity occurred. Null when the activity is not tied to an organization (for example, login and logout events or calls to the Compliance API).

    - `plugin_id: optional string or null`

      Identifier of the plugin that was enabled.

    - `plugin_name: optional string or null`

      Name of the plugin that was enabled.

  - `PluginInstallationPreferenceUpdated object`

    An org admin changed the installation preference for a plugin.

    - `type: optional "plugin_installation_preference_updated"`

      default: plugin_installation_preference_updated

    - `actor: APIActor or UserActor or UnauthenticatedUserActor or 9 more`

      - `APIActor object`

        - `type: optional "api_actor"`

          default: api_actor

        - `api_key_id: string`

        - `ip_address: string`

        - `user_agent: string`

      - `UserActor object`

        - `type: optional "user_actor"`

          default: user_actor

        - `email_address: string`

          format: email

        - `ip_address: string`

        - `user_agent: string`

        - `user_id: string`

      - `UnauthenticatedUserActor object`

        - `type: optional "unauthenticated_user_actor"`

          default: unauthenticated_user_actor

        - `ip_address: string`

        - `user_agent: string`

        - `unauthenticated_email_address: optional string or null`

          format: email

      - `AnthropicActor object`

        - `type: optional "anthropic_actor"`

          default: anthropic_actor

        - `email_address: optional string or null`

          format: email

      - `SystemActor object`

        Automated background processing performed by Anthropic systems, acting
        without a user or customer credential.

        - `type: optional "system_actor"`

          default: system_actor

        - `service: optional string or null`

          Name of the automated process that performed the action, when known.

      - `AgentActor object`

        An agent acting under its own identity rather than a user's.

        - `type: optional "agent_actor"`

          default: agent_actor

        - `agent_id: string`

          The agent's ID, such as "cagt_01HX...".

      - `AdminAPIKeyActor object`

        - `type: optional "admin_api_key_actor"`

          default: admin_api_key_actor

        - `admin_api_key_id: string`

        - `ip_address: string`

        - `user_agent: string`

      - `ServiceAccountActor object`

        - `type: optional "service_account_actor"`

          default: service_account_actor

        - `ip_address: string`

        - `service_account_id: string`

        - `user_agent: string`

      - `ScimDirectorySyncActor object`

        - `type: optional "scim_directory_sync_actor"`

          default: scim_directory_sync_actor

        - `directory_id: string`

        - `workos_event_id: string`

        - `idp_connection_type: optional string or null`

      - `FederatedIdentityActor object`

        A federated external workload authenticated via a verified OIDC token.

        Carries the verified issuer, subject, and audience claims from the
        presented JWT.

        - `type: optional "federated_identity_actor"`

          default: federated_identity_actor

        - `issuer: string`

        - `subject: string`

        - `audience: optional array of string`

        - `ip_address: optional string or null`

        - `user_agent: optional string or null`

      - `FederatedActor object`

        An external identity asserted by a trusted provider — a cloud-provider
        gateway or a customer-registered federation issuer — acting without an
        Anthropic-provisioned account or service account.

        - `type: optional "federated_actor"`

          default: federated_actor

        - `provider: Aws or Azure or Gcp or Oidc`

          - `Aws object`

            Asserting party: the AWS account the organization is bound to.

            - `type: optional "aws"`

              default: aws

            - `account_id: string`

            - `signed_principal: string`

              The AWS-signed ARN of the IAM principal that requested the token.

          - `Azure object`

            Asserting party: the Azure subscription the organization is bound to.

            - `type: optional "azure"`

              default: azure

            - `subscription_id: string`

          - `Gcp object`

            Asserting party: the GCP project the organization is bound to.

            - `type: optional "gcp"`

              default: gcp

            - `project_number: string`

          - `Oidc object`

            Asserting party: a customer-registered OIDC federation issuer.

            - `type: optional "oidc"`

              default: oidc

            - `issuer: optional string or null`

              The federation issuer's URL. Null when the presented credential failed verification.

        - `ip_address: optional string or null`

        - `subject: optional string or null`

          The provider's verified identifier for the caller; its form depends on the provider.

        - `user_agent: optional string or null`

      - `AttestedDeviceActor object`

        An attested mobile device authenticated via Apple App Attest.

        - `type: optional "attested_device_actor"`

          default: attested_device_actor

        - `external_client_id: string`

        - `kid_hash: string`

        - `ip_address: optional string or null`

        - `user_agent: optional string or null`

    - `marketplace_id: string`

      Marketplace ID

    - `plugin_name: string`

      Plugin name

    - `id: optional string`

      Unique identifier for the activity e.g. 'activity_abcd1234'

    - `action: optional string or null`

      Action taken (e.g. 'deleted' for clearing an override)

    - `attestations: optional array of object`

      Legal attestations given with this change, such as "safe_for_phi"; empty when the request carried none.

      - `type: string`

        Attestation type, such as "safe_for_phi" (acceptance of the HIPAA notice shown for the change).

      - `content_hash: string`

        Digest of the legal text that was accepted, identifying its version, as the actor's client reported it (not verified against a known document).

    - `created_at: optional string`

      When this activity occurred.

      format: date-time

    - `group_id: optional string or null`

      Tagged group ID for group-level overrides (null for org-level)

    - `group_name: optional string or null`

      Group name for group-level overrides

    - `installation_preference: optional string or null`

      New installation preference value (set only when action is an update; null for delete actions)

    - `organization_id: optional string or null`

      Organization ID this activity is associated with

    - `organization_uuid: optional string or null`

      Organization UUID where the activity occurred. Null when the activity is not tied to an organization (for example, login and logout events or calls to the Compliance API).

    - `plugin_id: optional string or null`

      Identifier of the plugin that had this name in this marketplace when the change was made. May be null or absent on activities recorded before this field was introduced, or when the plugin could not be found, for example because it had already been deleted.

    - `previous_installation_preference: optional string or null`

      Installation preference value before this change, at the same level (organization or group); absent when none was set before

  - `ClaudePluginReplaced object`

    Plugin was replaced.

    - `type: optional "claude_plugin_replaced"`

      default: claude_plugin_replaced

    - `actor: APIActor or UserActor or UnauthenticatedUserActor or 9 more`

      - `APIActor object`

        - `type: optional "api_actor"`

          default: api_actor

        - `api_key_id: string`

        - `ip_address: string`

        - `user_agent: string`

      - `UserActor object`

        - `type: optional "user_actor"`

          default: user_actor

        - `email_address: string`

          format: email

        - `ip_address: string`

        - `user_agent: string`

        - `user_id: string`

      - `UnauthenticatedUserActor object`

        - `type: optional "unauthenticated_user_actor"`

          default: unauthenticated_user_actor

        - `ip_address: string`

        - `user_agent: string`

        - `unauthenticated_email_address: optional string or null`

          format: email

      - `AnthropicActor object`

        - `type: optional "anthropic_actor"`

          default: anthropic_actor

        - `email_address: optional string or null`

          format: email

      - `SystemActor object`

        Automated background processing performed by Anthropic systems, acting
        without a user or customer credential.

        - `type: optional "system_actor"`

          default: system_actor

        - `service: optional string or null`

          Name of the automated process that performed the action, when known.

      - `AgentActor object`

        An agent acting under its own identity rather than a user's.

        - `type: optional "agent_actor"`

          default: agent_actor

        - `agent_id: string`

          The agent's ID, such as "cagt_01HX...".

      - `AdminAPIKeyActor object`

        - `type: optional "admin_api_key_actor"`

          default: admin_api_key_actor

        - `admin_api_key_id: string`

        - `ip_address: string`

        - `user_agent: string`

      - `ServiceAccountActor object`

        - `type: optional "service_account_actor"`

          default: service_account_actor

        - `ip_address: string`

        - `service_account_id: string`

        - `user_agent: string`

      - `ScimDirectorySyncActor object`

        - `type: optional "scim_directory_sync_actor"`

          default: scim_directory_sync_actor

        - `directory_id: string`

        - `workos_event_id: string`

        - `idp_connection_type: optional string or null`

      - `FederatedIdentityActor object`

        A federated external workload authenticated via a verified OIDC token.

        Carries the verified issuer, subject, and audience claims from the
        presented JWT.

        - `type: optional "federated_identity_actor"`

          default: federated_identity_actor

        - `issuer: string`

        - `subject: string`

        - `audience: optional array of string`

        - `ip_address: optional string or null`

        - `user_agent: optional string or null`

      - `FederatedActor object`

        An external identity asserted by a trusted provider — a cloud-provider
        gateway or a customer-registered federation issuer — acting without an
        Anthropic-provisioned account or service account.

        - `type: optional "federated_actor"`

          default: federated_actor

        - `provider: Aws or Azure or Gcp or Oidc`

          - `Aws object`

            Asserting party: the AWS account the organization is bound to.

            - `type: optional "aws"`

              default: aws

            - `account_id: string`

            - `signed_principal: string`

              The AWS-signed ARN of the IAM principal that requested the token.

          - `Azure object`

            Asserting party: the Azure subscription the organization is bound to.

            - `type: optional "azure"`

              default: azure

            - `subscription_id: string`

          - `Gcp object`

            Asserting party: the GCP project the organization is bound to.

            - `type: optional "gcp"`

              default: gcp

            - `project_number: string`

          - `Oidc object`

            Asserting party: a customer-registered OIDC federation issuer.

            - `type: optional "oidc"`

              default: oidc

            - `issuer: optional string or null`

              The federation issuer's URL. Null when the presented credential failed verification.

        - `ip_address: optional string or null`

        - `subject: optional string or null`

          The provider's verified identifier for the caller; its form depends on the provider.

        - `user_agent: optional string or null`

      - `AttestedDeviceActor object`

        An attested mobile device authenticated via Apple App Attest.

        - `type: optional "attested_device_actor"`

          default: attested_device_actor

        - `external_client_id: string`

        - `kid_hash: string`

        - `ip_address: optional string or null`

        - `user_agent: optional string or null`

    - `id: optional string`

      Unique identifier for the activity e.g. 'activity_abcd1234'

    - `created_at: optional string`

      When this activity occurred.

      format: date-time

    - `organization_id: optional string or null`

      Organization ID this activity is associated with

    - `organization_uuid: optional string or null`

      Organization UUID where the activity occurred. Null when the activity is not tied to an organization (for example, login and logout events or calls to the Compliance API).

    - `plugin_id: optional string or null`

    - `plugin_name: optional string or null`

  - `ClaudePluginSecurityScanCompleted object`

    A security scan of a plugin completed and produced a verdict.

    - `type: optional "claude_plugin_security_scan_completed"`

      default: claude_plugin_security_scan_completed

    - `actor: APIActor or UserActor or UnauthenticatedUserActor or 9 more`

      - `APIActor object`

        - `type: optional "api_actor"`

          default: api_actor

        - `api_key_id: string`

        - `ip_address: string`

        - `user_agent: string`

      - `UserActor object`

        - `type: optional "user_actor"`

          default: user_actor

        - `email_address: string`

          format: email

        - `ip_address: string`

        - `user_agent: string`

        - `user_id: string`

      - `UnauthenticatedUserActor object`

        - `type: optional "unauthenticated_user_actor"`

          default: unauthenticated_user_actor

        - `ip_address: string`

        - `user_agent: string`

        - `unauthenticated_email_address: optional string or null`

          format: email

      - `AnthropicActor object`

        - `type: optional "anthropic_actor"`

          default: anthropic_actor

        - `email_address: optional string or null`

          format: email

      - `SystemActor object`

        Automated background processing performed by Anthropic systems, acting
        without a user or customer credential.

        - `type: optional "system_actor"`

          default: system_actor

        - `service: optional string or null`

          Name of the automated process that performed the action, when known.

      - `AgentActor object`

        An agent acting under its own identity rather than a user's.

        - `type: optional "agent_actor"`

          default: agent_actor

        - `agent_id: string`

          The agent's ID, such as "cagt_01HX...".

      - `AdminAPIKeyActor object`

        - `type: optional "admin_api_key_actor"`

          default: admin_api_key_actor

        - `admin_api_key_id: string`

        - `ip_address: string`

        - `user_agent: string`

      - `ServiceAccountActor object`

        - `type: optional "service_account_actor"`

          default: service_account_actor

        - `ip_address: string`

        - `service_account_id: string`

        - `user_agent: string`

      - `ScimDirectorySyncActor object`

        - `type: optional "scim_directory_sync_actor"`

          default: scim_directory_sync_actor

        - `directory_id: string`

        - `workos_event_id: string`

        - `idp_connection_type: optional string or null`

      - `FederatedIdentityActor object`

        A federated external workload authenticated via a verified OIDC token.

        Carries the verified issuer, subject, and audience claims from the
        presented JWT.

        - `type: optional "federated_identity_actor"`

          default: federated_identity_actor

        - `issuer: string`

        - `subject: string`

        - `audience: optional array of string`

        - `ip_address: optional string or null`

        - `user_agent: optional string or null`

      - `FederatedActor object`

        An external identity asserted by a trusted provider — a cloud-provider
        gateway or a customer-registered federation issuer — acting without an
        Anthropic-provisioned account or service account.

        - `type: optional "federated_actor"`

          default: federated_actor

        - `provider: Aws or Azure or Gcp or Oidc`

          - `Aws object`

            Asserting party: the AWS account the organization is bound to.

            - `type: optional "aws"`

              default: aws

            - `account_id: string`

            - `signed_principal: string`

              The AWS-signed ARN of the IAM principal that requested the token.

          - `Azure object`

            Asserting party: the Azure subscription the organization is bound to.

            - `type: optional "azure"`

              default: azure

            - `subscription_id: string`

          - `Gcp object`

            Asserting party: the GCP project the organization is bound to.

            - `type: optional "gcp"`

              default: gcp

            - `project_number: string`

          - `Oidc object`

            Asserting party: a customer-registered OIDC federation issuer.

            - `type: optional "oidc"`

              default: oidc

            - `issuer: optional string or null`

              The federation issuer's URL. Null when the presented credential failed verification.

        - `ip_address: optional string or null`

        - `subject: optional string or null`

          The provider's verified identifier for the caller; its form depends on the provider.

        - `user_agent: optional string or null`

      - `AttestedDeviceActor object`

        An attested mobile device authenticated via Apple App Attest.

        - `type: optional "attested_device_actor"`

          default: attested_device_actor

        - `external_client_id: string`

        - `kid_hash: string`

        - `ip_address: optional string or null`

        - `user_agent: optional string or null`

    - `scan_id: string`

      Identifier of the security scan.

    - `verdict: "fail" or "pass" or "unknown" or 2 more`

      Verdict the scan produced.

      - `"fail"`

      - `"pass"`

      - `"unknown"`

      - `"unspecified"`

      - `"warn"`

    - `id: optional string`

      Unique identifier for the activity e.g. 'activity_abcd1234'

    - `created_at: optional string`

      When this activity occurred.

      format: date-time

    - `organization_id: optional string or null`

      Organization ID this activity is associated with

    - `organization_uuid: optional string or null`

      Organization UUID where the activity occurred. Null when the activity is not tied to an organization (for example, login and logout events or calls to the Compliance API).

    - `plugin_id: optional string or null`

      Identifier of the plugin that was scanned.

    - `plugin_name: optional string or null`

      Name of the plugin that was scanned.

    - `plugin_version: optional string or null`

      Version of the plugin that was scanned.

  - `ClaudePluginUpdated object`

    Plugin was updated.

    - `type: optional "claude_plugin_updated"`

      default: claude_plugin_updated

    - `actor: APIActor or UserActor or UnauthenticatedUserActor or 9 more`

      - `APIActor object`

        - `type: optional "api_actor"`

          default: api_actor

        - `api_key_id: string`

        - `ip_address: string`

        - `user_agent: string`

      - `UserActor object`

        - `type: optional "user_actor"`

          default: user_actor

        - `email_address: string`

          format: email

        - `ip_address: string`

        - `user_agent: string`

        - `user_id: string`

      - `UnauthenticatedUserActor object`

        - `type: optional "unauthenticated_user_actor"`

          default: unauthenticated_user_actor

        - `ip_address: string`

        - `user_agent: string`

        - `unauthenticated_email_address: optional string or null`

          format: email

      - `AnthropicActor object`

        - `type: optional "anthropic_actor"`

          default: anthropic_actor

        - `email_address: optional string or null`

          format: email

      - `SystemActor object`

        Automated background processing performed by Anthropic systems, acting
        without a user or customer credential.

        - `type: optional "system_actor"`

          default: system_actor

        - `service: optional string or null`

          Name of the automated process that performed the action, when known.

      - `AgentActor object`

        An agent acting under its own identity rather than a user's.

        - `type: optional "agent_actor"`

          default: agent_actor

        - `agent_id: string`

          The agent's ID, such as "cagt_01HX...".

      - `AdminAPIKeyActor object`

        - `type: optional "admin_api_key_actor"`

          default: admin_api_key_actor

        - `admin_api_key_id: string`

        - `ip_address: string`

        - `user_agent: string`

      - `ServiceAccountActor object`

        - `type: optional "service_account_actor"`

          default: service_account_actor

        - `ip_address: string`

        - `service_account_id: string`

        - `user_agent: string`

      - `ScimDirectorySyncActor object`

        - `type: optional "scim_directory_sync_actor"`

          default: scim_directory_sync_actor

        - `directory_id: string`

        - `workos_event_id: string`

        - `idp_connection_type: optional string or null`

      - `FederatedIdentityActor object`

        A federated external workload authenticated via a verified OIDC token.

        Carries the verified issuer, subject, and audience claims from the
        presented JWT.

        - `type: optional "federated_identity_actor"`

          default: federated_identity_actor

        - `issuer: string`

        - `subject: string`

        - `audience: optional array of string`

        - `ip_address: optional string or null`

        - `user_agent: optional string or null`

      - `FederatedActor object`

        An external identity asserted by a trusted provider — a cloud-provider
        gateway or a customer-registered federation issuer — acting without an
        Anthropic-provisioned account or service account.

        - `type: optional "federated_actor"`

          default: federated_actor

        - `provider: Aws or Azure or Gcp or Oidc`

          - `Aws object`

            Asserting party: the AWS account the organization is bound to.

            - `type: optional "aws"`

              default: aws

            - `account_id: string`

            - `signed_principal: string`

              The AWS-signed ARN of the IAM principal that requested the token.

          - `Azure object`

            Asserting party: the Azure subscription the organization is bound to.

            - `type: optional "azure"`

              default: azure

            - `subscription_id: string`

          - `Gcp object`

            Asserting party: the GCP project the organization is bound to.

            - `type: optional "gcp"`

              default: gcp

            - `project_number: string`

          - `Oidc object`

            Asserting party: a customer-registered OIDC federation issuer.

            - `type: optional "oidc"`

              default: oidc

            - `issuer: optional string or null`

              The federation issuer's URL. Null when the presented credential failed verification.

        - `ip_address: optional string or null`

        - `subject: optional string or null`

          The provider's verified identifier for the caller; its form depends on the provider.

        - `user_agent: optional string or null`

      - `AttestedDeviceActor object`

        An attested mobile device authenticated via Apple App Attest.

        - `type: optional "attested_device_actor"`

          default: attested_device_actor

        - `external_client_id: string`

        - `kid_hash: string`

        - `ip_address: optional string or null`

        - `user_agent: optional string or null`

    - `id: optional string`

      Unique identifier for the activity e.g. 'activity_abcd1234'

    - `created_at: optional string`

      When this activity occurred.

      format: date-time

    - `organization_id: optional string or null`

      Organization ID this activity is associated with

    - `organization_uuid: optional string or null`

      Organization UUID where the activity occurred. Null when the activity is not tied to an organization (for example, login and logout events or calls to the Compliance API).

    - `plugin_id: optional string or null`

    - `plugin_name: optional string or null`

  - `PrepaidAutoRechargeDisabled object`

    Auto-recharge was disabled for API prepaid org.

    - `type: optional "prepaid_auto_recharge_disabled"`

      default: prepaid_auto_recharge_disabled

    - `actor: APIActor or UserActor or UnauthenticatedUserActor or 9 more`

      - `APIActor object`

        - `type: optional "api_actor"`

          default: api_actor

        - `api_key_id: string`

        - `ip_address: string`

        - `user_agent: string`

      - `UserActor object`

        - `type: optional "user_actor"`

          default: user_actor

        - `email_address: string`

          format: email

        - `ip_address: string`

        - `user_agent: string`

        - `user_id: string`

      - `UnauthenticatedUserActor object`

        - `type: optional "unauthenticated_user_actor"`

          default: unauthenticated_user_actor

        - `ip_address: string`

        - `user_agent: string`

        - `unauthenticated_email_address: optional string or null`

          format: email

      - `AnthropicActor object`

        - `type: optional "anthropic_actor"`

          default: anthropic_actor

        - `email_address: optional string or null`

          format: email

      - `SystemActor object`

        Automated background processing performed by Anthropic systems, acting
        without a user or customer credential.

        - `type: optional "system_actor"`

          default: system_actor

        - `service: optional string or null`

          Name of the automated process that performed the action, when known.

      - `AgentActor object`

        An agent acting under its own identity rather than a user's.

        - `type: optional "agent_actor"`

          default: agent_actor

        - `agent_id: string`

          The agent's ID, such as "cagt_01HX...".

      - `AdminAPIKeyActor object`

        - `type: optional "admin_api_key_actor"`

          default: admin_api_key_actor

        - `admin_api_key_id: string`

        - `ip_address: string`

        - `user_agent: string`

      - `ServiceAccountActor object`

        - `type: optional "service_account_actor"`

          default: service_account_actor

        - `ip_address: string`

        - `service_account_id: string`

        - `user_agent: string`

      - `ScimDirectorySyncActor object`

        - `type: optional "scim_directory_sync_actor"`

          default: scim_directory_sync_actor

        - `directory_id: string`

        - `workos_event_id: string`

        - `idp_connection_type: optional string or null`

      - `FederatedIdentityActor object`

        A federated external workload authenticated via a verified OIDC token.

        Carries the verified issuer, subject, and audience claims from the
        presented JWT.

        - `type: optional "federated_identity_actor"`

          default: federated_identity_actor

        - `issuer: string`

        - `subject: string`

        - `audience: optional array of string`

        - `ip_address: optional string or null`

        - `user_agent: optional string or null`

      - `FederatedActor object`

        An external identity asserted by a trusted provider — a cloud-provider
        gateway or a customer-registered federation issuer — acting without an
        Anthropic-provisioned account or service account.

        - `type: optional "federated_actor"`

          default: federated_actor

        - `provider: Aws or Azure or Gcp or Oidc`

          - `Aws object`

            Asserting party: the AWS account the organization is bound to.

            - `type: optional "aws"`

              default: aws

            - `account_id: string`

            - `signed_principal: string`

              The AWS-signed ARN of the IAM principal that requested the token.

          - `Azure object`

            Asserting party: the Azure subscription the organization is bound to.

            - `type: optional "azure"`

              default: azure

            - `subscription_id: string`

          - `Gcp object`

            Asserting party: the GCP project the organization is bound to.

            - `type: optional "gcp"`

              default: gcp

            - `project_number: string`

          - `Oidc object`

            Asserting party: a customer-registered OIDC federation issuer.

            - `type: optional "oidc"`

              default: oidc

            - `issuer: optional string or null`

              The federation issuer's URL. Null when the presented credential failed verification.

        - `ip_address: optional string or null`

        - `subject: optional string or null`

          The provider's verified identifier for the caller; its form depends on the provider.

        - `user_agent: optional string or null`

      - `AttestedDeviceActor object`

        An attested mobile device authenticated via Apple App Attest.

        - `type: optional "attested_device_actor"`

          default: attested_device_actor

        - `external_client_id: string`

        - `kid_hash: string`

        - `ip_address: optional string or null`

        - `user_agent: optional string or null`

    - `id: optional string`

      Unique identifier for the activity e.g. 'activity_abcd1234'

    - `created_at: optional string`

      When this activity occurred.

      format: date-time

    - `organization_id: optional string or null`

      Organization ID this activity is associated with

    - `organization_uuid: optional string or null`

      Organization UUID where the activity occurred. Null when the activity is not tied to an organization (for example, login and logout events or calls to the Compliance API).

  - `PrepaidAutoRechargeUpdated object`

    Auto-recharge settings were updated for API prepaid org.

    - `type: optional "prepaid_auto_recharge_updated"`

      default: prepaid_auto_recharge_updated

    - `actor: APIActor or UserActor or UnauthenticatedUserActor or 9 more`

      - `APIActor object`

        - `type: optional "api_actor"`

          default: api_actor

        - `api_key_id: string`

        - `ip_address: string`

        - `user_agent: string`

      - `UserActor object`

        - `type: optional "user_actor"`

          default: user_actor

        - `email_address: string`

          format: email

        - `ip_address: string`

        - `user_agent: string`

        - `user_id: string`

      - `UnauthenticatedUserActor object`

        - `type: optional "unauthenticated_user_actor"`

          default: unauthenticated_user_actor

        - `ip_address: string`

        - `user_agent: string`

        - `unauthenticated_email_address: optional string or null`

          format: email

      - `AnthropicActor object`

        - `type: optional "anthropic_actor"`

          default: anthropic_actor

        - `email_address: optional string or null`

          format: email

      - `SystemActor object`

        Automated background processing performed by Anthropic systems, acting
        without a user or customer credential.

        - `type: optional "system_actor"`

          default: system_actor

        - `service: optional string or null`

          Name of the automated process that performed the action, when known.

      - `AgentActor object`

        An agent acting under its own identity rather than a user's.

        - `type: optional "agent_actor"`

          default: agent_actor

        - `agent_id: string`

          The agent's ID, such as "cagt_01HX...".

      - `AdminAPIKeyActor object`

        - `type: optional "admin_api_key_actor"`

          default: admin_api_key_actor

        - `admin_api_key_id: string`

        - `ip_address: string`

        - `user_agent: string`

      - `ServiceAccountActor object`

        - `type: optional "service_account_actor"`

          default: service_account_actor

        - `ip_address: string`

        - `service_account_id: string`

        - `user_agent: string`

      - `ScimDirectorySyncActor object`

        - `type: optional "scim_directory_sync_actor"`

          default: scim_directory_sync_actor

        - `directory_id: string`

        - `workos_event_id: string`

        - `idp_connection_type: optional string or null`

      - `FederatedIdentityActor object`

        A federated external workload authenticated via a verified OIDC token.

        Carries the verified issuer, subject, and audience claims from the
        presented JWT.

        - `type: optional "federated_identity_actor"`

          default: federated_identity_actor

        - `issuer: string`

        - `subject: string`

        - `audience: optional array of string`

        - `ip_address: optional string or null`

        - `user_agent: optional string or null`

      - `FederatedActor object`

        An external identity asserted by a trusted provider — a cloud-provider
        gateway or a customer-registered federation issuer — acting without an
        Anthropic-provisioned account or service account.

        - `type: optional "federated_actor"`

          default: federated_actor

        - `provider: Aws or Azure or Gcp or Oidc`

          - `Aws object`

            Asserting party: the AWS account the organization is bound to.

            - `type: optional "aws"`

              default: aws

            - `account_id: string`

            - `signed_principal: string`

              The AWS-signed ARN of the IAM principal that requested the token.

          - `Azure object`

            Asserting party: the Azure subscription the organization is bound to.

            - `type: optional "azure"`

              default: azure

            - `subscription_id: string`

          - `Gcp object`

            Asserting party: the GCP project the organization is bound to.

            - `type: optional "gcp"`

              default: gcp

            - `project_number: string`

          - `Oidc object`

            Asserting party: a customer-registered OIDC federation issuer.

            - `type: optional "oidc"`

              default: oidc

            - `issuer: optional string or null`

              The federation issuer's URL. Null when the presented credential failed verification.

        - `ip_address: optional string or null`

        - `subject: optional string or null`

          The provider's verified identifier for the caller; its form depends on the provider.

        - `user_agent: optional string or null`

      - `AttestedDeviceActor object`

        An attested mobile device authenticated via Apple App Attest.

        - `type: optional "attested_device_actor"`

          default: attested_device_actor

        - `external_client_id: string`

        - `kid_hash: string`

        - `ip_address: optional string or null`

        - `user_agent: optional string or null`

    - `id: optional string`

      Unique identifier for the activity e.g. 'activity_abcd1234'

    - `created_at: optional string`

      When this activity occurred.

      format: date-time

    - `organization_id: optional string or null`

      Organization ID this activity is associated with

    - `organization_uuid: optional string or null`

      Organization UUID where the activity occurred. Null when the activity is not tied to an organization (for example, login and logout events or calls to the Compliance API).

    - `target_amount: optional number or null`

      Target recharge amount in minor units.

    - `threshold_amount: optional number or null`

      Threshold amount to trigger recharge in minor units.

  - `PrepaidExtraUsageAutoReloadDisabled object`

    Prepaid usage credit auto-reload was disabled.

    - `type: optional "prepaid_extra_usage_auto_reload_disabled"`

      default: prepaid_extra_usage_auto_reload_disabled

    - `actor: APIActor or UserActor or UnauthenticatedUserActor or 9 more`

      - `APIActor object`

        - `type: optional "api_actor"`

          default: api_actor

        - `api_key_id: string`

        - `ip_address: string`

        - `user_agent: string`

      - `UserActor object`

        - `type: optional "user_actor"`

          default: user_actor

        - `email_address: string`

          format: email

        - `ip_address: string`

        - `user_agent: string`

        - `user_id: string`

      - `UnauthenticatedUserActor object`

        - `type: optional "unauthenticated_user_actor"`

          default: unauthenticated_user_actor

        - `ip_address: string`

        - `user_agent: string`

        - `unauthenticated_email_address: optional string or null`

          format: email

      - `AnthropicActor object`

        - `type: optional "anthropic_actor"`

          default: anthropic_actor

        - `email_address: optional string or null`

          format: email

      - `SystemActor object`

        Automated background processing performed by Anthropic systems, acting
        without a user or customer credential.

        - `type: optional "system_actor"`

          default: system_actor

        - `service: optional string or null`

          Name of the automated process that performed the action, when known.

      - `AgentActor object`

        An agent acting under its own identity rather than a user's.

        - `type: optional "agent_actor"`

          default: agent_actor

        - `agent_id: string`

          The agent's ID, such as "cagt_01HX...".

      - `AdminAPIKeyActor object`

        - `type: optional "admin_api_key_actor"`

          default: admin_api_key_actor

        - `admin_api_key_id: string`

        - `ip_address: string`

        - `user_agent: string`

      - `ServiceAccountActor object`

        - `type: optional "service_account_actor"`

          default: service_account_actor

        - `ip_address: string`

        - `service_account_id: string`

        - `user_agent: string`

      - `ScimDirectorySyncActor object`

        - `type: optional "scim_directory_sync_actor"`

          default: scim_directory_sync_actor

        - `directory_id: string`

        - `workos_event_id: string`

        - `idp_connection_type: optional string or null`

      - `FederatedIdentityActor object`

        A federated external workload authenticated via a verified OIDC token.

        Carries the verified issuer, subject, and audience claims from the
        presented JWT.

        - `type: optional "federated_identity_actor"`

          default: federated_identity_actor

        - `issuer: string`

        - `subject: string`

        - `audience: optional array of string`

        - `ip_address: optional string or null`

        - `user_agent: optional string or null`

      - `FederatedActor object`

        An external identity asserted by a trusted provider — a cloud-provider
        gateway or a customer-registered federation issuer — acting without an
        Anthropic-provisioned account or service account.

        - `type: optional "federated_actor"`

          default: federated_actor

        - `provider: Aws or Azure or Gcp or Oidc`

          - `Aws object`

            Asserting party: the AWS account the organization is bound to.

            - `type: optional "aws"`

              default: aws

            - `account_id: string`

            - `signed_principal: string`

              The AWS-signed ARN of the IAM principal that requested the token.

          - `Azure object`

            Asserting party: the Azure subscription the organization is bound to.

            - `type: optional "azure"`

              default: azure

            - `subscription_id: string`

          - `Gcp object`

            Asserting party: the GCP project the organization is bound to.

            - `type: optional "gcp"`

              default: gcp

            - `project_number: string`

          - `Oidc object`

            Asserting party: a customer-registered OIDC federation issuer.

            - `type: optional "oidc"`

              default: oidc

            - `issuer: optional string or null`

              The federation issuer's URL. Null when the presented credential failed verification.

        - `ip_address: optional string or null`

        - `subject: optional string or null`

          The provider's verified identifier for the caller; its form depends on the provider.

        - `user_agent: optional string or null`

      - `AttestedDeviceActor object`

        An attested mobile device authenticated via Apple App Attest.

        - `type: optional "attested_device_actor"`

          default: attested_device_actor

        - `external_client_id: string`

        - `kid_hash: string`

        - `ip_address: optional string or null`

        - `user_agent: optional string or null`

    - `id: optional string`

      Unique identifier for the activity e.g. 'activity_abcd1234'

    - `created_at: optional string`

      When this activity occurred.

      format: date-time

    - `organization_id: optional string or null`

      Organization ID this activity is associated with

    - `organization_uuid: optional string or null`

      Organization UUID where the activity occurred. Null when the activity is not tied to an organization (for example, login and logout events or calls to the Compliance API).

  - `PrepaidExtraUsageAutoReloadEnabled object`

    Prepaid usage credit auto-reload was enabled.

    - `type: optional "prepaid_extra_usage_auto_reload_enabled"`

      default: prepaid_extra_usage_auto_reload_enabled

    - `actor: APIActor or UserActor or UnauthenticatedUserActor or 9 more`

      - `APIActor object`

        - `type: optional "api_actor"`

          default: api_actor

        - `api_key_id: string`

        - `ip_address: string`

        - `user_agent: string`

      - `UserActor object`

        - `type: optional "user_actor"`

          default: user_actor

        - `email_address: string`

          format: email

        - `ip_address: string`

        - `user_agent: string`

        - `user_id: string`

      - `UnauthenticatedUserActor object`

        - `type: optional "unauthenticated_user_actor"`

          default: unauthenticated_user_actor

        - `ip_address: string`

        - `user_agent: string`

        - `unauthenticated_email_address: optional string or null`

          format: email

      - `AnthropicActor object`

        - `type: optional "anthropic_actor"`

          default: anthropic_actor

        - `email_address: optional string or null`

          format: email

      - `SystemActor object`

        Automated background processing performed by Anthropic systems, acting
        without a user or customer credential.

        - `type: optional "system_actor"`

          default: system_actor

        - `service: optional string or null`

          Name of the automated process that performed the action, when known.

      - `AgentActor object`

        An agent acting under its own identity rather than a user's.

        - `type: optional "agent_actor"`

          default: agent_actor

        - `agent_id: string`

          The agent's ID, such as "cagt_01HX...".

      - `AdminAPIKeyActor object`

        - `type: optional "admin_api_key_actor"`

          default: admin_api_key_actor

        - `admin_api_key_id: string`

        - `ip_address: string`

        - `user_agent: string`

      - `ServiceAccountActor object`

        - `type: optional "service_account_actor"`

          default: service_account_actor

        - `ip_address: string`

        - `service_account_id: string`

        - `user_agent: string`

      - `ScimDirectorySyncActor object`

        - `type: optional "scim_directory_sync_actor"`

          default: scim_directory_sync_actor

        - `directory_id: string`

        - `workos_event_id: string`

        - `idp_connection_type: optional string or null`

      - `FederatedIdentityActor object`

        A federated external workload authenticated via a verified OIDC token.

        Carries the verified issuer, subject, and audience claims from the
        presented JWT.

        - `type: optional "federated_identity_actor"`

          default: federated_identity_actor

        - `issuer: string`

        - `subject: string`

        - `audience: optional array of string`

        - `ip_address: optional string or null`

        - `user_agent: optional string or null`

      - `FederatedActor object`

        An external identity asserted by a trusted provider — a cloud-provider
        gateway or a customer-registered federation issuer — acting without an
        Anthropic-provisioned account or service account.

        - `type: optional "federated_actor"`

          default: federated_actor

        - `provider: Aws or Azure or Gcp or Oidc`

          - `Aws object`

            Asserting party: the AWS account the organization is bound to.

            - `type: optional "aws"`

              default: aws

            - `account_id: string`

            - `signed_principal: string`

              The AWS-signed ARN of the IAM principal that requested the token.

          - `Azure object`

            Asserting party: the Azure subscription the organization is bound to.

            - `type: optional "azure"`

              default: azure

            - `subscription_id: string`

          - `Gcp object`

            Asserting party: the GCP project the organization is bound to.

            - `type: optional "gcp"`

              default: gcp

            - `project_number: string`

          - `Oidc object`

            Asserting party: a customer-registered OIDC federation issuer.

            - `type: optional "oidc"`

              default: oidc

            - `issuer: optional string or null`

              The federation issuer's URL. Null when the presented credential failed verification.

        - `ip_address: optional string or null`

        - `subject: optional string or null`

          The provider's verified identifier for the caller; its form depends on the provider.

        - `user_agent: optional string or null`

      - `AttestedDeviceActor object`

        An attested mobile device authenticated via Apple App Attest.

        - `type: optional "attested_device_actor"`

          default: attested_device_actor

        - `external_client_id: string`

        - `kid_hash: string`

        - `ip_address: optional string or null`

        - `user_agent: optional string or null`

    - `id: optional string`

      Unique identifier for the activity e.g. 'activity_abcd1234'

    - `created_at: optional string`

      When this activity occurred.

      format: date-time

    - `organization_id: optional string or null`

      Organization ID this activity is associated with

    - `organization_uuid: optional string or null`

      Organization UUID where the activity occurred. Null when the activity is not tied to an organization (for example, login and logout events or calls to the Compliance API).

  - `PrepaidExtraUsageAutoReloadSettingsUpdated object`

    Prepaid usage credit auto-reload settings were updated.

    - `type: optional "prepaid_extra_usage_auto_reload_settings_updated"`

      default: prepaid_extra_usage_auto_reload_settings_updated

    - `actor: APIActor or UserActor or UnauthenticatedUserActor or 9 more`

      - `APIActor object`

        - `type: optional "api_actor"`

          default: api_actor

        - `api_key_id: string`

        - `ip_address: string`

        - `user_agent: string`

      - `UserActor object`

        - `type: optional "user_actor"`

          default: user_actor

        - `email_address: string`

          format: email

        - `ip_address: string`

        - `user_agent: string`

        - `user_id: string`

      - `UnauthenticatedUserActor object`

        - `type: optional "unauthenticated_user_actor"`

          default: unauthenticated_user_actor

        - `ip_address: string`

        - `user_agent: string`

        - `unauthenticated_email_address: optional string or null`

          format: email

      - `AnthropicActor object`

        - `type: optional "anthropic_actor"`

          default: anthropic_actor

        - `email_address: optional string or null`

          format: email

      - `SystemActor object`

        Automated background processing performed by Anthropic systems, acting
        without a user or customer credential.

        - `type: optional "system_actor"`

          default: system_actor

        - `service: optional string or null`

          Name of the automated process that performed the action, when known.

      - `AgentActor object`

        An agent acting under its own identity rather than a user's.

        - `type: optional "agent_actor"`

          default: agent_actor

        - `agent_id: string`

          The agent's ID, such as "cagt_01HX...".

      - `AdminAPIKeyActor object`

        - `type: optional "admin_api_key_actor"`

          default: admin_api_key_actor

        - `admin_api_key_id: string`

        - `ip_address: string`

        - `user_agent: string`

      - `ServiceAccountActor object`

        - `type: optional "service_account_actor"`

          default: service_account_actor

        - `ip_address: string`

        - `service_account_id: string`

        - `user_agent: string`

      - `ScimDirectorySyncActor object`

        - `type: optional "scim_directory_sync_actor"`

          default: scim_directory_sync_actor

        - `directory_id: string`

        - `workos_event_id: string`

        - `idp_connection_type: optional string or null`

      - `FederatedIdentityActor object`

        A federated external workload authenticated via a verified OIDC token.

        Carries the verified issuer, subject, and audience claims from the
        presented JWT.

        - `type: optional "federated_identity_actor"`

          default: federated_identity_actor

        - `issuer: string`

        - `subject: string`

        - `audience: optional array of string`

        - `ip_address: optional string or null`

        - `user_agent: optional string or null`

      - `FederatedActor object`

        An external identity asserted by a trusted provider — a cloud-provider
        gateway or a customer-registered federation issuer — acting without an
        Anthropic-provisioned account or service account.

        - `type: optional "federated_actor"`

          default: federated_actor

        - `provider: Aws or Azure or Gcp or Oidc`

          - `Aws object`

            Asserting party: the AWS account the organization is bound to.

            - `type: optional "aws"`

              default: aws

            - `account_id: string`

            - `signed_principal: string`

              The AWS-signed ARN of the IAM principal that requested the token.

          - `Azure object`

            Asserting party: the Azure subscription the organization is bound to.

            - `type: optional "azure"`

              default: azure

            - `subscription_id: string`

          - `Gcp object`

            Asserting party: the GCP project the organization is bound to.

            - `type: optional "gcp"`

              default: gcp

            - `project_number: string`

          - `Oidc object`

            Asserting party: a customer-registered OIDC federation issuer.

            - `type: optional "oidc"`

              default: oidc

            - `issuer: optional string or null`

              The federation issuer's URL. Null when the presented credential failed verification.

        - `ip_address: optional string or null`

        - `subject: optional string or null`

          The provider's verified identifier for the caller; its form depends on the provider.

        - `user_agent: optional string or null`

      - `AttestedDeviceActor object`

        An attested mobile device authenticated via Apple App Attest.

        - `type: optional "attested_device_actor"`

          default: attested_device_actor

        - `external_client_id: string`

        - `kid_hash: string`

        - `ip_address: optional string or null`

        - `user_agent: optional string or null`

    - `id: optional string`

      Unique identifier for the activity e.g. 'activity_abcd1234'

    - `created_at: optional string`

      When this activity occurred.

      format: date-time

    - `organization_id: optional string or null`

      Organization ID this activity is associated with

    - `organization_uuid: optional string or null`

      Organization UUID where the activity occurred. Null when the activity is not tied to an organization (for example, login and logout events or calls to the Compliance API).

  - `PrimaryOwnerTransferred object`

    Primary owner role was transferred to another org member.

    - `type: optional "primary_owner_transferred"`

      default: primary_owner_transferred

    - `actor: APIActor or UserActor or UnauthenticatedUserActor or 9 more`

      - `APIActor object`

        - `type: optional "api_actor"`

          default: api_actor

        - `api_key_id: string`

        - `ip_address: string`

        - `user_agent: string`

      - `UserActor object`

        - `type: optional "user_actor"`

          default: user_actor

        - `email_address: string`

          format: email

        - `ip_address: string`

        - `user_agent: string`

        - `user_id: string`

      - `UnauthenticatedUserActor object`

        - `type: optional "unauthenticated_user_actor"`

          default: unauthenticated_user_actor

        - `ip_address: string`

        - `user_agent: string`

        - `unauthenticated_email_address: optional string or null`

          format: email

      - `AnthropicActor object`

        - `type: optional "anthropic_actor"`

          default: anthropic_actor

        - `email_address: optional string or null`

          format: email

      - `SystemActor object`

        Automated background processing performed by Anthropic systems, acting
        without a user or customer credential.

        - `type: optional "system_actor"`

          default: system_actor

        - `service: optional string or null`

          Name of the automated process that performed the action, when known.

      - `AgentActor object`

        An agent acting under its own identity rather than a user's.

        - `type: optional "agent_actor"`

          default: agent_actor

        - `agent_id: string`

          The agent's ID, such as "cagt_01HX...".

      - `AdminAPIKeyActor object`

        - `type: optional "admin_api_key_actor"`

          default: admin_api_key_actor

        - `admin_api_key_id: string`

        - `ip_address: string`

        - `user_agent: string`

      - `ServiceAccountActor object`

        - `type: optional "service_account_actor"`

          default: service_account_actor

        - `ip_address: string`

        - `service_account_id: string`

        - `user_agent: string`

      - `ScimDirectorySyncActor object`

        - `type: optional "scim_directory_sync_actor"`

          default: scim_directory_sync_actor

        - `directory_id: string`

        - `workos_event_id: string`

        - `idp_connection_type: optional string or null`

      - `FederatedIdentityActor object`

        A federated external workload authenticated via a verified OIDC token.

        Carries the verified issuer, subject, and audience claims from the
        presented JWT.

        - `type: optional "federated_identity_actor"`

          default: federated_identity_actor

        - `issuer: string`

        - `subject: string`

        - `audience: optional array of string`

        - `ip_address: optional string or null`

        - `user_agent: optional string or null`

      - `FederatedActor object`

        An external identity asserted by a trusted provider — a cloud-provider
        gateway or a customer-registered federation issuer — acting without an
        Anthropic-provisioned account or service account.

        - `type: optional "federated_actor"`

          default: federated_actor

        - `provider: Aws or Azure or Gcp or Oidc`

          - `Aws object`

            Asserting party: the AWS account the organization is bound to.

            - `type: optional "aws"`

              default: aws

            - `account_id: string`

            - `signed_principal: string`

              The AWS-signed ARN of the IAM principal that requested the token.

          - `Azure object`

            Asserting party: the Azure subscription the organization is bound to.

            - `type: optional "azure"`

              default: azure

            - `subscription_id: string`

          - `Gcp object`

            Asserting party: the GCP project the organization is bound to.

            - `type: optional "gcp"`

              default: gcp

            - `project_number: string`

          - `Oidc object`

            Asserting party: a customer-registered OIDC federation issuer.

            - `type: optional "oidc"`

              default: oidc

            - `issuer: optional string or null`

              The federation issuer's URL. Null when the presented credential failed verification.

        - `ip_address: optional string or null`

        - `subject: optional string or null`

          The provider's verified identifier for the caller; its form depends on the provider.

        - `user_agent: optional string or null`

      - `AttestedDeviceActor object`

        An attested mobile device authenticated via Apple App Attest.

        - `type: optional "attested_device_actor"`

          default: attested_device_actor

        - `external_client_id: string`

        - `kid_hash: string`

        - `ip_address: optional string or null`

        - `user_agent: optional string or null`

    - `new_owner_id: string`

      Tagged ID of the member who became the primary owner.

    - `previous_owner_id: string`

      Tagged ID of the member who was the primary owner before the transfer.

    - `id: optional string`

      Unique identifier for the activity e.g. 'activity_abcd1234'

    - `created_at: optional string`

      When this activity occurred.

      format: date-time

    - `organization_id: optional string or null`

      Organization ID this activity is associated with

    - `organization_uuid: optional string or null`

      Organization UUID where the activity occurred. Null when the activity is not tied to an organization (for example, login and logout events or calls to the Compliance API).

  - `ClaudeProjectArchived object`

    A Claude project was archived.

    - `type: optional "claude_project_archived"`

      default: claude_project_archived

    - `actor: APIActor or UserActor or UnauthenticatedUserActor or 9 more`

      - `APIActor object`

        - `type: optional "api_actor"`

          default: api_actor

        - `api_key_id: string`

        - `ip_address: string`

        - `user_agent: string`

      - `UserActor object`

        - `type: optional "user_actor"`

          default: user_actor

        - `email_address: string`

          format: email

        - `ip_address: string`

        - `user_agent: string`

        - `user_id: string`

      - `UnauthenticatedUserActor object`

        - `type: optional "unauthenticated_user_actor"`

          default: unauthenticated_user_actor

        - `ip_address: string`

        - `user_agent: string`

        - `unauthenticated_email_address: optional string or null`

          format: email

      - `AnthropicActor object`

        - `type: optional "anthropic_actor"`

          default: anthropic_actor

        - `email_address: optional string or null`

          format: email

      - `SystemActor object`

        Automated background processing performed by Anthropic systems, acting
        without a user or customer credential.

        - `type: optional "system_actor"`

          default: system_actor

        - `service: optional string or null`

          Name of the automated process that performed the action, when known.

      - `AgentActor object`

        An agent acting under its own identity rather than a user's.

        - `type: optional "agent_actor"`

          default: agent_actor

        - `agent_id: string`

          The agent's ID, such as "cagt_01HX...".

      - `AdminAPIKeyActor object`

        - `type: optional "admin_api_key_actor"`

          default: admin_api_key_actor

        - `admin_api_key_id: string`

        - `ip_address: string`

        - `user_agent: string`

      - `ServiceAccountActor object`

        - `type: optional "service_account_actor"`

          default: service_account_actor

        - `ip_address: string`

        - `service_account_id: string`

        - `user_agent: string`

      - `ScimDirectorySyncActor object`

        - `type: optional "scim_directory_sync_actor"`

          default: scim_directory_sync_actor

        - `directory_id: string`

        - `workos_event_id: string`

        - `idp_connection_type: optional string or null`

      - `FederatedIdentityActor object`

        A federated external workload authenticated via a verified OIDC token.

        Carries the verified issuer, subject, and audience claims from the
        presented JWT.

        - `type: optional "federated_identity_actor"`

          default: federated_identity_actor

        - `issuer: string`

        - `subject: string`

        - `audience: optional array of string`

        - `ip_address: optional string or null`

        - `user_agent: optional string or null`

      - `FederatedActor object`

        An external identity asserted by a trusted provider — a cloud-provider
        gateway or a customer-registered federation issuer — acting without an
        Anthropic-provisioned account or service account.

        - `type: optional "federated_actor"`

          default: federated_actor

        - `provider: Aws or Azure or Gcp or Oidc`

          - `Aws object`

            Asserting party: the AWS account the organization is bound to.

            - `type: optional "aws"`

              default: aws

            - `account_id: string`

            - `signed_principal: string`

              The AWS-signed ARN of the IAM principal that requested the token.

          - `Azure object`

            Asserting party: the Azure subscription the organization is bound to.

            - `type: optional "azure"`

              default: azure

            - `subscription_id: string`

          - `Gcp object`

            Asserting party: the GCP project the organization is bound to.

            - `type: optional "gcp"`

              default: gcp

            - `project_number: string`

          - `Oidc object`

            Asserting party: a customer-registered OIDC federation issuer.

            - `type: optional "oidc"`

              default: oidc

            - `issuer: optional string or null`

              The federation issuer's URL. Null when the presented credential failed verification.

        - `ip_address: optional string or null`

        - `subject: optional string or null`

          The provider's verified identifier for the caller; its form depends on the provider.

        - `user_agent: optional string or null`

      - `AttestedDeviceActor object`

        An attested mobile device authenticated via Apple App Attest.

        - `type: optional "attested_device_actor"`

          default: attested_device_actor

        - `external_client_id: string`

        - `kid_hash: string`

        - `ip_address: optional string or null`

        - `user_agent: optional string or null`

    - `claude_project_id: string`

      Tagged ID of the project that was archived, e.g. "claude_proj_01HX...".

    - `id: optional string`

      Unique identifier for the activity e.g. 'activity_abcd1234'

    - `created_at: optional string`

      When this activity occurred.

      format: date-time

    - `organization_id: optional string or null`

      Organization ID this activity is associated with

    - `organization_uuid: optional string or null`

      Organization UUID where the activity occurred. Null when the activity is not tied to an organization (for example, login and logout events or calls to the Compliance API).

  - `ClaudeProjectCreated object`

    A Claude project was created.

    - `type: optional "claude_project_created"`

      default: claude_project_created

    - `actor: APIActor or UserActor or UnauthenticatedUserActor or 9 more`

      - `APIActor object`

        - `type: optional "api_actor"`

          default: api_actor

        - `api_key_id: string`

        - `ip_address: string`

        - `user_agent: string`

      - `UserActor object`

        - `type: optional "user_actor"`

          default: user_actor

        - `email_address: string`

          format: email

        - `ip_address: string`

        - `user_agent: string`

        - `user_id: string`

      - `UnauthenticatedUserActor object`

        - `type: optional "unauthenticated_user_actor"`

          default: unauthenticated_user_actor

        - `ip_address: string`

        - `user_agent: string`

        - `unauthenticated_email_address: optional string or null`

          format: email

      - `AnthropicActor object`

        - `type: optional "anthropic_actor"`

          default: anthropic_actor

        - `email_address: optional string or null`

          format: email

      - `SystemActor object`

        Automated background processing performed by Anthropic systems, acting
        without a user or customer credential.

        - `type: optional "system_actor"`

          default: system_actor

        - `service: optional string or null`

          Name of the automated process that performed the action, when known.

      - `AgentActor object`

        An agent acting under its own identity rather than a user's.

        - `type: optional "agent_actor"`

          default: agent_actor

        - `agent_id: string`

          The agent's ID, such as "cagt_01HX...".

      - `AdminAPIKeyActor object`

        - `type: optional "admin_api_key_actor"`

          default: admin_api_key_actor

        - `admin_api_key_id: string`

        - `ip_address: string`

        - `user_agent: string`

      - `ServiceAccountActor object`

        - `type: optional "service_account_actor"`

          default: service_account_actor

        - `ip_address: string`

        - `service_account_id: string`

        - `user_agent: string`

      - `ScimDirectorySyncActor object`

        - `type: optional "scim_directory_sync_actor"`

          default: scim_directory_sync_actor

        - `directory_id: string`

        - `workos_event_id: string`

        - `idp_connection_type: optional string or null`

      - `FederatedIdentityActor object`

        A federated external workload authenticated via a verified OIDC token.

        Carries the verified issuer, subject, and audience claims from the
        presented JWT.

        - `type: optional "federated_identity_actor"`

          default: federated_identity_actor

        - `issuer: string`

        - `subject: string`

        - `audience: optional array of string`

        - `ip_address: optional string or null`

        - `user_agent: optional string or null`

      - `FederatedActor object`

        An external identity asserted by a trusted provider — a cloud-provider
        gateway or a customer-registered federation issuer — acting without an
        Anthropic-provisioned account or service account.

        - `type: optional "federated_actor"`

          default: federated_actor

        - `provider: Aws or Azure or Gcp or Oidc`

          - `Aws object`

            Asserting party: the AWS account the organization is bound to.

            - `type: optional "aws"`

              default: aws

            - `account_id: string`

            - `signed_principal: string`

              The AWS-signed ARN of the IAM principal that requested the token.

          - `Azure object`

            Asserting party: the Azure subscription the organization is bound to.

            - `type: optional "azure"`

              default: azure

            - `subscription_id: string`

          - `Gcp object`

            Asserting party: the GCP project the organization is bound to.

            - `type: optional "gcp"`

              default: gcp

            - `project_number: string`

          - `Oidc object`

            Asserting party: a customer-registered OIDC federation issuer.

            - `type: optional "oidc"`

              default: oidc

            - `issuer: optional string or null`

              The federation issuer's URL. Null when the presented credential failed verification.

        - `ip_address: optional string or null`

        - `subject: optional string or null`

          The provider's verified identifier for the caller; its form depends on the provider.

        - `user_agent: optional string or null`

      - `AttestedDeviceActor object`

        An attested mobile device authenticated via Apple App Attest.

        - `type: optional "attested_device_actor"`

          default: attested_device_actor

        - `external_client_id: string`

        - `kid_hash: string`

        - `ip_address: optional string or null`

        - `user_agent: optional string or null`

    - `claude_project_id: string`

      Tagged ID of the project that was created, e.g. "claude_proj_01HX...".

    - `id: optional string`

      Unique identifier for the activity e.g. 'activity_abcd1234'

    - `created_at: optional string`

      When this activity occurred.

      format: date-time

    - `organization_id: optional string or null`

      Organization ID this activity is associated with

    - `organization_uuid: optional string or null`

      Organization UUID where the activity occurred. Null when the activity is not tied to an organization (for example, login and logout events or calls to the Compliance API).

  - `ClaudeProjectDeleted object`

    A Claude project was deleted.

    - `type: optional "claude_project_deleted"`

      default: claude_project_deleted

    - `actor: APIActor or UserActor or UnauthenticatedUserActor or 9 more`

      - `APIActor object`

        - `type: optional "api_actor"`

          default: api_actor

        - `api_key_id: string`

        - `ip_address: string`

        - `user_agent: string`

      - `UserActor object`

        - `type: optional "user_actor"`

          default: user_actor

        - `email_address: string`

          format: email

        - `ip_address: string`

        - `user_agent: string`

        - `user_id: string`

      - `UnauthenticatedUserActor object`

        - `type: optional "unauthenticated_user_actor"`

          default: unauthenticated_user_actor

        - `ip_address: string`

        - `user_agent: string`

        - `unauthenticated_email_address: optional string or null`

          format: email

      - `AnthropicActor object`

        - `type: optional "anthropic_actor"`

          default: anthropic_actor

        - `email_address: optional string or null`

          format: email

      - `SystemActor object`

        Automated background processing performed by Anthropic systems, acting
        without a user or customer credential.

        - `type: optional "system_actor"`

          default: system_actor

        - `service: optional string or null`

          Name of the automated process that performed the action, when known.

      - `AgentActor object`

        An agent acting under its own identity rather than a user's.

        - `type: optional "agent_actor"`

          default: agent_actor

        - `agent_id: string`

          The agent's ID, such as "cagt_01HX...".

      - `AdminAPIKeyActor object`

        - `type: optional "admin_api_key_actor"`

          default: admin_api_key_actor

        - `admin_api_key_id: string`

        - `ip_address: string`

        - `user_agent: string`

      - `ServiceAccountActor object`

        - `type: optional "service_account_actor"`

          default: service_account_actor

        - `ip_address: string`

        - `service_account_id: string`

        - `user_agent: string`

      - `ScimDirectorySyncActor object`

        - `type: optional "scim_directory_sync_actor"`

          default: scim_directory_sync_actor

        - `directory_id: string`

        - `workos_event_id: string`

        - `idp_connection_type: optional string or null`

      - `FederatedIdentityActor object`

        A federated external workload authenticated via a verified OIDC token.

        Carries the verified issuer, subject, and audience claims from the
        presented JWT.

        - `type: optional "federated_identity_actor"`

          default: federated_identity_actor

        - `issuer: string`

        - `subject: string`

        - `audience: optional array of string`

        - `ip_address: optional string or null`

        - `user_agent: optional string or null`

      - `FederatedActor object`

        An external identity asserted by a trusted provider — a cloud-provider
        gateway or a customer-registered federation issuer — acting without an
        Anthropic-provisioned account or service account.

        - `type: optional "federated_actor"`

          default: federated_actor

        - `provider: Aws or Azure or Gcp or Oidc`

          - `Aws object`

            Asserting party: the AWS account the organization is bound to.

            - `type: optional "aws"`

              default: aws

            - `account_id: string`

            - `signed_principal: string`

              The AWS-signed ARN of the IAM principal that requested the token.

          - `Azure object`

            Asserting party: the Azure subscription the organization is bound to.

            - `type: optional "azure"`

              default: azure

            - `subscription_id: string`

          - `Gcp object`

            Asserting party: the GCP project the organization is bound to.

            - `type: optional "gcp"`

              default: gcp

            - `project_number: string`

          - `Oidc object`

            Asserting party: a customer-registered OIDC federation issuer.

            - `type: optional "oidc"`

              default: oidc

            - `issuer: optional string or null`

              The federation issuer's URL. Null when the presented credential failed verification.

        - `ip_address: optional string or null`

        - `subject: optional string or null`

          The provider's verified identifier for the caller; its form depends on the provider.

        - `user_agent: optional string or null`

      - `AttestedDeviceActor object`

        An attested mobile device authenticated via Apple App Attest.

        - `type: optional "attested_device_actor"`

          default: attested_device_actor

        - `external_client_id: string`

        - `kid_hash: string`

        - `ip_address: optional string or null`

        - `user_agent: optional string or null`

    - `claude_project_id: string`

      Tagged ID of the project that was deleted, e.g. "claude_proj_01HX...".

    - `id: optional string`

      Unique identifier for the activity e.g. 'activity_abcd1234'

    - `created_at: optional string`

      When this activity occurred.

      format: date-time

    - `organization_id: optional string or null`

      Organization ID this activity is associated with

    - `organization_uuid: optional string or null`

      Organization UUID where the activity occurred. Null when the activity is not tied to an organization (for example, login and logout events or calls to the Compliance API).

  - `ClaudeProjectDocumentAccessFailed object`

    An attempt to access a document in a Claude project failed.

    - `type: optional "claude_project_document_access_failed"`

      default: claude_project_document_access_failed

    - `actor: APIActor or UserActor or UnauthenticatedUserActor or 9 more`

      - `APIActor object`

        - `type: optional "api_actor"`

          default: api_actor

        - `api_key_id: string`

        - `ip_address: string`

        - `user_agent: string`

      - `UserActor object`

        - `type: optional "user_actor"`

          default: user_actor

        - `email_address: string`

          format: email

        - `ip_address: string`

        - `user_agent: string`

        - `user_id: string`

      - `UnauthenticatedUserActor object`

        - `type: optional "unauthenticated_user_actor"`

          default: unauthenticated_user_actor

        - `ip_address: string`

        - `user_agent: string`

        - `unauthenticated_email_address: optional string or null`

          format: email

      - `AnthropicActor object`

        - `type: optional "anthropic_actor"`

          default: anthropic_actor

        - `email_address: optional string or null`

          format: email

      - `SystemActor object`

        Automated background processing performed by Anthropic systems, acting
        without a user or customer credential.

        - `type: optional "system_actor"`

          default: system_actor

        - `service: optional string or null`

          Name of the automated process that performed the action, when known.

      - `AgentActor object`

        An agent acting under its own identity rather than a user's.

        - `type: optional "agent_actor"`

          default: agent_actor

        - `agent_id: string`

          The agent's ID, such as "cagt_01HX...".

      - `AdminAPIKeyActor object`

        - `type: optional "admin_api_key_actor"`

          default: admin_api_key_actor

        - `admin_api_key_id: string`

        - `ip_address: string`

        - `user_agent: string`

      - `ServiceAccountActor object`

        - `type: optional "service_account_actor"`

          default: service_account_actor

        - `ip_address: string`

        - `service_account_id: string`

        - `user_agent: string`

      - `ScimDirectorySyncActor object`

        - `type: optional "scim_directory_sync_actor"`

          default: scim_directory_sync_actor

        - `directory_id: string`

        - `workos_event_id: string`

        - `idp_connection_type: optional string or null`

      - `FederatedIdentityActor object`

        A federated external workload authenticated via a verified OIDC token.

        Carries the verified issuer, subject, and audience claims from the
        presented JWT.

        - `type: optional "federated_identity_actor"`

          default: federated_identity_actor

        - `issuer: string`

        - `subject: string`

        - `audience: optional array of string`

        - `ip_address: optional string or null`

        - `user_agent: optional string or null`

      - `FederatedActor object`

        An external identity asserted by a trusted provider — a cloud-provider
        gateway or a customer-registered federation issuer — acting without an
        Anthropic-provisioned account or service account.

        - `type: optional "federated_actor"`

          default: federated_actor

        - `provider: Aws or Azure or Gcp or Oidc`

          - `Aws object`

            Asserting party: the AWS account the organization is bound to.

            - `type: optional "aws"`

              default: aws

            - `account_id: string`

            - `signed_principal: string`

              The AWS-signed ARN of the IAM principal that requested the token.

          - `Azure object`

            Asserting party: the Azure subscription the organization is bound to.

            - `type: optional "azure"`

              default: azure

            - `subscription_id: string`

          - `Gcp object`

            Asserting party: the GCP project the organization is bound to.

            - `type: optional "gcp"`

              default: gcp

            - `project_number: string`

          - `Oidc object`

            Asserting party: a customer-registered OIDC federation issuer.

            - `type: optional "oidc"`

              default: oidc

            - `issuer: optional string or null`

              The federation issuer's URL. Null when the presented credential failed verification.

        - `ip_address: optional string or null`

        - `subject: optional string or null`

          The provider's verified identifier for the caller; its form depends on the provider.

        - `user_agent: optional string or null`

      - `AttestedDeviceActor object`

        An attested mobile device authenticated via Apple App Attest.

        - `type: optional "attested_device_actor"`

          default: attested_device_actor

        - `external_client_id: string`

        - `kid_hash: string`

        - `ip_address: optional string or null`

        - `user_agent: optional string or null`

    - `claude_project_id: string`

      Tagged ID of the project the request targeted, e.g. "claude_proj_01HX...".

    - `id: optional string`

      Unique identifier for the activity e.g. 'activity_abcd1234'

    - `claude_project_document_id: optional string or null`

      Tagged ID of the document the request tried to access, e.g. "claude_proj_doc_01HX...". Absent when the request did not carry a well-formed document identifier.

    - `created_at: optional string`

      When this activity occurred.

      format: date-time

    - `organization_id: optional string or null`

      Organization ID this activity is associated with

    - `organization_uuid: optional string or null`

      Organization UUID where the activity occurred. Null when the activity is not tied to an organization (for example, login and logout events or calls to the Compliance API).

    - `filename: optional string or null`

      **Deprecated**

      No longer populated. Where `claude_project_document_id` is present, resolve the name via the Compliance API project documents endpoint.

  - `ClaudeProjectDocumentBulkDeletionAuditTruncated object`

    A bulk request to delete documents from a Claude project failed with more documents requested than were individually recorded in the audit log.

    - `type: optional "claude_project_document_bulk_deletion_audit_truncated"`

      default: claude_project_document_bulk_deletion_audit_truncated

    - `actor: APIActor or UserActor or UnauthenticatedUserActor or 9 more`

      - `APIActor object`

        - `type: optional "api_actor"`

          default: api_actor

        - `api_key_id: string`

        - `ip_address: string`

        - `user_agent: string`

      - `UserActor object`

        - `type: optional "user_actor"`

          default: user_actor

        - `email_address: string`

          format: email

        - `ip_address: string`

        - `user_agent: string`

        - `user_id: string`

      - `UnauthenticatedUserActor object`

        - `type: optional "unauthenticated_user_actor"`

          default: unauthenticated_user_actor

        - `ip_address: string`

        - `user_agent: string`

        - `unauthenticated_email_address: optional string or null`

          format: email

      - `AnthropicActor object`

        - `type: optional "anthropic_actor"`

          default: anthropic_actor

        - `email_address: optional string or null`

          format: email

      - `SystemActor object`

        Automated background processing performed by Anthropic systems, acting
        without a user or customer credential.

        - `type: optional "system_actor"`

          default: system_actor

        - `service: optional string or null`

          Name of the automated process that performed the action, when known.

      - `AgentActor object`

        An agent acting under its own identity rather than a user's.

        - `type: optional "agent_actor"`

          default: agent_actor

        - `agent_id: string`

          The agent's ID, such as "cagt_01HX...".

      - `AdminAPIKeyActor object`

        - `type: optional "admin_api_key_actor"`

          default: admin_api_key_actor

        - `admin_api_key_id: string`

        - `ip_address: string`

        - `user_agent: string`

      - `ServiceAccountActor object`

        - `type: optional "service_account_actor"`

          default: service_account_actor

        - `ip_address: string`

        - `service_account_id: string`

        - `user_agent: string`

      - `ScimDirectorySyncActor object`

        - `type: optional "scim_directory_sync_actor"`

          default: scim_directory_sync_actor

        - `directory_id: string`

        - `workos_event_id: string`

        - `idp_connection_type: optional string or null`

      - `FederatedIdentityActor object`

        A federated external workload authenticated via a verified OIDC token.

        Carries the verified issuer, subject, and audience claims from the
        presented JWT.

        - `type: optional "federated_identity_actor"`

          default: federated_identity_actor

        - `issuer: string`

        - `subject: string`

        - `audience: optional array of string`

        - `ip_address: optional string or null`

        - `user_agent: optional string or null`

      - `FederatedActor object`

        An external identity asserted by a trusted provider — a cloud-provider
        gateway or a customer-registered federation issuer — acting without an
        Anthropic-provisioned account or service account.

        - `type: optional "federated_actor"`

          default: federated_actor

        - `provider: Aws or Azure or Gcp or Oidc`

          - `Aws object`

            Asserting party: the AWS account the organization is bound to.

            - `type: optional "aws"`

              default: aws

            - `account_id: string`

            - `signed_principal: string`

              The AWS-signed ARN of the IAM principal that requested the token.

          - `Azure object`

            Asserting party: the Azure subscription the organization is bound to.

            - `type: optional "azure"`

              default: azure

            - `subscription_id: string`

          - `Gcp object`

            Asserting party: the GCP project the organization is bound to.

            - `type: optional "gcp"`

              default: gcp

            - `project_number: string`

          - `Oidc object`

            Asserting party: a customer-registered OIDC federation issuer.

            - `type: optional "oidc"`

              default: oidc

            - `issuer: optional string or null`

              The federation issuer's URL. Null when the presented credential failed verification.

        - `ip_address: optional string or null`

        - `subject: optional string or null`

          The provider's verified identifier for the caller; its form depends on the provider.

        - `user_agent: optional string or null`

      - `AttestedDeviceActor object`

        An attested mobile device authenticated via Apple App Attest.

        - `type: optional "attested_device_actor"`

          default: attested_device_actor

        - `external_client_id: string`

        - `kid_hash: string`

        - `ip_address: optional string or null`

        - `user_agent: optional string or null`

    - `audited_count: number`

      Number of documents that received an individual audit record.

    - `claude_project_id: string`

      Tagged ID of the project the bulk deletion targeted, e.g. "claude_proj_01HX...".

    - `requested_count: number`

      Total number of documents the request asked to delete.

    - `id: optional string`

      Unique identifier for the activity e.g. 'activity_abcd1234'

    - `created_at: optional string`

      When this activity occurred.

      format: date-time

    - `organization_id: optional string or null`

      Organization ID this activity is associated with

    - `organization_uuid: optional string or null`

      Organization UUID where the activity occurred. Null when the activity is not tied to an organization (for example, login and logout events or calls to the Compliance API).

  - `ClaudeProjectDocumentDeleted object`

    A document was deleted from a Claude project.

    - `type: optional "claude_project_document_deleted"`

      default: claude_project_document_deleted

    - `actor: APIActor or UserActor or UnauthenticatedUserActor or 9 more`

      - `APIActor object`

        - `type: optional "api_actor"`

          default: api_actor

        - `api_key_id: string`

        - `ip_address: string`

        - `user_agent: string`

      - `UserActor object`

        - `type: optional "user_actor"`

          default: user_actor

        - `email_address: string`

          format: email

        - `ip_address: string`

        - `user_agent: string`

        - `user_id: string`

      - `UnauthenticatedUserActor object`

        - `type: optional "unauthenticated_user_actor"`

          default: unauthenticated_user_actor

        - `ip_address: string`

        - `user_agent: string`

        - `unauthenticated_email_address: optional string or null`

          format: email

      - `AnthropicActor object`

        - `type: optional "anthropic_actor"`

          default: anthropic_actor

        - `email_address: optional string or null`

          format: email

      - `SystemActor object`

        Automated background processing performed by Anthropic systems, acting
        without a user or customer credential.

        - `type: optional "system_actor"`

          default: system_actor

        - `service: optional string or null`

          Name of the automated process that performed the action, when known.

      - `AgentActor object`

        An agent acting under its own identity rather than a user's.

        - `type: optional "agent_actor"`

          default: agent_actor

        - `agent_id: string`

          The agent's ID, such as "cagt_01HX...".

      - `AdminAPIKeyActor object`

        - `type: optional "admin_api_key_actor"`

          default: admin_api_key_actor

        - `admin_api_key_id: string`

        - `ip_address: string`

        - `user_agent: string`

      - `ServiceAccountActor object`

        - `type: optional "service_account_actor"`

          default: service_account_actor

        - `ip_address: string`

        - `service_account_id: string`

        - `user_agent: string`

      - `ScimDirectorySyncActor object`

        - `type: optional "scim_directory_sync_actor"`

          default: scim_directory_sync_actor

        - `directory_id: string`

        - `workos_event_id: string`

        - `idp_connection_type: optional string or null`

      - `FederatedIdentityActor object`

        A federated external workload authenticated via a verified OIDC token.

        Carries the verified issuer, subject, and audience claims from the
        presented JWT.

        - `type: optional "federated_identity_actor"`

          default: federated_identity_actor

        - `issuer: string`

        - `subject: string`

        - `audience: optional array of string`

        - `ip_address: optional string or null`

        - `user_agent: optional string or null`

      - `FederatedActor object`

        An external identity asserted by a trusted provider — a cloud-provider
        gateway or a customer-registered federation issuer — acting without an
        Anthropic-provisioned account or service account.

        - `type: optional "federated_actor"`

          default: federated_actor

        - `provider: Aws or Azure or Gcp or Oidc`

          - `Aws object`

            Asserting party: the AWS account the organization is bound to.

            - `type: optional "aws"`

              default: aws

            - `account_id: string`

            - `signed_principal: string`

              The AWS-signed ARN of the IAM principal that requested the token.

          - `Azure object`

            Asserting party: the Azure subscription the organization is bound to.

            - `type: optional "azure"`

              default: azure

            - `subscription_id: string`

          - `Gcp object`

            Asserting party: the GCP project the organization is bound to.

            - `type: optional "gcp"`

              default: gcp

            - `project_number: string`

          - `Oidc object`

            Asserting party: a customer-registered OIDC federation issuer.

            - `type: optional "oidc"`

              default: oidc

            - `issuer: optional string or null`

              The federation issuer's URL. Null when the presented credential failed verification.

        - `ip_address: optional string or null`

        - `subject: optional string or null`

          The provider's verified identifier for the caller; its form depends on the provider.

        - `user_agent: optional string or null`

      - `AttestedDeviceActor object`

        An attested mobile device authenticated via Apple App Attest.

        - `type: optional "attested_device_actor"`

          default: attested_device_actor

        - `external_client_id: string`

        - `kid_hash: string`

        - `ip_address: optional string or null`

        - `user_agent: optional string or null`

    - `claude_project_document_id: string`

      Tagged ID of the document that was deleted, e.g. "claude_proj_doc_01HX...".

    - `claude_project_id: string`

      Tagged ID of the project the document was deleted from, e.g. "claude_proj_01HX...".

    - `id: optional string`

      Unique identifier for the activity e.g. 'activity_abcd1234'

    - `created_at: optional string`

      When this activity occurred.

      format: date-time

    - `organization_id: optional string or null`

      Organization ID this activity is associated with

    - `organization_uuid: optional string or null`

      Organization UUID where the activity occurred. Null when the activity is not tied to an organization (for example, login and logout events or calls to the Compliance API).

    - `filename: optional string or null`

      **Deprecated**

      No longer populated. The name can't be looked up once the document is deleted.

  - `ClaudeProjectDocumentDeletionFailed object`

    A request to delete a document from a Claude project failed.

    - `type: optional "claude_project_document_deletion_failed"`

      default: claude_project_document_deletion_failed

    - `actor: APIActor or UserActor or UnauthenticatedUserActor or 9 more`

      - `APIActor object`

        - `type: optional "api_actor"`

          default: api_actor

        - `api_key_id: string`

        - `ip_address: string`

        - `user_agent: string`

      - `UserActor object`

        - `type: optional "user_actor"`

          default: user_actor

        - `email_address: string`

          format: email

        - `ip_address: string`

        - `user_agent: string`

        - `user_id: string`

      - `UnauthenticatedUserActor object`

        - `type: optional "unauthenticated_user_actor"`

          default: unauthenticated_user_actor

        - `ip_address: string`

        - `user_agent: string`

        - `unauthenticated_email_address: optional string or null`

          format: email

      - `AnthropicActor object`

        - `type: optional "anthropic_actor"`

          default: anthropic_actor

        - `email_address: optional string or null`

          format: email

      - `SystemActor object`

        Automated background processing performed by Anthropic systems, acting
        without a user or customer credential.

        - `type: optional "system_actor"`

          default: system_actor

        - `service: optional string or null`

          Name of the automated process that performed the action, when known.

      - `AgentActor object`

        An agent acting under its own identity rather than a user's.

        - `type: optional "agent_actor"`

          default: agent_actor

        - `agent_id: string`

          The agent's ID, such as "cagt_01HX...".

      - `AdminAPIKeyActor object`

        - `type: optional "admin_api_key_actor"`

          default: admin_api_key_actor

        - `admin_api_key_id: string`

        - `ip_address: string`

        - `user_agent: string`

      - `ServiceAccountActor object`

        - `type: optional "service_account_actor"`

          default: service_account_actor

        - `ip_address: string`

        - `service_account_id: string`

        - `user_agent: string`

      - `ScimDirectorySyncActor object`

        - `type: optional "scim_directory_sync_actor"`

          default: scim_directory_sync_actor

        - `directory_id: string`

        - `workos_event_id: string`

        - `idp_connection_type: optional string or null`

      - `FederatedIdentityActor object`

        A federated external workload authenticated via a verified OIDC token.

        Carries the verified issuer, subject, and audience claims from the
        presented JWT.

        - `type: optional "federated_identity_actor"`

          default: federated_identity_actor

        - `issuer: string`

        - `subject: string`

        - `audience: optional array of string`

        - `ip_address: optional string or null`

        - `user_agent: optional string or null`

      - `FederatedActor object`

        An external identity asserted by a trusted provider — a cloud-provider
        gateway or a customer-registered federation issuer — acting without an
        Anthropic-provisioned account or service account.

        - `type: optional "federated_actor"`

          default: federated_actor

        - `provider: Aws or Azure or Gcp or Oidc`

          - `Aws object`

            Asserting party: the AWS account the organization is bound to.

            - `type: optional "aws"`

              default: aws

            - `account_id: string`

            - `signed_principal: string`

              The AWS-signed ARN of the IAM principal that requested the token.

          - `Azure object`

            Asserting party: the Azure subscription the organization is bound to.

            - `type: optional "azure"`

              default: azure

            - `subscription_id: string`

          - `Gcp object`

            Asserting party: the GCP project the organization is bound to.

            - `type: optional "gcp"`

              default: gcp

            - `project_number: string`

          - `Oidc object`

            Asserting party: a customer-registered OIDC federation issuer.

            - `type: optional "oidc"`

              default: oidc

            - `issuer: optional string or null`

              The federation issuer's URL. Null when the presented credential failed verification.

        - `ip_address: optional string or null`

        - `subject: optional string or null`

          The provider's verified identifier for the caller; its form depends on the provider.

        - `user_agent: optional string or null`

      - `AttestedDeviceActor object`

        An attested mobile device authenticated via Apple App Attest.

        - `type: optional "attested_device_actor"`

          default: attested_device_actor

        - `external_client_id: string`

        - `kid_hash: string`

        - `ip_address: optional string or null`

        - `user_agent: optional string or null`

    - `claude_project_id: string`

      Tagged ID of the project the deletion targeted, e.g. "claude_proj_01HX...".

    - `id: optional string`

      Unique identifier for the activity e.g. 'activity_abcd1234'

    - `claude_project_document_id: optional string or null`

      Tagged ID of the document the deletion targeted, e.g. "claude_proj_doc_01HX...".

    - `created_at: optional string`

      When this activity occurred.

      format: date-time

    - `filename: optional string or null`

      Name of the document, when known.

    - `organization_id: optional string or null`

      Organization ID this activity is associated with

    - `organization_uuid: optional string or null`

      Organization UUID where the activity occurred. Null when the activity is not tied to an organization (for example, login and logout events or calls to the Compliance API).

  - `ClaudeProjectDocumentUpdated object`

    The content of a document in a Claude project was replaced in place.

    - `type: optional "claude_project_document_updated"`

      default: claude_project_document_updated

    - `actor: APIActor or UserActor or UnauthenticatedUserActor or 9 more`

      - `APIActor object`

        - `type: optional "api_actor"`

          default: api_actor

        - `api_key_id: string`

        - `ip_address: string`

        - `user_agent: string`

      - `UserActor object`

        - `type: optional "user_actor"`

          default: user_actor

        - `email_address: string`

          format: email

        - `ip_address: string`

        - `user_agent: string`

        - `user_id: string`

      - `UnauthenticatedUserActor object`

        - `type: optional "unauthenticated_user_actor"`

          default: unauthenticated_user_actor

        - `ip_address: string`

        - `user_agent: string`

        - `unauthenticated_email_address: optional string or null`

          format: email

      - `AnthropicActor object`

        - `type: optional "anthropic_actor"`

          default: anthropic_actor

        - `email_address: optional string or null`

          format: email

      - `SystemActor object`

        Automated background processing performed by Anthropic systems, acting
        without a user or customer credential.

        - `type: optional "system_actor"`

          default: system_actor

        - `service: optional string or null`

          Name of the automated process that performed the action, when known.

      - `AgentActor object`

        An agent acting under its own identity rather than a user's.

        - `type: optional "agent_actor"`

          default: agent_actor

        - `agent_id: string`

          The agent's ID, such as "cagt_01HX...".

      - `AdminAPIKeyActor object`

        - `type: optional "admin_api_key_actor"`

          default: admin_api_key_actor

        - `admin_api_key_id: string`

        - `ip_address: string`

        - `user_agent: string`

      - `ServiceAccountActor object`

        - `type: optional "service_account_actor"`

          default: service_account_actor

        - `ip_address: string`

        - `service_account_id: string`

        - `user_agent: string`

      - `ScimDirectorySyncActor object`

        - `type: optional "scim_directory_sync_actor"`

          default: scim_directory_sync_actor

        - `directory_id: string`

        - `workos_event_id: string`

        - `idp_connection_type: optional string or null`

      - `FederatedIdentityActor object`

        A federated external workload authenticated via a verified OIDC token.

        Carries the verified issuer, subject, and audience claims from the
        presented JWT.

        - `type: optional "federated_identity_actor"`

          default: federated_identity_actor

        - `issuer: string`

        - `subject: string`

        - `audience: optional array of string`

        - `ip_address: optional string or null`

        - `user_agent: optional string or null`

      - `FederatedActor object`

        An external identity asserted by a trusted provider — a cloud-provider
        gateway or a customer-registered federation issuer — acting without an
        Anthropic-provisioned account or service account.

        - `type: optional "federated_actor"`

          default: federated_actor

        - `provider: Aws or Azure or Gcp or Oidc`

          - `Aws object`

            Asserting party: the AWS account the organization is bound to.

            - `type: optional "aws"`

              default: aws

            - `account_id: string`

            - `signed_principal: string`

              The AWS-signed ARN of the IAM principal that requested the token.

          - `Azure object`

            Asserting party: the Azure subscription the organization is bound to.

            - `type: optional "azure"`

              default: azure

            - `subscription_id: string`

          - `Gcp object`

            Asserting party: the GCP project the organization is bound to.

            - `type: optional "gcp"`

              default: gcp

            - `project_number: string`

          - `Oidc object`

            Asserting party: a customer-registered OIDC federation issuer.

            - `type: optional "oidc"`

              default: oidc

            - `issuer: optional string or null`

              The federation issuer's URL. Null when the presented credential failed verification.

        - `ip_address: optional string or null`

        - `subject: optional string or null`

          The provider's verified identifier for the caller; its form depends on the provider.

        - `user_agent: optional string or null`

      - `AttestedDeviceActor object`

        An attested mobile device authenticated via Apple App Attest.

        - `type: optional "attested_device_actor"`

          default: attested_device_actor

        - `external_client_id: string`

        - `kid_hash: string`

        - `ip_address: optional string or null`

        - `user_agent: optional string or null`

    - `claude_project_document_id: string`

      Tagged ID of the document whose content was replaced, e.g. "claude_proj_doc_01HX...".

    - `claude_project_id: string`

      Tagged ID of the project containing the document, e.g. "claude_proj_01HX...".

    - `id: optional string`

      Unique identifier for the activity e.g. 'activity_abcd1234'

    - `created_at: optional string`

      When this activity occurred.

      format: date-time

    - `inference_hooks_not_checked_reason: optional "circuit_breaker_tripped" or "failed_open" or "unspecified" or null`

      Why the new content was stored with no verdict from the Inference hooks endpoint. Absent when the content was checked. Absence does not prove that a check ran. The field is also absent in shadow mode, when the Inference hooks rollout percentage left the content out, where no check applies to this upload, and on records from before this field existed.

      - `"circuit_breaker_tripped"`

      - `"failed_open"`

      - `"unspecified"`

    - `organization_id: optional string or null`

      Organization ID this activity is associated with

    - `organization_uuid: optional string or null`

      Organization UUID where the activity occurred. Null when the activity is not tied to an organization (for example, login and logout events or calls to the Compliance API).

    - `filename: optional string or null`

      **Deprecated**

      No longer populated: the feed carries the object id; resolve the name via the Compliance API.

  - `ClaudeProjectDocumentUploaded object`

    A document was uploaded to a Claude project.

    - `type: optional "claude_project_document_uploaded"`

      default: claude_project_document_uploaded

    - `actor: APIActor or UserActor or UnauthenticatedUserActor or 9 more`

      - `APIActor object`

        - `type: optional "api_actor"`

          default: api_actor

        - `api_key_id: string`

        - `ip_address: string`

        - `user_agent: string`

      - `UserActor object`

        - `type: optional "user_actor"`

          default: user_actor

        - `email_address: string`

          format: email

        - `ip_address: string`

        - `user_agent: string`

        - `user_id: string`

      - `UnauthenticatedUserActor object`

        - `type: optional "unauthenticated_user_actor"`

          default: unauthenticated_user_actor

        - `ip_address: string`

        - `user_agent: string`

        - `unauthenticated_email_address: optional string or null`

          format: email

      - `AnthropicActor object`

        - `type: optional "anthropic_actor"`

          default: anthropic_actor

        - `email_address: optional string or null`

          format: email

      - `SystemActor object`

        Automated background processing performed by Anthropic systems, acting
        without a user or customer credential.

        - `type: optional "system_actor"`

          default: system_actor

        - `service: optional string or null`

          Name of the automated process that performed the action, when known.

      - `AgentActor object`

        An agent acting under its own identity rather than a user's.

        - `type: optional "agent_actor"`

          default: agent_actor

        - `agent_id: string`

          The agent's ID, such as "cagt_01HX...".

      - `AdminAPIKeyActor object`

        - `type: optional "admin_api_key_actor"`

          default: admin_api_key_actor

        - `admin_api_key_id: string`

        - `ip_address: string`

        - `user_agent: string`

      - `ServiceAccountActor object`

        - `type: optional "service_account_actor"`

          default: service_account_actor

        - `ip_address: string`

        - `service_account_id: string`

        - `user_agent: string`

      - `ScimDirectorySyncActor object`

        - `type: optional "scim_directory_sync_actor"`

          default: scim_directory_sync_actor

        - `directory_id: string`

        - `workos_event_id: string`

        - `idp_connection_type: optional string or null`

      - `FederatedIdentityActor object`

        A federated external workload authenticated via a verified OIDC token.

        Carries the verified issuer, subject, and audience claims from the
        presented JWT.

        - `type: optional "federated_identity_actor"`

          default: federated_identity_actor

        - `issuer: string`

        - `subject: string`

        - `audience: optional array of string`

        - `ip_address: optional string or null`

        - `user_agent: optional string or null`

      - `FederatedActor object`

        An external identity asserted by a trusted provider — a cloud-provider
        gateway or a customer-registered federation issuer — acting without an
        Anthropic-provisioned account or service account.

        - `type: optional "federated_actor"`

          default: federated_actor

        - `provider: Aws or Azure or Gcp or Oidc`

          - `Aws object`

            Asserting party: the AWS account the organization is bound to.

            - `type: optional "aws"`

              default: aws

            - `account_id: string`

            - `signed_principal: string`

              The AWS-signed ARN of the IAM principal that requested the token.

          - `Azure object`

            Asserting party: the Azure subscription the organization is bound to.

            - `type: optional "azure"`

              default: azure

            - `subscription_id: string`

          - `Gcp object`

            Asserting party: the GCP project the organization is bound to.

            - `type: optional "gcp"`

              default: gcp

            - `project_number: string`

          - `Oidc object`

            Asserting party: a customer-registered OIDC federation issuer.

            - `type: optional "oidc"`

              default: oidc

            - `issuer: optional string or null`

              The federation issuer's URL. Null when the presented credential failed verification.

        - `ip_address: optional string or null`

        - `subject: optional string or null`

          The provider's verified identifier for the caller; its form depends on the provider.

        - `user_agent: optional string or null`

      - `AttestedDeviceActor object`

        An attested mobile device authenticated via Apple App Attest.

        - `type: optional "attested_device_actor"`

          default: attested_device_actor

        - `external_client_id: string`

        - `kid_hash: string`

        - `ip_address: optional string or null`

        - `user_agent: optional string or null`

    - `claude_project_document_id: string`

      Tagged ID of the document that was uploaded, e.g. "claude_proj_doc_01HX...".

    - `claude_project_id: string`

      Tagged ID of the project the document was uploaded to, e.g. "claude_proj_01HX...".

    - `id: optional string`

      Unique identifier for the activity e.g. 'activity_abcd1234'

    - `created_at: optional string`

      When this activity occurred.

      format: date-time

    - `inference_hooks_not_checked_reason: optional "circuit_breaker_tripped" or "failed_open" or "unspecified" or null`

      Why this document was stored with no verdict from the Inference hooks endpoint. Absent when the document was checked. Absence does not prove that a check ran. The field is also absent in shadow mode, when the Inference hooks rollout percentage left the document out, where no check applies to this upload, and on records from before this field existed.

      - `"circuit_breaker_tripped"`

      - `"failed_open"`

      - `"unspecified"`

    - `organization_id: optional string or null`

      Organization ID this activity is associated with

    - `organization_uuid: optional string or null`

      Organization UUID where the activity occurred. Null when the activity is not tied to an organization (for example, login and logout events or calls to the Compliance API).

    - `purview_sensitivity_labels: optional Found or NotApplicable or Unreadable or NotChecked or null`

      The Microsoft Purview sensitivity labels of the file that the document's text was extracted from. Null or absent when no answer was recorded, for example because Anthropic had not enabled this field for the organization, or because the document was saved from text alone, without its file. An absent value does not show that the field was off. Only `found` with an empty `labels` means that no label was found in the file. `found` alone does not mean that there was one, so a rule that looks for labeled files must test the entries of `labels` and not only `type`. Treat a `type` that you do not recognize as an answer that is not known. The values come from unsigned text inside the file, so they are a signal to alert on and not proof of how the file is classified. They are not encrypted with the organization's customer-managed key, if it has one.

      - `Found object`

        The file's labels were read. If `labels` is empty, every place where a file of this type can store a label was read, and the file has no label other than ones marked disabled or removed.

        - `type: optional "found"`

          default: found

        - `labels: optional array of object`

          The labels that the file applies, in no particular order: at most 16, and no two with the same `label_id` and `entra_tenant_id`. If there is at least one, others may exist, because part of the file could not be read, the file names more than 16, or an ID in it is not a GUID.

          - `label_id: string`

            ID of the label in Microsoft Purview, a lowercase GUID.

          - `entra_tenant_id: optional string or null`

            Directory (tenant) ID of the Microsoft Entra tenant that the label belongs to, a lowercase GUID. Null or absent when the file does not name exactly one tenant for the label, or names something that is not a GUID.

          - `has_protection: optional boolean or null`

            Whether the file says that the label encrypts it. Null or absent when the file does not say.

          - `label_name: optional string or null`

            The name that the file gives the label, at most 256 characters. Returned only in file metadata and on the files of chat messages, not in the Activity Feed. It can differ from the label's display name in Microsoft Purview, so use `label_id` to look that up. Null or absent when no name was recorded, for example because the file stores no usable name or was uploaded before Anthropic began recording names.

          - `set_at: optional string or null`

            When the file says the label was applied, in UTC and whole seconds. Null or absent when it gives no time that can be read.

            format: date-time

      - `NotApplicable object`

        Labels are not read from files of this type, whether or not such a file could hold one.

        - `type: optional "not_applicable"`

          default: not_applicable

      - `Unreadable object`

        No label could be read because of the file itself, for example because it is damaged or in an older Office format such as .doc.

        - `type: optional "unreadable"`

          default: unreadable

      - `NotChecked object`

        The read was not made or not completed for a reason that has nothing to do with the file's content, such as a timeout.

        - `type: optional "not_checked"`

          default: not_checked

    - `filename: optional string or null`

      **Deprecated**

      No longer populated: the feed carries the object id; resolve the name via the Compliance API.

  - `ClaudeProjectDocumentViewed object`

    A document in a Claude project was viewed.

    - `type: optional "claude_project_document_viewed"`

      default: claude_project_document_viewed

    - `actor: APIActor or UserActor or UnauthenticatedUserActor or 9 more`

      - `APIActor object`

        - `type: optional "api_actor"`

          default: api_actor

        - `api_key_id: string`

        - `ip_address: string`

        - `user_agent: string`

      - `UserActor object`

        - `type: optional "user_actor"`

          default: user_actor

        - `email_address: string`

          format: email

        - `ip_address: string`

        - `user_agent: string`

        - `user_id: string`

      - `UnauthenticatedUserActor object`

        - `type: optional "unauthenticated_user_actor"`

          default: unauthenticated_user_actor

        - `ip_address: string`

        - `user_agent: string`

        - `unauthenticated_email_address: optional string or null`

          format: email

      - `AnthropicActor object`

        - `type: optional "anthropic_actor"`

          default: anthropic_actor

        - `email_address: optional string or null`

          format: email

      - `SystemActor object`

        Automated background processing performed by Anthropic systems, acting
        without a user or customer credential.

        - `type: optional "system_actor"`

          default: system_actor

        - `service: optional string or null`

          Name of the automated process that performed the action, when known.

      - `AgentActor object`

        An agent acting under its own identity rather than a user's.

        - `type: optional "agent_actor"`

          default: agent_actor

        - `agent_id: string`

          The agent's ID, such as "cagt_01HX...".

      - `AdminAPIKeyActor object`

        - `type: optional "admin_api_key_actor"`

          default: admin_api_key_actor

        - `admin_api_key_id: string`

        - `ip_address: string`

        - `user_agent: string`

      - `ServiceAccountActor object`

        - `type: optional "service_account_actor"`

          default: service_account_actor

        - `ip_address: string`

        - `service_account_id: string`

        - `user_agent: string`

      - `ScimDirectorySyncActor object`

        - `type: optional "scim_directory_sync_actor"`

          default: scim_directory_sync_actor

        - `directory_id: string`

        - `workos_event_id: string`

        - `idp_connection_type: optional string or null`

      - `FederatedIdentityActor object`

        A federated external workload authenticated via a verified OIDC token.

        Carries the verified issuer, subject, and audience claims from the
        presented JWT.

        - `type: optional "federated_identity_actor"`

          default: federated_identity_actor

        - `issuer: string`

        - `subject: string`

        - `audience: optional array of string`

        - `ip_address: optional string or null`

        - `user_agent: optional string or null`

      - `FederatedActor object`

        An external identity asserted by a trusted provider — a cloud-provider
        gateway or a customer-registered federation issuer — acting without an
        Anthropic-provisioned account or service account.

        - `type: optional "federated_actor"`

          default: federated_actor

        - `provider: Aws or Azure or Gcp or Oidc`

          - `Aws object`

            Asserting party: the AWS account the organization is bound to.

            - `type: optional "aws"`

              default: aws

            - `account_id: string`

            - `signed_principal: string`

              The AWS-signed ARN of the IAM principal that requested the token.

          - `Azure object`

            Asserting party: the Azure subscription the organization is bound to.

            - `type: optional "azure"`

              default: azure

            - `subscription_id: string`

          - `Gcp object`

            Asserting party: the GCP project the organization is bound to.

            - `type: optional "gcp"`

              default: gcp

            - `project_number: string`

          - `Oidc object`

            Asserting party: a customer-registered OIDC federation issuer.

            - `type: optional "oidc"`

              default: oidc

            - `issuer: optional string or null`

              The federation issuer's URL. Null when the presented credential failed verification.

        - `ip_address: optional string or null`

        - `subject: optional string or null`

          The provider's verified identifier for the caller; its form depends on the provider.

        - `user_agent: optional string or null`

      - `AttestedDeviceActor object`

        An attested mobile device authenticated via Apple App Attest.

        - `type: optional "attested_device_actor"`

          default: attested_device_actor

        - `external_client_id: string`

        - `kid_hash: string`

        - `ip_address: optional string or null`

        - `user_agent: optional string or null`

    - `claude_project_document_id: string`

      Tagged ID of the document that was viewed, e.g. "claude_proj_doc_01HX...".

    - `claude_project_id: string`

      Tagged ID of the project containing the document, e.g. "claude_proj_01HX...".

    - `id: optional string`

      Unique identifier for the activity e.g. 'activity_abcd1234'

    - `created_at: optional string`

      When this activity occurred.

      format: date-time

    - `organization_id: optional string or null`

      Organization ID this activity is associated with

    - `organization_uuid: optional string or null`

      Organization UUID where the activity occurred. Null when the activity is not tied to an organization (for example, login and logout events or calls to the Compliance API).

    - `filename: optional string or null`

      **Deprecated**

      No longer populated: the feed carries the object id; resolve the name via the Compliance API.

  - `ClaudeProjectFileAccessFailed object`

    An attempt to access a file in a Claude project failed.

    - `type: optional "claude_project_file_access_failed"`

      default: claude_project_file_access_failed

    - `actor: APIActor or UserActor or UnauthenticatedUserActor or 9 more`

      - `APIActor object`

        - `type: optional "api_actor"`

          default: api_actor

        - `api_key_id: string`

        - `ip_address: string`

        - `user_agent: string`

      - `UserActor object`

        - `type: optional "user_actor"`

          default: user_actor

        - `email_address: string`

          format: email

        - `ip_address: string`

        - `user_agent: string`

        - `user_id: string`

      - `UnauthenticatedUserActor object`

        - `type: optional "unauthenticated_user_actor"`

          default: unauthenticated_user_actor

        - `ip_address: string`

        - `user_agent: string`

        - `unauthenticated_email_address: optional string or null`

          format: email

      - `AnthropicActor object`

        - `type: optional "anthropic_actor"`

          default: anthropic_actor

        - `email_address: optional string or null`

          format: email

      - `SystemActor object`

        Automated background processing performed by Anthropic systems, acting
        without a user or customer credential.

        - `type: optional "system_actor"`

          default: system_actor

        - `service: optional string or null`

          Name of the automated process that performed the action, when known.

      - `AgentActor object`

        An agent acting under its own identity rather than a user's.

        - `type: optional "agent_actor"`

          default: agent_actor

        - `agent_id: string`

          The agent's ID, such as "cagt_01HX...".

      - `AdminAPIKeyActor object`

        - `type: optional "admin_api_key_actor"`

          default: admin_api_key_actor

        - `admin_api_key_id: string`

        - `ip_address: string`

        - `user_agent: string`

      - `ServiceAccountActor object`

        - `type: optional "service_account_actor"`

          default: service_account_actor

        - `ip_address: string`

        - `service_account_id: string`

        - `user_agent: string`

      - `ScimDirectorySyncActor object`

        - `type: optional "scim_directory_sync_actor"`

          default: scim_directory_sync_actor

        - `directory_id: string`

        - `workos_event_id: string`

        - `idp_connection_type: optional string or null`

      - `FederatedIdentityActor object`

        A federated external workload authenticated via a verified OIDC token.

        Carries the verified issuer, subject, and audience claims from the
        presented JWT.

        - `type: optional "federated_identity_actor"`

          default: federated_identity_actor

        - `issuer: string`

        - `subject: string`

        - `audience: optional array of string`

        - `ip_address: optional string or null`

        - `user_agent: optional string or null`

      - `FederatedActor object`

        An external identity asserted by a trusted provider — a cloud-provider
        gateway or a customer-registered federation issuer — acting without an
        Anthropic-provisioned account or service account.

        - `type: optional "federated_actor"`

          default: federated_actor

        - `provider: Aws or Azure or Gcp or Oidc`

          - `Aws object`

            Asserting party: the AWS account the organization is bound to.

            - `type: optional "aws"`

              default: aws

            - `account_id: string`

            - `signed_principal: string`

              The AWS-signed ARN of the IAM principal that requested the token.

          - `Azure object`

            Asserting party: the Azure subscription the organization is bound to.

            - `type: optional "azure"`

              default: azure

            - `subscription_id: string`

          - `Gcp object`

            Asserting party: the GCP project the organization is bound to.

            - `type: optional "gcp"`

              default: gcp

            - `project_number: string`

          - `Oidc object`

            Asserting party: a customer-registered OIDC federation issuer.

            - `type: optional "oidc"`

              default: oidc

            - `issuer: optional string or null`

              The federation issuer's URL. Null when the presented credential failed verification.

        - `ip_address: optional string or null`

        - `subject: optional string or null`

          The provider's verified identifier for the caller; its form depends on the provider.

        - `user_agent: optional string or null`

      - `AttestedDeviceActor object`

        An attested mobile device authenticated via Apple App Attest.

        - `type: optional "attested_device_actor"`

          default: attested_device_actor

        - `external_client_id: string`

        - `kid_hash: string`

        - `ip_address: optional string or null`

        - `user_agent: optional string or null`

    - `claude_file_id: string`

      Tagged ID of the file the request tried to access, e.g. "claude_file_01HX...".

    - `claude_project_id: string`

      Tagged ID of the project the request targeted, e.g. "claude_proj_01HX...".

    - `id: optional string`

      Unique identifier for the activity e.g. 'activity_abcd1234'

    - `created_at: optional string`

      When this activity occurred.

      format: date-time

    - `organization_id: optional string or null`

      Organization ID this activity is associated with

    - `organization_uuid: optional string or null`

      Organization UUID where the activity occurred. Null when the activity is not tied to an organization (for example, login and logout events or calls to the Compliance API).

  - `ClaudeProjectFileBulkDeletionAuditTruncated object`

    A bulk request to delete files from a Claude project failed with more files requested than were individually recorded in the audit log.

    - `type: optional "claude_project_file_bulk_deletion_audit_truncated"`

      default: claude_project_file_bulk_deletion_audit_truncated

    - `actor: APIActor or UserActor or UnauthenticatedUserActor or 9 more`

      - `APIActor object`

        - `type: optional "api_actor"`

          default: api_actor

        - `api_key_id: string`

        - `ip_address: string`

        - `user_agent: string`

      - `UserActor object`

        - `type: optional "user_actor"`

          default: user_actor

        - `email_address: string`

          format: email

        - `ip_address: string`

        - `user_agent: string`

        - `user_id: string`

      - `UnauthenticatedUserActor object`

        - `type: optional "unauthenticated_user_actor"`

          default: unauthenticated_user_actor

        - `ip_address: string`

        - `user_agent: string`

        - `unauthenticated_email_address: optional string or null`

          format: email

      - `AnthropicActor object`

        - `type: optional "anthropic_actor"`

          default: anthropic_actor

        - `email_address: optional string or null`

          format: email

      - `SystemActor object`

        Automated background processing performed by Anthropic systems, acting
        without a user or customer credential.

        - `type: optional "system_actor"`

          default: system_actor

        - `service: optional string or null`

          Name of the automated process that performed the action, when known.

      - `AgentActor object`

        An agent acting under its own identity rather than a user's.

        - `type: optional "agent_actor"`

          default: agent_actor

        - `agent_id: string`

          The agent's ID, such as "cagt_01HX...".

      - `AdminAPIKeyActor object`

        - `type: optional "admin_api_key_actor"`

          default: admin_api_key_actor

        - `admin_api_key_id: string`

        - `ip_address: string`

        - `user_agent: string`

      - `ServiceAccountActor object`

        - `type: optional "service_account_actor"`

          default: service_account_actor

        - `ip_address: string`

        - `service_account_id: string`

        - `user_agent: string`

      - `ScimDirectorySyncActor object`

        - `type: optional "scim_directory_sync_actor"`

          default: scim_directory_sync_actor

        - `directory_id: string`

        - `workos_event_id: string`

        - `idp_connection_type: optional string or null`

      - `FederatedIdentityActor object`

        A federated external workload authenticated via a verified OIDC token.

        Carries the verified issuer, subject, and audience claims from the
        presented JWT.

        - `type: optional "federated_identity_actor"`

          default: federated_identity_actor

        - `issuer: string`

        - `subject: string`

        - `audience: optional array of string`

        - `ip_address: optional string or null`

        - `user_agent: optional string or null`

      - `FederatedActor object`

        An external identity asserted by a trusted provider — a cloud-provider
        gateway or a customer-registered federation issuer — acting without an
        Anthropic-provisioned account or service account.

        - `type: optional "federated_actor"`

          default: federated_actor

        - `provider: Aws or Azure or Gcp or Oidc`

          - `Aws object`

            Asserting party: the AWS account the organization is bound to.

            - `type: optional "aws"`

              default: aws

            - `account_id: string`

            - `signed_principal: string`

              The AWS-signed ARN of the IAM principal that requested the token.

          - `Azure object`

            Asserting party: the Azure subscription the organization is bound to.

            - `type: optional "azure"`

              default: azure

            - `subscription_id: string`

          - `Gcp object`

            Asserting party: the GCP project the organization is bound to.

            - `type: optional "gcp"`

              default: gcp

            - `project_number: string`

          - `Oidc object`

            Asserting party: a customer-registered OIDC federation issuer.

            - `type: optional "oidc"`

              default: oidc

            - `issuer: optional string or null`

              The federation issuer's URL. Null when the presented credential failed verification.

        - `ip_address: optional string or null`

        - `subject: optional string or null`

          The provider's verified identifier for the caller; its form depends on the provider.

        - `user_agent: optional string or null`

      - `AttestedDeviceActor object`

        An attested mobile device authenticated via Apple App Attest.

        - `type: optional "attested_device_actor"`

          default: attested_device_actor

        - `external_client_id: string`

        - `kid_hash: string`

        - `ip_address: optional string or null`

        - `user_agent: optional string or null`

    - `audited_count: number`

      Number of files that received an individual audit record.

    - `claude_project_id: string`

      Tagged ID of the project the bulk deletion targeted, e.g. "claude_proj_01HX...".

    - `requested_count: number`

      Total number of files the request asked to delete.

    - `id: optional string`

      Unique identifier for the activity e.g. 'activity_abcd1234'

    - `created_at: optional string`

      When this activity occurred.

      format: date-time

    - `organization_id: optional string or null`

      Organization ID this activity is associated with

    - `organization_uuid: optional string or null`

      Organization UUID where the activity occurred. Null when the activity is not tied to an organization (for example, login and logout events or calls to the Compliance API).

  - `ClaudeProjectFileDeleted object`

    A file was deleted from a Claude project.

    - `type: optional "claude_project_file_deleted"`

      default: claude_project_file_deleted

    - `actor: APIActor or UserActor or UnauthenticatedUserActor or 9 more`

      - `APIActor object`

        - `type: optional "api_actor"`

          default: api_actor

        - `api_key_id: string`

        - `ip_address: string`

        - `user_agent: string`

      - `UserActor object`

        - `type: optional "user_actor"`

          default: user_actor

        - `email_address: string`

          format: email

        - `ip_address: string`

        - `user_agent: string`

        - `user_id: string`

      - `UnauthenticatedUserActor object`

        - `type: optional "unauthenticated_user_actor"`

          default: unauthenticated_user_actor

        - `ip_address: string`

        - `user_agent: string`

        - `unauthenticated_email_address: optional string or null`

          format: email

      - `AnthropicActor object`

        - `type: optional "anthropic_actor"`

          default: anthropic_actor

        - `email_address: optional string or null`

          format: email

      - `SystemActor object`

        Automated background processing performed by Anthropic systems, acting
        without a user or customer credential.

        - `type: optional "system_actor"`

          default: system_actor

        - `service: optional string or null`

          Name of the automated process that performed the action, when known.

      - `AgentActor object`

        An agent acting under its own identity rather than a user's.

        - `type: optional "agent_actor"`

          default: agent_actor

        - `agent_id: string`

          The agent's ID, such as "cagt_01HX...".

      - `AdminAPIKeyActor object`

        - `type: optional "admin_api_key_actor"`

          default: admin_api_key_actor

        - `admin_api_key_id: string`

        - `ip_address: string`

        - `user_agent: string`

      - `ServiceAccountActor object`

        - `type: optional "service_account_actor"`

          default: service_account_actor

        - `ip_address: string`

        - `service_account_id: string`

        - `user_agent: string`

      - `ScimDirectorySyncActor object`

        - `type: optional "scim_directory_sync_actor"`

          default: scim_directory_sync_actor

        - `directory_id: string`

        - `workos_event_id: string`

        - `idp_connection_type: optional string or null`

      - `FederatedIdentityActor object`

        A federated external workload authenticated via a verified OIDC token.

        Carries the verified issuer, subject, and audience claims from the
        presented JWT.

        - `type: optional "federated_identity_actor"`

          default: federated_identity_actor

        - `issuer: string`

        - `subject: string`

        - `audience: optional array of string`

        - `ip_address: optional string or null`

        - `user_agent: optional string or null`

      - `FederatedActor object`

        An external identity asserted by a trusted provider — a cloud-provider
        gateway or a customer-registered federation issuer — acting without an
        Anthropic-provisioned account or service account.

        - `type: optional "federated_actor"`

          default: federated_actor

        - `provider: Aws or Azure or Gcp or Oidc`

          - `Aws object`

            Asserting party: the AWS account the organization is bound to.

            - `type: optional "aws"`

              default: aws

            - `account_id: string`

            - `signed_principal: string`

              The AWS-signed ARN of the IAM principal that requested the token.

          - `Azure object`

            Asserting party: the Azure subscription the organization is bound to.

            - `type: optional "azure"`

              default: azure

            - `subscription_id: string`

          - `Gcp object`

            Asserting party: the GCP project the organization is bound to.

            - `type: optional "gcp"`

              default: gcp

            - `project_number: string`

          - `Oidc object`

            Asserting party: a customer-registered OIDC federation issuer.

            - `type: optional "oidc"`

              default: oidc

            - `issuer: optional string or null`

              The federation issuer's URL. Null when the presented credential failed verification.

        - `ip_address: optional string or null`

        - `subject: optional string or null`

          The provider's verified identifier for the caller; its form depends on the provider.

        - `user_agent: optional string or null`

      - `AttestedDeviceActor object`

        An attested mobile device authenticated via Apple App Attest.

        - `type: optional "attested_device_actor"`

          default: attested_device_actor

        - `external_client_id: string`

        - `kid_hash: string`

        - `ip_address: optional string or null`

        - `user_agent: optional string or null`

    - `claude_file_id: string`

      Tagged ID of the file that was deleted, e.g. "claude_file_01HX...".

    - `claude_project_id: string`

      Tagged ID of the project the file was deleted from, e.g. "claude_proj_01HX...".

    - `id: optional string`

      Unique identifier for the activity e.g. 'activity_abcd1234'

    - `created_at: optional string`

      When this activity occurred.

      format: date-time

    - `organization_id: optional string or null`

      Organization ID this activity is associated with

    - `organization_uuid: optional string or null`

      Organization UUID where the activity occurred. Null when the activity is not tied to an organization (for example, login and logout events or calls to the Compliance API).

  - `ClaudeProjectFileDeletionFailed object`

    A request to delete a file from a Claude project failed.

    - `type: optional "claude_project_file_deletion_failed"`

      default: claude_project_file_deletion_failed

    - `actor: APIActor or UserActor or UnauthenticatedUserActor or 9 more`

      - `APIActor object`

        - `type: optional "api_actor"`

          default: api_actor

        - `api_key_id: string`

        - `ip_address: string`

        - `user_agent: string`

      - `UserActor object`

        - `type: optional "user_actor"`

          default: user_actor

        - `email_address: string`

          format: email

        - `ip_address: string`

        - `user_agent: string`

        - `user_id: string`

      - `UnauthenticatedUserActor object`

        - `type: optional "unauthenticated_user_actor"`

          default: unauthenticated_user_actor

        - `ip_address: string`

        - `user_agent: string`

        - `unauthenticated_email_address: optional string or null`

          format: email

      - `AnthropicActor object`

        - `type: optional "anthropic_actor"`

          default: anthropic_actor

        - `email_address: optional string or null`

          format: email

      - `SystemActor object`

        Automated background processing performed by Anthropic systems, acting
        without a user or customer credential.

        - `type: optional "system_actor"`

          default: system_actor

        - `service: optional string or null`

          Name of the automated process that performed the action, when known.

      - `AgentActor object`

        An agent acting under its own identity rather than a user's.

        - `type: optional "agent_actor"`

          default: agent_actor

        - `agent_id: string`

          The agent's ID, such as "cagt_01HX...".

      - `AdminAPIKeyActor object`

        - `type: optional "admin_api_key_actor"`

          default: admin_api_key_actor

        - `admin_api_key_id: string`

        - `ip_address: string`

        - `user_agent: string`

      - `ServiceAccountActor object`

        - `type: optional "service_account_actor"`

          default: service_account_actor

        - `ip_address: string`

        - `service_account_id: string`

        - `user_agent: string`

      - `ScimDirectorySyncActor object`

        - `type: optional "scim_directory_sync_actor"`

          default: scim_directory_sync_actor

        - `directory_id: string`

        - `workos_event_id: string`

        - `idp_connection_type: optional string or null`

      - `FederatedIdentityActor object`

        A federated external workload authenticated via a verified OIDC token.

        Carries the verified issuer, subject, and audience claims from the
        presented JWT.

        - `type: optional "federated_identity_actor"`

          default: federated_identity_actor

        - `issuer: string`

        - `subject: string`

        - `audience: optional array of string`

        - `ip_address: optional string or null`

        - `user_agent: optional string or null`

      - `FederatedActor object`

        An external identity asserted by a trusted provider — a cloud-provider
        gateway or a customer-registered federation issuer — acting without an
        Anthropic-provisioned account or service account.

        - `type: optional "federated_actor"`

          default: federated_actor

        - `provider: Aws or Azure or Gcp or Oidc`

          - `Aws object`

            Asserting party: the AWS account the organization is bound to.

            - `type: optional "aws"`

              default: aws

            - `account_id: string`

            - `signed_principal: string`

              The AWS-signed ARN of the IAM principal that requested the token.

          - `Azure object`

            Asserting party: the Azure subscription the organization is bound to.

            - `type: optional "azure"`

              default: azure

            - `subscription_id: string`

          - `Gcp object`

            Asserting party: the GCP project the organization is bound to.

            - `type: optional "gcp"`

              default: gcp

            - `project_number: string`

          - `Oidc object`

            Asserting party: a customer-registered OIDC federation issuer.

            - `type: optional "oidc"`

              default: oidc

            - `issuer: optional string or null`

              The federation issuer's URL. Null when the presented credential failed verification.

        - `ip_address: optional string or null`

        - `subject: optional string or null`

          The provider's verified identifier for the caller; its form depends on the provider.

        - `user_agent: optional string or null`

      - `AttestedDeviceActor object`

        An attested mobile device authenticated via Apple App Attest.

        - `type: optional "attested_device_actor"`

          default: attested_device_actor

        - `external_client_id: string`

        - `kid_hash: string`

        - `ip_address: optional string or null`

        - `user_agent: optional string or null`

    - `claude_project_id: string`

      Tagged ID of the project the deletion targeted, e.g. "claude_proj_01HX...".

    - `id: optional string`

      Unique identifier for the activity e.g. 'activity_abcd1234'

    - `claude_file_id: optional string or null`

      Tagged ID of the file that was not deleted, e.g. "claude_file_01HX...".

    - `created_at: optional string`

      When this activity occurred.

      format: date-time

    - `organization_id: optional string or null`

      Organization ID this activity is associated with

    - `organization_uuid: optional string or null`

      Organization UUID where the activity occurred. Null when the activity is not tied to an organization (for example, login and logout events or calls to the Compliance API).

  - `ClaudeProjectFileUploaded object`

    A file was uploaded to a Claude project.

    - `type: optional "claude_project_file_uploaded"`

      default: claude_project_file_uploaded

    - `actor: APIActor or UserActor or UnauthenticatedUserActor or 9 more`

      - `APIActor object`

        - `type: optional "api_actor"`

          default: api_actor

        - `api_key_id: string`

        - `ip_address: string`

        - `user_agent: string`

      - `UserActor object`

        - `type: optional "user_actor"`

          default: user_actor

        - `email_address: string`

          format: email

        - `ip_address: string`

        - `user_agent: string`

        - `user_id: string`

      - `UnauthenticatedUserActor object`

        - `type: optional "unauthenticated_user_actor"`

          default: unauthenticated_user_actor

        - `ip_address: string`

        - `user_agent: string`

        - `unauthenticated_email_address: optional string or null`

          format: email

      - `AnthropicActor object`

        - `type: optional "anthropic_actor"`

          default: anthropic_actor

        - `email_address: optional string or null`

          format: email

      - `SystemActor object`

        Automated background processing performed by Anthropic systems, acting
        without a user or customer credential.

        - `type: optional "system_actor"`

          default: system_actor

        - `service: optional string or null`

          Name of the automated process that performed the action, when known.

      - `AgentActor object`

        An agent acting under its own identity rather than a user's.

        - `type: optional "agent_actor"`

          default: agent_actor

        - `agent_id: string`

          The agent's ID, such as "cagt_01HX...".

      - `AdminAPIKeyActor object`

        - `type: optional "admin_api_key_actor"`

          default: admin_api_key_actor

        - `admin_api_key_id: string`

        - `ip_address: string`

        - `user_agent: string`

      - `ServiceAccountActor object`

        - `type: optional "service_account_actor"`

          default: service_account_actor

        - `ip_address: string`

        - `service_account_id: string`

        - `user_agent: string`

      - `ScimDirectorySyncActor object`

        - `type: optional "scim_directory_sync_actor"`

          default: scim_directory_sync_actor

        - `directory_id: string`

        - `workos_event_id: string`

        - `idp_connection_type: optional string or null`

      - `FederatedIdentityActor object`

        A federated external workload authenticated via a verified OIDC token.

        Carries the verified issuer, subject, and audience claims from the
        presented JWT.

        - `type: optional "federated_identity_actor"`

          default: federated_identity_actor

        - `issuer: string`

        - `subject: string`

        - `audience: optional array of string`

        - `ip_address: optional string or null`

        - `user_agent: optional string or null`

      - `FederatedActor object`

        An external identity asserted by a trusted provider — a cloud-provider
        gateway or a customer-registered federation issuer — acting without an
        Anthropic-provisioned account or service account.

        - `type: optional "federated_actor"`

          default: federated_actor

        - `provider: Aws or Azure or Gcp or Oidc`

          - `Aws object`

            Asserting party: the AWS account the organization is bound to.

            - `type: optional "aws"`

              default: aws

            - `account_id: string`

            - `signed_principal: string`

              The AWS-signed ARN of the IAM principal that requested the token.

          - `Azure object`

            Asserting party: the Azure subscription the organization is bound to.

            - `type: optional "azure"`

              default: azure

            - `subscription_id: string`

          - `Gcp object`

            Asserting party: the GCP project the organization is bound to.

            - `type: optional "gcp"`

              default: gcp

            - `project_number: string`

          - `Oidc object`

            Asserting party: a customer-registered OIDC federation issuer.

            - `type: optional "oidc"`

              default: oidc

            - `issuer: optional string or null`

              The federation issuer's URL. Null when the presented credential failed verification.

        - `ip_address: optional string or null`

        - `subject: optional string or null`

          The provider's verified identifier for the caller; its form depends on the provider.

        - `user_agent: optional string or null`

      - `AttestedDeviceActor object`

        An attested mobile device authenticated via Apple App Attest.

        - `type: optional "attested_device_actor"`

          default: attested_device_actor

        - `external_client_id: string`

        - `kid_hash: string`

        - `ip_address: optional string or null`

        - `user_agent: optional string or null`

    - `claude_file_id: string`

      Tagged ID of the file that was uploaded, e.g. "claude_file_01HX...".

    - `claude_project_id: string`

      Tagged ID of the project the file was uploaded to, e.g. "claude_proj_01HX...".

    - `id: optional string`

      Unique identifier for the activity e.g. 'activity_abcd1234'

    - `created_at: optional string`

      When this activity occurred.

      format: date-time

    - `inference_hooks_not_checked_reason: optional "circuit_breaker_tripped" or "failed_open" or "unspecified" or null`

      Why this file was stored with no verdict from the Inference hooks endpoint. Absent when the file was checked. Absence does not prove that a check ran. The field is also absent in shadow mode, when the Inference hooks rollout percentage left the file out, where no check applies to this upload, and on records from before this field existed.

      - `"circuit_breaker_tripped"`

      - `"failed_open"`

      - `"unspecified"`

    - `organization_id: optional string or null`

      Organization ID this activity is associated with

    - `organization_uuid: optional string or null`

      Organization UUID where the activity occurred. Null when the activity is not tied to an organization (for example, login and logout events or calls to the Compliance API).

    - `purview_sensitivity_labels: optional Found or NotApplicable or Unreadable or NotChecked or null`

      The Microsoft Purview sensitivity labels that the file had when it was uploaded. Null or absent when no answer was recorded, for example because Anthropic had not enabled this field for the organization when the file was uploaded. An absent value does not show that the field was off. Only `found` with an empty `labels` means that the file had no label. `found` alone does not mean that the file had one, so a rule that looks for labeled files must test the entries of `labels` and not only `type`. Treat a `type` that you do not recognize as an answer that is not known. The values come from unsigned text inside the file, so they are a signal to alert on and not proof of how the file is classified. They are not encrypted with the organization's customer-managed key, if it has one.

      - `Found object`

        The file's labels were read. If `labels` is empty, every place where a file of this type can store a label was read, and the file has no label other than ones marked disabled or removed.

        - `type: optional "found"`

          default: found

        - `labels: optional array of object`

          The labels that the file applies, in no particular order: at most 16, and no two with the same `label_id` and `entra_tenant_id`. If there is at least one, others may exist, because part of the file could not be read, the file names more than 16, or an ID in it is not a GUID.

          - `label_id: string`

            ID of the label in Microsoft Purview, a lowercase GUID.

          - `entra_tenant_id: optional string or null`

            Directory (tenant) ID of the Microsoft Entra tenant that the label belongs to, a lowercase GUID. Null or absent when the file does not name exactly one tenant for the label, or names something that is not a GUID.

          - `has_protection: optional boolean or null`

            Whether the file says that the label encrypts it. Null or absent when the file does not say.

          - `label_name: optional string or null`

            The name that the file gives the label, at most 256 characters. Returned only in file metadata and on the files of chat messages, not in the Activity Feed. It can differ from the label's display name in Microsoft Purview, so use `label_id` to look that up. Null or absent when no name was recorded, for example because the file stores no usable name or was uploaded before Anthropic began recording names.

          - `set_at: optional string or null`

            When the file says the label was applied, in UTC and whole seconds. Null or absent when it gives no time that can be read.

            format: date-time

      - `NotApplicable object`

        Labels are not read from files of this type, whether or not such a file could hold one.

        - `type: optional "not_applicable"`

          default: not_applicable

      - `Unreadable object`

        No label could be read because of the file itself, for example because it is damaged or in an older Office format such as .doc.

        - `type: optional "unreadable"`

          default: unreadable

      - `NotChecked object`

        The read was not made or not completed for a reason that has nothing to do with the file's content, such as a timeout.

        - `type: optional "not_checked"`

          default: not_checked

    - `filename: optional string or null`

      **Deprecated**

      No longer populated: the feed carries the object id; resolve the name via the Compliance API.

  - `ClaudeProjectReported object`

    A Claude project was reported.

    - `type: optional "claude_project_reported"`

      default: claude_project_reported

    - `actor: APIActor or UserActor or UnauthenticatedUserActor or 9 more`

      - `APIActor object`

        - `type: optional "api_actor"`

          default: api_actor

        - `api_key_id: string`

        - `ip_address: string`

        - `user_agent: string`

      - `UserActor object`

        - `type: optional "user_actor"`

          default: user_actor

        - `email_address: string`

          format: email

        - `ip_address: string`

        - `user_agent: string`

        - `user_id: string`

      - `UnauthenticatedUserActor object`

        - `type: optional "unauthenticated_user_actor"`

          default: unauthenticated_user_actor

        - `ip_address: string`

        - `user_agent: string`

        - `unauthenticated_email_address: optional string or null`

          format: email

      - `AnthropicActor object`

        - `type: optional "anthropic_actor"`

          default: anthropic_actor

        - `email_address: optional string or null`

          format: email

      - `SystemActor object`

        Automated background processing performed by Anthropic systems, acting
        without a user or customer credential.

        - `type: optional "system_actor"`

          default: system_actor

        - `service: optional string or null`

          Name of the automated process that performed the action, when known.

      - `AgentActor object`

        An agent acting under its own identity rather than a user's.

        - `type: optional "agent_actor"`

          default: agent_actor

        - `agent_id: string`

          The agent's ID, such as "cagt_01HX...".

      - `AdminAPIKeyActor object`

        - `type: optional "admin_api_key_actor"`

          default: admin_api_key_actor

        - `admin_api_key_id: string`

        - `ip_address: string`

        - `user_agent: string`

      - `ServiceAccountActor object`

        - `type: optional "service_account_actor"`

          default: service_account_actor

        - `ip_address: string`

        - `service_account_id: string`

        - `user_agent: string`

      - `ScimDirectorySyncActor object`

        - `type: optional "scim_directory_sync_actor"`

          default: scim_directory_sync_actor

        - `directory_id: string`

        - `workos_event_id: string`

        - `idp_connection_type: optional string or null`

      - `FederatedIdentityActor object`

        A federated external workload authenticated via a verified OIDC token.

        Carries the verified issuer, subject, and audience claims from the
        presented JWT.

        - `type: optional "federated_identity_actor"`

          default: federated_identity_actor

        - `issuer: string`

        - `subject: string`

        - `audience: optional array of string`

        - `ip_address: optional string or null`

        - `user_agent: optional string or null`

      - `FederatedActor object`

        An external identity asserted by a trusted provider — a cloud-provider
        gateway or a customer-registered federation issuer — acting without an
        Anthropic-provisioned account or service account.

        - `type: optional "federated_actor"`

          default: federated_actor

        - `provider: Aws or Azure or Gcp or Oidc`

          - `Aws object`

            Asserting party: the AWS account the organization is bound to.

            - `type: optional "aws"`

              default: aws

            - `account_id: string`

            - `signed_principal: string`

              The AWS-signed ARN of the IAM principal that requested the token.

          - `Azure object`

            Asserting party: the Azure subscription the organization is bound to.

            - `type: optional "azure"`

              default: azure

            - `subscription_id: string`

          - `Gcp object`

            Asserting party: the GCP project the organization is bound to.

            - `type: optional "gcp"`

              default: gcp

            - `project_number: string`

          - `Oidc object`

            Asserting party: a customer-registered OIDC federation issuer.

            - `type: optional "oidc"`

              default: oidc

            - `issuer: optional string or null`

              The federation issuer's URL. Null when the presented credential failed verification.

        - `ip_address: optional string or null`

        - `subject: optional string or null`

          The provider's verified identifier for the caller; its form depends on the provider.

        - `user_agent: optional string or null`

      - `AttestedDeviceActor object`

        An attested mobile device authenticated via Apple App Attest.

        - `type: optional "attested_device_actor"`

          default: attested_device_actor

        - `external_client_id: string`

        - `kid_hash: string`

        - `ip_address: optional string or null`

        - `user_agent: optional string or null`

    - `claude_project_id: string`

      Tagged ID of the project that was reported, e.g. "claude_proj_01HX...".

    - `id: optional string`

      Unique identifier for the activity e.g. 'activity_abcd1234'

    - `created_at: optional string`

      When this activity occurred.

      format: date-time

    - `organization_id: optional string or null`

      Organization ID this activity is associated with

    - `organization_uuid: optional string or null`

      Organization UUID where the activity occurred. Null when the activity is not tied to an organization (for example, login and logout events or calls to the Compliance API).

  - `ClaudeProjectSharingUpdated object`

    A Claude project's sharing settings were updated.

    - `type: optional "claude_project_sharing_updated"`

      default: claude_project_sharing_updated

    - `actor: APIActor or UserActor or UnauthenticatedUserActor or 9 more`

      - `APIActor object`

        - `type: optional "api_actor"`

          default: api_actor

        - `api_key_id: string`

        - `ip_address: string`

        - `user_agent: string`

      - `UserActor object`

        - `type: optional "user_actor"`

          default: user_actor

        - `email_address: string`

          format: email

        - `ip_address: string`

        - `user_agent: string`

        - `user_id: string`

      - `UnauthenticatedUserActor object`

        - `type: optional "unauthenticated_user_actor"`

          default: unauthenticated_user_actor

        - `ip_address: string`

        - `user_agent: string`

        - `unauthenticated_email_address: optional string or null`

          format: email

      - `AnthropicActor object`

        - `type: optional "anthropic_actor"`

          default: anthropic_actor

        - `email_address: optional string or null`

          format: email

      - `SystemActor object`

        Automated background processing performed by Anthropic systems, acting
        without a user or customer credential.

        - `type: optional "system_actor"`

          default: system_actor

        - `service: optional string or null`

          Name of the automated process that performed the action, when known.

      - `AgentActor object`

        An agent acting under its own identity rather than a user's.

        - `type: optional "agent_actor"`

          default: agent_actor

        - `agent_id: string`

          The agent's ID, such as "cagt_01HX...".

      - `AdminAPIKeyActor object`

        - `type: optional "admin_api_key_actor"`

          default: admin_api_key_actor

        - `admin_api_key_id: string`

        - `ip_address: string`

        - `user_agent: string`

      - `ServiceAccountActor object`

        - `type: optional "service_account_actor"`

          default: service_account_actor

        - `ip_address: string`

        - `service_account_id: string`

        - `user_agent: string`

      - `ScimDirectorySyncActor object`

        - `type: optional "scim_directory_sync_actor"`

          default: scim_directory_sync_actor

        - `directory_id: string`

        - `workos_event_id: string`

        - `idp_connection_type: optional string or null`

      - `FederatedIdentityActor object`

        A federated external workload authenticated via a verified OIDC token.

        Carries the verified issuer, subject, and audience claims from the
        presented JWT.

        - `type: optional "federated_identity_actor"`

          default: federated_identity_actor

        - `issuer: string`

        - `subject: string`

        - `audience: optional array of string`

        - `ip_address: optional string or null`

        - `user_agent: optional string or null`

      - `FederatedActor object`

        An external identity asserted by a trusted provider — a cloud-provider
        gateway or a customer-registered federation issuer — acting without an
        Anthropic-provisioned account or service account.

        - `type: optional "federated_actor"`

          default: federated_actor

        - `provider: Aws or Azure or Gcp or Oidc`

          - `Aws object`

            Asserting party: the AWS account the organization is bound to.

            - `type: optional "aws"`

              default: aws

            - `account_id: string`

            - `signed_principal: string`

              The AWS-signed ARN of the IAM principal that requested the token.

          - `Azure object`

            Asserting party: the Azure subscription the organization is bound to.

            - `type: optional "azure"`

              default: azure

            - `subscription_id: string`

          - `Gcp object`

            Asserting party: the GCP project the organization is bound to.

            - `type: optional "gcp"`

              default: gcp

            - `project_number: string`

          - `Oidc object`

            Asserting party: a customer-registered OIDC federation issuer.

            - `type: optional "oidc"`

              default: oidc

            - `issuer: optional string or null`

              The federation issuer's URL. Null when the presented credential failed verification.

        - `ip_address: optional string or null`

        - `subject: optional string or null`

          The provider's verified identifier for the caller; its form depends on the provider.

        - `user_agent: optional string or null`

      - `AttestedDeviceActor object`

        An attested mobile device authenticated via Apple App Attest.

        - `type: optional "attested_device_actor"`

          default: attested_device_actor

        - `external_client_id: string`

        - `kid_hash: string`

        - `ip_address: optional string or null`

        - `user_agent: optional string or null`

    - `audience: array of Public or Organization`

      Sharing audience for the project. If empty, it's only visible to the creating user.

      - `Public object`

        Sharing audience: public.

        - `type: optional "public"`

          default: public

      - `Organization object`

        Sharing audience: the project is visible to members of the owning organization.

        - `type: optional "organization"`

          default: organization

    - `claude_project_id: string`

      The project's identifier, e.g. "claude_proj_01Ab...".

    - `id: optional string`

      Unique identifier for the activity e.g. 'activity_abcd1234'

    - `created_at: optional string`

      When this activity occurred.

      format: date-time

    - `organization_id: optional string or null`

      Organization ID this activity is associated with

    - `organization_uuid: optional string or null`

      Organization UUID where the activity occurred. Null when the activity is not tied to an organization (for example, login and logout events or calls to the Compliance API).

  - `ClaudeProjectViewed object`

    A Claude project was viewed.

    - `type: optional "claude_project_viewed"`

      default: claude_project_viewed

    - `actor: APIActor or UserActor or UnauthenticatedUserActor or 9 more`

      - `APIActor object`

        - `type: optional "api_actor"`

          default: api_actor

        - `api_key_id: string`

        - `ip_address: string`

        - `user_agent: string`

      - `UserActor object`

        - `type: optional "user_actor"`

          default: user_actor

        - `email_address: string`

          format: email

        - `ip_address: string`

        - `user_agent: string`

        - `user_id: string`

      - `UnauthenticatedUserActor object`

        - `type: optional "unauthenticated_user_actor"`

          default: unauthenticated_user_actor

        - `ip_address: string`

        - `user_agent: string`

        - `unauthenticated_email_address: optional string or null`

          format: email

      - `AnthropicActor object`

        - `type: optional "anthropic_actor"`

          default: anthropic_actor

        - `email_address: optional string or null`

          format: email

      - `SystemActor object`

        Automated background processing performed by Anthropic systems, acting
        without a user or customer credential.

        - `type: optional "system_actor"`

          default: system_actor

        - `service: optional string or null`

          Name of the automated process that performed the action, when known.

      - `AgentActor object`

        An agent acting under its own identity rather than a user's.

        - `type: optional "agent_actor"`

          default: agent_actor

        - `agent_id: string`

          The agent's ID, such as "cagt_01HX...".

      - `AdminAPIKeyActor object`

        - `type: optional "admin_api_key_actor"`

          default: admin_api_key_actor

        - `admin_api_key_id: string`

        - `ip_address: string`

        - `user_agent: string`

      - `ServiceAccountActor object`

        - `type: optional "service_account_actor"`

          default: service_account_actor

        - `ip_address: string`

        - `service_account_id: string`

        - `user_agent: string`

      - `ScimDirectorySyncActor object`

        - `type: optional "scim_directory_sync_actor"`

          default: scim_directory_sync_actor

        - `directory_id: string`

        - `workos_event_id: string`

        - `idp_connection_type: optional string or null`

      - `FederatedIdentityActor object`

        A federated external workload authenticated via a verified OIDC token.

        Carries the verified issuer, subject, and audience claims from the
        presented JWT.

        - `type: optional "federated_identity_actor"`

          default: federated_identity_actor

        - `issuer: string`

        - `subject: string`

        - `audience: optional array of string`

        - `ip_address: optional string or null`

        - `user_agent: optional string or null`

      - `FederatedActor object`

        An external identity asserted by a trusted provider — a cloud-provider
        gateway or a customer-registered federation issuer — acting without an
        Anthropic-provisioned account or service account.

        - `type: optional "federated_actor"`

          default: federated_actor

        - `provider: Aws or Azure or Gcp or Oidc`

          - `Aws object`

            Asserting party: the AWS account the organization is bound to.

            - `type: optional "aws"`

              default: aws

            - `account_id: string`

            - `signed_principal: string`

              The AWS-signed ARN of the IAM principal that requested the token.

          - `Azure object`

            Asserting party: the Azure subscription the organization is bound to.

            - `type: optional "azure"`

              default: azure

            - `subscription_id: string`

          - `Gcp object`

            Asserting party: the GCP project the organization is bound to.

            - `type: optional "gcp"`

              default: gcp

            - `project_number: string`

          - `Oidc object`

            Asserting party: a customer-registered OIDC federation issuer.

            - `type: optional "oidc"`

              default: oidc

            - `issuer: optional string or null`

              The federation issuer's URL. Null when the presented credential failed verification.

        - `ip_address: optional string or null`

        - `subject: optional string or null`

          The provider's verified identifier for the caller; its form depends on the provider.

        - `user_agent: optional string or null`

      - `AttestedDeviceActor object`

        An attested mobile device authenticated via Apple App Attest.

        - `type: optional "attested_device_actor"`

          default: attested_device_actor

        - `external_client_id: string`

        - `kid_hash: string`

        - `ip_address: optional string or null`

        - `user_agent: optional string or null`

    - `claude_project_id: string`

      Tagged ID of the project that was viewed, e.g. "claude_proj_01HX...".

    - `id: optional string`

      Unique identifier for the activity e.g. 'activity_abcd1234'

    - `created_at: optional string`

      When this activity occurred.

      format: date-time

    - `organization_id: optional string or null`

      Organization ID this activity is associated with

    - `organization_uuid: optional string or null`

      Organization UUID where the activity occurred. Null when the activity is not tied to an organization (for example, login and logout events or calls to the Compliance API).

    - `preview_only: optional boolean or null`

      Whether only the project's summary metadata was viewed rather than the full project.

  - `ClaudePubsecIdentityConfigured object`

    SAML IdP configuration updated for a public sector organization.

    - `type: optional "claude_pubsec_identity_configured"`

      default: claude_pubsec_identity_configured

    - `actor: APIActor or UserActor or UnauthenticatedUserActor or 9 more`

      - `APIActor object`

        - `type: optional "api_actor"`

          default: api_actor

        - `api_key_id: string`

        - `ip_address: string`

        - `user_agent: string`

      - `UserActor object`

        - `type: optional "user_actor"`

          default: user_actor

        - `email_address: string`

          format: email

        - `ip_address: string`

        - `user_agent: string`

        - `user_id: string`

      - `UnauthenticatedUserActor object`

        - `type: optional "unauthenticated_user_actor"`

          default: unauthenticated_user_actor

        - `ip_address: string`

        - `user_agent: string`

        - `unauthenticated_email_address: optional string or null`

          format: email

      - `AnthropicActor object`

        - `type: optional "anthropic_actor"`

          default: anthropic_actor

        - `email_address: optional string or null`

          format: email

      - `SystemActor object`

        Automated background processing performed by Anthropic systems, acting
        without a user or customer credential.

        - `type: optional "system_actor"`

          default: system_actor

        - `service: optional string or null`

          Name of the automated process that performed the action, when known.

      - `AgentActor object`

        An agent acting under its own identity rather than a user's.

        - `type: optional "agent_actor"`

          default: agent_actor

        - `agent_id: string`

          The agent's ID, such as "cagt_01HX...".

      - `AdminAPIKeyActor object`

        - `type: optional "admin_api_key_actor"`

          default: admin_api_key_actor

        - `admin_api_key_id: string`

        - `ip_address: string`

        - `user_agent: string`

      - `ServiceAccountActor object`

        - `type: optional "service_account_actor"`

          default: service_account_actor

        - `ip_address: string`

        - `service_account_id: string`

        - `user_agent: string`

      - `ScimDirectorySyncActor object`

        - `type: optional "scim_directory_sync_actor"`

          default: scim_directory_sync_actor

        - `directory_id: string`

        - `workos_event_id: string`

        - `idp_connection_type: optional string or null`

      - `FederatedIdentityActor object`

        A federated external workload authenticated via a verified OIDC token.

        Carries the verified issuer, subject, and audience claims from the
        presented JWT.

        - `type: optional "federated_identity_actor"`

          default: federated_identity_actor

        - `issuer: string`

        - `subject: string`

        - `audience: optional array of string`

        - `ip_address: optional string or null`

        - `user_agent: optional string or null`

      - `FederatedActor object`

        An external identity asserted by a trusted provider — a cloud-provider
        gateway or a customer-registered federation issuer — acting without an
        Anthropic-provisioned account or service account.

        - `type: optional "federated_actor"`

          default: federated_actor

        - `provider: Aws or Azure or Gcp or Oidc`

          - `Aws object`

            Asserting party: the AWS account the organization is bound to.

            - `type: optional "aws"`

              default: aws

            - `account_id: string`

            - `signed_principal: string`

              The AWS-signed ARN of the IAM principal that requested the token.

          - `Azure object`

            Asserting party: the Azure subscription the organization is bound to.

            - `type: optional "azure"`

              default: azure

            - `subscription_id: string`

          - `Gcp object`

            Asserting party: the GCP project the organization is bound to.

            - `type: optional "gcp"`

              default: gcp

            - `project_number: string`

          - `Oidc object`

            Asserting party: a customer-registered OIDC federation issuer.

            - `type: optional "oidc"`

              default: oidc

            - `issuer: optional string or null`

              The federation issuer's URL. Null when the presented credential failed verification.

        - `ip_address: optional string or null`

        - `subject: optional string or null`

          The provider's verified identifier for the caller; its form depends on the provider.

        - `user_agent: optional string or null`

      - `AttestedDeviceActor object`

        An attested mobile device authenticated via Apple App Attest.

        - `type: optional "attested_device_actor"`

          default: attested_device_actor

        - `external_client_id: string`

        - `kid_hash: string`

        - `ip_address: optional string or null`

        - `user_agent: optional string or null`

    - `idp_saml_config_updated: boolean`

    - `magic_link_toggled: boolean`

    - `id: optional string`

      Unique identifier for the activity e.g. 'activity_abcd1234'

    - `created_at: optional string`

      When this activity occurred.

      format: date-time

    - `magic_link_enabled: optional boolean or null`

    - `organization_id: optional string or null`

      Organization ID this activity is associated with

    - `organization_uuid: optional string or null`

      Organization UUID where the activity occurred. Null when the activity is not tied to an organization (for example, login and logout events or calls to the Compliance API).

  - `RbacRoleAssigned object`

    Admin assigned an RBAC custom role to a principal.

    - `type: optional "rbac_role_assigned"`

      default: rbac_role_assigned

    - `actor: APIActor or UserActor or UnauthenticatedUserActor or 9 more`

      - `APIActor object`

        - `type: optional "api_actor"`

          default: api_actor

        - `api_key_id: string`

        - `ip_address: string`

        - `user_agent: string`

      - `UserActor object`

        - `type: optional "user_actor"`

          default: user_actor

        - `email_address: string`

          format: email

        - `ip_address: string`

        - `user_agent: string`

        - `user_id: string`

      - `UnauthenticatedUserActor object`

        - `type: optional "unauthenticated_user_actor"`

          default: unauthenticated_user_actor

        - `ip_address: string`

        - `user_agent: string`

        - `unauthenticated_email_address: optional string or null`

          format: email

      - `AnthropicActor object`

        - `type: optional "anthropic_actor"`

          default: anthropic_actor

        - `email_address: optional string or null`

          format: email

      - `SystemActor object`

        Automated background processing performed by Anthropic systems, acting
        without a user or customer credential.

        - `type: optional "system_actor"`

          default: system_actor

        - `service: optional string or null`

          Name of the automated process that performed the action, when known.

      - `AgentActor object`

        An agent acting under its own identity rather than a user's.

        - `type: optional "agent_actor"`

          default: agent_actor

        - `agent_id: string`

          The agent's ID, such as "cagt_01HX...".

      - `AdminAPIKeyActor object`

        - `type: optional "admin_api_key_actor"`

          default: admin_api_key_actor

        - `admin_api_key_id: string`

        - `ip_address: string`

        - `user_agent: string`

      - `ServiceAccountActor object`

        - `type: optional "service_account_actor"`

          default: service_account_actor

        - `ip_address: string`

        - `service_account_id: string`

        - `user_agent: string`

      - `ScimDirectorySyncActor object`

        - `type: optional "scim_directory_sync_actor"`

          default: scim_directory_sync_actor

        - `directory_id: string`

        - `workos_event_id: string`

        - `idp_connection_type: optional string or null`

      - `FederatedIdentityActor object`

        A federated external workload authenticated via a verified OIDC token.

        Carries the verified issuer, subject, and audience claims from the
        presented JWT.

        - `type: optional "federated_identity_actor"`

          default: federated_identity_actor

        - `issuer: string`

        - `subject: string`

        - `audience: optional array of string`

        - `ip_address: optional string or null`

        - `user_agent: optional string or null`

      - `FederatedActor object`

        An external identity asserted by a trusted provider — a cloud-provider
        gateway or a customer-registered federation issuer — acting without an
        Anthropic-provisioned account or service account.

        - `type: optional "federated_actor"`

          default: federated_actor

        - `provider: Aws or Azure or Gcp or Oidc`

          - `Aws object`

            Asserting party: the AWS account the organization is bound to.

            - `type: optional "aws"`

              default: aws

            - `account_id: string`

            - `signed_principal: string`

              The AWS-signed ARN of the IAM principal that requested the token.

          - `Azure object`

            Asserting party: the Azure subscription the organization is bound to.

            - `type: optional "azure"`

              default: azure

            - `subscription_id: string`

          - `Gcp object`

            Asserting party: the GCP project the organization is bound to.

            - `type: optional "gcp"`

              default: gcp

            - `project_number: string`

          - `Oidc object`

            Asserting party: a customer-registered OIDC federation issuer.

            - `type: optional "oidc"`

              default: oidc

            - `issuer: optional string or null`

              The federation issuer's URL. Null when the presented credential failed verification.

        - `ip_address: optional string or null`

        - `subject: optional string or null`

          The provider's verified identifier for the caller; its form depends on the provider.

        - `user_agent: optional string or null`

      - `AttestedDeviceActor object`

        An attested mobile device authenticated via Apple App Attest.

        - `type: optional "attested_device_actor"`

          default: attested_device_actor

        - `external_client_id: string`

        - `kid_hash: string`

        - `ip_address: optional string or null`

        - `user_agent: optional string or null`

    - `principal_id: string`

      Tagged ID of the principal

    - `principal_type: string`

      Type of principal: account, group, or service_account

    - `role_id: string`

      Tagged ID of the role

    - `id: optional string`

      Unique identifier for the activity e.g. 'activity_abcd1234'

    - `created_at: optional string`

      When this activity occurred.

      format: date-time

    - `organization_id: optional string or null`

      Organization ID this activity is associated with

    - `organization_uuid: optional string or null`

      Organization UUID where the activity occurred. Null when the activity is not tied to an organization (for example, login and logout events or calls to the Compliance API).

  - `RbacRoleCreated object`

    Admin created an RBAC custom role.

    - `type: optional "rbac_role_created"`

      default: rbac_role_created

    - `actor: APIActor or UserActor or UnauthenticatedUserActor or 9 more`

      - `APIActor object`

        - `type: optional "api_actor"`

          default: api_actor

        - `api_key_id: string`

        - `ip_address: string`

        - `user_agent: string`

      - `UserActor object`

        - `type: optional "user_actor"`

          default: user_actor

        - `email_address: string`

          format: email

        - `ip_address: string`

        - `user_agent: string`

        - `user_id: string`

      - `UnauthenticatedUserActor object`

        - `type: optional "unauthenticated_user_actor"`

          default: unauthenticated_user_actor

        - `ip_address: string`

        - `user_agent: string`

        - `unauthenticated_email_address: optional string or null`

          format: email

      - `AnthropicActor object`

        - `type: optional "anthropic_actor"`

          default: anthropic_actor

        - `email_address: optional string or null`

          format: email

      - `SystemActor object`

        Automated background processing performed by Anthropic systems, acting
        without a user or customer credential.

        - `type: optional "system_actor"`

          default: system_actor

        - `service: optional string or null`

          Name of the automated process that performed the action, when known.

      - `AgentActor object`

        An agent acting under its own identity rather than a user's.

        - `type: optional "agent_actor"`

          default: agent_actor

        - `agent_id: string`

          The agent's ID, such as "cagt_01HX...".

      - `AdminAPIKeyActor object`

        - `type: optional "admin_api_key_actor"`

          default: admin_api_key_actor

        - `admin_api_key_id: string`

        - `ip_address: string`

        - `user_agent: string`

      - `ServiceAccountActor object`

        - `type: optional "service_account_actor"`

          default: service_account_actor

        - `ip_address: string`

        - `service_account_id: string`

        - `user_agent: string`

      - `ScimDirectorySyncActor object`

        - `type: optional "scim_directory_sync_actor"`

          default: scim_directory_sync_actor

        - `directory_id: string`

        - `workos_event_id: string`

        - `idp_connection_type: optional string or null`

      - `FederatedIdentityActor object`

        A federated external workload authenticated via a verified OIDC token.

        Carries the verified issuer, subject, and audience claims from the
        presented JWT.

        - `type: optional "federated_identity_actor"`

          default: federated_identity_actor

        - `issuer: string`

        - `subject: string`

        - `audience: optional array of string`

        - `ip_address: optional string or null`

        - `user_agent: optional string or null`

      - `FederatedActor object`

        An external identity asserted by a trusted provider — a cloud-provider
        gateway or a customer-registered federation issuer — acting without an
        Anthropic-provisioned account or service account.

        - `type: optional "federated_actor"`

          default: federated_actor

        - `provider: Aws or Azure or Gcp or Oidc`

          - `Aws object`

            Asserting party: the AWS account the organization is bound to.

            - `type: optional "aws"`

              default: aws

            - `account_id: string`

            - `signed_principal: string`

              The AWS-signed ARN of the IAM principal that requested the token.

          - `Azure object`

            Asserting party: the Azure subscription the organization is bound to.

            - `type: optional "azure"`

              default: azure

            - `subscription_id: string`

          - `Gcp object`

            Asserting party: the GCP project the organization is bound to.

            - `type: optional "gcp"`

              default: gcp

            - `project_number: string`

          - `Oidc object`

            Asserting party: a customer-registered OIDC federation issuer.

            - `type: optional "oidc"`

              default: oidc

            - `issuer: optional string or null`

              The federation issuer's URL. Null when the presented credential failed verification.

        - `ip_address: optional string or null`

        - `subject: optional string or null`

          The provider's verified identifier for the caller; its form depends on the provider.

        - `user_agent: optional string or null`

      - `AttestedDeviceActor object`

        An attested mobile device authenticated via Apple App Attest.

        - `type: optional "attested_device_actor"`

          default: attested_device_actor

        - `external_client_id: string`

        - `kid_hash: string`

        - `ip_address: optional string or null`

        - `user_agent: optional string or null`

    - `role_id: string`

      Tagged ID of the created role

    - `role_name: string`

      Name of the created role

    - `id: optional string`

      Unique identifier for the activity e.g. 'activity_abcd1234'

    - `created_at: optional string`

      When this activity occurred.

      format: date-time

    - `organization_id: optional string or null`

      Organization ID this activity is associated with

    - `organization_uuid: optional string or null`

      Organization UUID where the activity occurred. Null when the activity is not tied to an organization (for example, login and logout events or calls to the Compliance API).

  - `RbacRoleDeleted object`

    Admin deleted an RBAC custom role.

    - `type: optional "rbac_role_deleted"`

      default: rbac_role_deleted

    - `actor: APIActor or UserActor or UnauthenticatedUserActor or 9 more`

      - `APIActor object`

        - `type: optional "api_actor"`

          default: api_actor

        - `api_key_id: string`

        - `ip_address: string`

        - `user_agent: string`

      - `UserActor object`

        - `type: optional "user_actor"`

          default: user_actor

        - `email_address: string`

          format: email

        - `ip_address: string`

        - `user_agent: string`

        - `user_id: string`

      - `UnauthenticatedUserActor object`

        - `type: optional "unauthenticated_user_actor"`

          default: unauthenticated_user_actor

        - `ip_address: string`

        - `user_agent: string`

        - `unauthenticated_email_address: optional string or null`

          format: email

      - `AnthropicActor object`

        - `type: optional "anthropic_actor"`

          default: anthropic_actor

        - `email_address: optional string or null`

          format: email

      - `SystemActor object`

        Automated background processing performed by Anthropic systems, acting
        without a user or customer credential.

        - `type: optional "system_actor"`

          default: system_actor

        - `service: optional string or null`

          Name of the automated process that performed the action, when known.

      - `AgentActor object`

        An agent acting under its own identity rather than a user's.

        - `type: optional "agent_actor"`

          default: agent_actor

        - `agent_id: string`

          The agent's ID, such as "cagt_01HX...".

      - `AdminAPIKeyActor object`

        - `type: optional "admin_api_key_actor"`

          default: admin_api_key_actor

        - `admin_api_key_id: string`

        - `ip_address: string`

        - `user_agent: string`

      - `ServiceAccountActor object`

        - `type: optional "service_account_actor"`

          default: service_account_actor

        - `ip_address: string`

        - `service_account_id: string`

        - `user_agent: string`

      - `ScimDirectorySyncActor object`

        - `type: optional "scim_directory_sync_actor"`

          default: scim_directory_sync_actor

        - `directory_id: string`

        - `workos_event_id: string`

        - `idp_connection_type: optional string or null`

      - `FederatedIdentityActor object`

        A federated external workload authenticated via a verified OIDC token.

        Carries the verified issuer, subject, and audience claims from the
        presented JWT.

        - `type: optional "federated_identity_actor"`

          default: federated_identity_actor

        - `issuer: string`

        - `subject: string`

        - `audience: optional array of string`

        - `ip_address: optional string or null`

        - `user_agent: optional string or null`

      - `FederatedActor object`

        An external identity asserted by a trusted provider — a cloud-provider
        gateway or a customer-registered federation issuer — acting without an
        Anthropic-provisioned account or service account.

        - `type: optional "federated_actor"`

          default: federated_actor

        - `provider: Aws or Azure or Gcp or Oidc`

          - `Aws object`

            Asserting party: the AWS account the organization is bound to.

            - `type: optional "aws"`

              default: aws

            - `account_id: string`

            - `signed_principal: string`

              The AWS-signed ARN of the IAM principal that requested the token.

          - `Azure object`

            Asserting party: the Azure subscription the organization is bound to.

            - `type: optional "azure"`

              default: azure

            - `subscription_id: string`

          - `Gcp object`

            Asserting party: the GCP project the organization is bound to.

            - `type: optional "gcp"`

              default: gcp

            - `project_number: string`

          - `Oidc object`

            Asserting party: a customer-registered OIDC federation issuer.

            - `type: optional "oidc"`

              default: oidc

            - `issuer: optional string or null`

              The federation issuer's URL. Null when the presented credential failed verification.

        - `ip_address: optional string or null`

        - `subject: optional string or null`

          The provider's verified identifier for the caller; its form depends on the provider.

        - `user_agent: optional string or null`

      - `AttestedDeviceActor object`

        An attested mobile device authenticated via Apple App Attest.

        - `type: optional "attested_device_actor"`

          default: attested_device_actor

        - `external_client_id: string`

        - `kid_hash: string`

        - `ip_address: optional string or null`

        - `user_agent: optional string or null`

    - `role_id: string`

      Tagged ID of the deleted role

    - `id: optional string`

      Unique identifier for the activity e.g. 'activity_abcd1234'

    - `created_at: optional string`

      When this activity occurred.

      format: date-time

    - `organization_id: optional string or null`

      Organization ID this activity is associated with

    - `organization_uuid: optional string or null`

      Organization UUID where the activity occurred. Null when the activity is not tied to an organization (for example, login and logout events or calls to the Compliance API).

  - `RbacRoleGrantUpdated object`

    Admin requested a capability grant for an RBAC custom role, or removed it.

    Records the admin's change to the role. Whether the grant is currently in
    effect on the role is reported separately.

    - `type: optional "rbac_role_grant_updated"`

      default: rbac_role_grant_updated

    - `action: "removed" or "requested" or "unspecified"`

      Whether the grant was requested for the role or removed from it

      - `"removed"`

      - `"requested"`

      - `"unspecified"`

    - `actor: APIActor or UserActor or UnauthenticatedUserActor or 9 more`

      - `APIActor object`

        - `type: optional "api_actor"`

          default: api_actor

        - `api_key_id: string`

        - `ip_address: string`

        - `user_agent: string`

      - `UserActor object`

        - `type: optional "user_actor"`

          default: user_actor

        - `email_address: string`

          format: email

        - `ip_address: string`

        - `user_agent: string`

        - `user_id: string`

      - `UnauthenticatedUserActor object`

        - `type: optional "unauthenticated_user_actor"`

          default: unauthenticated_user_actor

        - `ip_address: string`

        - `user_agent: string`

        - `unauthenticated_email_address: optional string or null`

          format: email

      - `AnthropicActor object`

        - `type: optional "anthropic_actor"`

          default: anthropic_actor

        - `email_address: optional string or null`

          format: email

      - `SystemActor object`

        Automated background processing performed by Anthropic systems, acting
        without a user or customer credential.

        - `type: optional "system_actor"`

          default: system_actor

        - `service: optional string or null`

          Name of the automated process that performed the action, when known.

      - `AgentActor object`

        An agent acting under its own identity rather than a user's.

        - `type: optional "agent_actor"`

          default: agent_actor

        - `agent_id: string`

          The agent's ID, such as "cagt_01HX...".

      - `AdminAPIKeyActor object`

        - `type: optional "admin_api_key_actor"`

          default: admin_api_key_actor

        - `admin_api_key_id: string`

        - `ip_address: string`

        - `user_agent: string`

      - `ServiceAccountActor object`

        - `type: optional "service_account_actor"`

          default: service_account_actor

        - `ip_address: string`

        - `service_account_id: string`

        - `user_agent: string`

      - `ScimDirectorySyncActor object`

        - `type: optional "scim_directory_sync_actor"`

          default: scim_directory_sync_actor

        - `directory_id: string`

        - `workos_event_id: string`

        - `idp_connection_type: optional string or null`

      - `FederatedIdentityActor object`

        A federated external workload authenticated via a verified OIDC token.

        Carries the verified issuer, subject, and audience claims from the
        presented JWT.

        - `type: optional "federated_identity_actor"`

          default: federated_identity_actor

        - `issuer: string`

        - `subject: string`

        - `audience: optional array of string`

        - `ip_address: optional string or null`

        - `user_agent: optional string or null`

      - `FederatedActor object`

        An external identity asserted by a trusted provider — a cloud-provider
        gateway or a customer-registered federation issuer — acting without an
        Anthropic-provisioned account or service account.

        - `type: optional "federated_actor"`

          default: federated_actor

        - `provider: Aws or Azure or Gcp or Oidc`

          - `Aws object`

            Asserting party: the AWS account the organization is bound to.

            - `type: optional "aws"`

              default: aws

            - `account_id: string`

            - `signed_principal: string`

              The AWS-signed ARN of the IAM principal that requested the token.

          - `Azure object`

            Asserting party: the Azure subscription the organization is bound to.

            - `type: optional "azure"`

              default: azure

            - `subscription_id: string`

          - `Gcp object`

            Asserting party: the GCP project the organization is bound to.

            - `type: optional "gcp"`

              default: gcp

            - `project_number: string`

          - `Oidc object`

            Asserting party: a customer-registered OIDC federation issuer.

            - `type: optional "oidc"`

              default: oidc

            - `issuer: optional string or null`

              The federation issuer's URL. Null when the presented credential failed verification.

        - `ip_address: optional string or null`

        - `subject: optional string or null`

          The provider's verified identifier for the caller; its form depends on the provider.

        - `user_agent: optional string or null`

      - `AttestedDeviceActor object`

        An attested mobile device authenticated via Apple App Attest.

        - `type: optional "attested_device_actor"`

          default: attested_device_actor

        - `external_client_id: string`

        - `kid_hash: string`

        - `ip_address: optional string or null`

        - `user_agent: optional string or null`

    - `grant_type: string`

      The type of capability grant

    - `role_id: string`

      Tagged ID of the role

    - `id: optional string`

      Unique identifier for the activity e.g. 'activity_abcd1234'

    - `created_at: optional string`

      When this activity occurred.

      format: date-time

    - `organization_id: optional string or null`

      Organization ID this activity is associated with

    - `organization_uuid: optional string or null`

      Organization UUID where the activity occurred. Null when the activity is not tied to an organization (for example, login and logout events or calls to the Compliance API).

  - `RbacRolePermissionAdded object`

    A permission was added to an RBAC custom role.

    A request records one activity per permission it asks to add, including any
    the role already had, so a retry still leaves a complete audit record.

    - `type: optional "rbac_role_permission_added"`

      default: rbac_role_permission_added

    - `action: string`

      Action permitted on the resource

    - `actor: APIActor or UserActor or UnauthenticatedUserActor or 9 more`

      - `APIActor object`

        - `type: optional "api_actor"`

          default: api_actor

        - `api_key_id: string`

        - `ip_address: string`

        - `user_agent: string`

      - `UserActor object`

        - `type: optional "user_actor"`

          default: user_actor

        - `email_address: string`

          format: email

        - `ip_address: string`

        - `user_agent: string`

        - `user_id: string`

      - `UnauthenticatedUserActor object`

        - `type: optional "unauthenticated_user_actor"`

          default: unauthenticated_user_actor

        - `ip_address: string`

        - `user_agent: string`

        - `unauthenticated_email_address: optional string or null`

          format: email

      - `AnthropicActor object`

        - `type: optional "anthropic_actor"`

          default: anthropic_actor

        - `email_address: optional string or null`

          format: email

      - `SystemActor object`

        Automated background processing performed by Anthropic systems, acting
        without a user or customer credential.

        - `type: optional "system_actor"`

          default: system_actor

        - `service: optional string or null`

          Name of the automated process that performed the action, when known.

      - `AgentActor object`

        An agent acting under its own identity rather than a user's.

        - `type: optional "agent_actor"`

          default: agent_actor

        - `agent_id: string`

          The agent's ID, such as "cagt_01HX...".

      - `AdminAPIKeyActor object`

        - `type: optional "admin_api_key_actor"`

          default: admin_api_key_actor

        - `admin_api_key_id: string`

        - `ip_address: string`

        - `user_agent: string`

      - `ServiceAccountActor object`

        - `type: optional "service_account_actor"`

          default: service_account_actor

        - `ip_address: string`

        - `service_account_id: string`

        - `user_agent: string`

      - `ScimDirectorySyncActor object`

        - `type: optional "scim_directory_sync_actor"`

          default: scim_directory_sync_actor

        - `directory_id: string`

        - `workos_event_id: string`

        - `idp_connection_type: optional string or null`

      - `FederatedIdentityActor object`

        A federated external workload authenticated via a verified OIDC token.

        Carries the verified issuer, subject, and audience claims from the
        presented JWT.

        - `type: optional "federated_identity_actor"`

          default: federated_identity_actor

        - `issuer: string`

        - `subject: string`

        - `audience: optional array of string`

        - `ip_address: optional string or null`

        - `user_agent: optional string or null`

      - `FederatedActor object`

        An external identity asserted by a trusted provider — a cloud-provider
        gateway or a customer-registered federation issuer — acting without an
        Anthropic-provisioned account or service account.

        - `type: optional "federated_actor"`

          default: federated_actor

        - `provider: Aws or Azure or Gcp or Oidc`

          - `Aws object`

            Asserting party: the AWS account the organization is bound to.

            - `type: optional "aws"`

              default: aws

            - `account_id: string`

            - `signed_principal: string`

              The AWS-signed ARN of the IAM principal that requested the token.

          - `Azure object`

            Asserting party: the Azure subscription the organization is bound to.

            - `type: optional "azure"`

              default: azure

            - `subscription_id: string`

          - `Gcp object`

            Asserting party: the GCP project the organization is bound to.

            - `type: optional "gcp"`

              default: gcp

            - `project_number: string`

          - `Oidc object`

            Asserting party: a customer-registered OIDC federation issuer.

            - `type: optional "oidc"`

              default: oidc

            - `issuer: optional string or null`

              The federation issuer's URL. Null when the presented credential failed verification.

        - `ip_address: optional string or null`

        - `subject: optional string or null`

          The provider's verified identifier for the caller; its form depends on the provider.

        - `user_agent: optional string or null`

      - `AttestedDeviceActor object`

        An attested mobile device authenticated via Apple App Attest.

        - `type: optional "attested_device_actor"`

          default: attested_device_actor

        - `external_client_id: string`

        - `kid_hash: string`

        - `ip_address: optional string or null`

        - `user_agent: optional string or null`

    - `resource_id: string`

      ID of the resource

    - `resource_type: string`

      Type of resource the permission applies to

    - `role_id: string`

      Tagged ID of the role

    - `id: optional string`

      Unique identifier for the activity e.g. 'activity_abcd1234'

    - `created_at: optional string`

      When this activity occurred.

      format: date-time

    - `organization_id: optional string or null`

      Organization ID this activity is associated with

    - `organization_uuid: optional string or null`

      Organization UUID where the activity occurred. Null when the activity is not tied to an organization (for example, login and logout events or calls to the Compliance API).

  - `RbacRolePermissionRemoved object`

    A permission was removed from an RBAC custom role.

    A request records one activity per permission it asks to remove, including
    any the role already lacked, so a retry still leaves a complete audit
    record.

    - `type: optional "rbac_role_permission_removed"`

      default: rbac_role_permission_removed

    - `action: string`

      Action that was permitted on the resource

    - `actor: APIActor or UserActor or UnauthenticatedUserActor or 9 more`

      - `APIActor object`

        - `type: optional "api_actor"`

          default: api_actor

        - `api_key_id: string`

        - `ip_address: string`

        - `user_agent: string`

      - `UserActor object`

        - `type: optional "user_actor"`

          default: user_actor

        - `email_address: string`

          format: email

        - `ip_address: string`

        - `user_agent: string`

        - `user_id: string`

      - `UnauthenticatedUserActor object`

        - `type: optional "unauthenticated_user_actor"`

          default: unauthenticated_user_actor

        - `ip_address: string`

        - `user_agent: string`

        - `unauthenticated_email_address: optional string or null`

          format: email

      - `AnthropicActor object`

        - `type: optional "anthropic_actor"`

          default: anthropic_actor

        - `email_address: optional string or null`

          format: email

      - `SystemActor object`

        Automated background processing performed by Anthropic systems, acting
        without a user or customer credential.

        - `type: optional "system_actor"`

          default: system_actor

        - `service: optional string or null`

          Name of the automated process that performed the action, when known.

      - `AgentActor object`

        An agent acting under its own identity rather than a user's.

        - `type: optional "agent_actor"`

          default: agent_actor

        - `agent_id: string`

          The agent's ID, such as "cagt_01HX...".

      - `AdminAPIKeyActor object`

        - `type: optional "admin_api_key_actor"`

          default: admin_api_key_actor

        - `admin_api_key_id: string`

        - `ip_address: string`

        - `user_agent: string`

      - `ServiceAccountActor object`

        - `type: optional "service_account_actor"`

          default: service_account_actor

        - `ip_address: string`

        - `service_account_id: string`

        - `user_agent: string`

      - `ScimDirectorySyncActor object`

        - `type: optional "scim_directory_sync_actor"`

          default: scim_directory_sync_actor

        - `directory_id: string`

        - `workos_event_id: string`

        - `idp_connection_type: optional string or null`

      - `FederatedIdentityActor object`

        A federated external workload authenticated via a verified OIDC token.

        Carries the verified issuer, subject, and audience claims from the
        presented JWT.

        - `type: optional "federated_identity_actor"`

          default: federated_identity_actor

        - `issuer: string`

        - `subject: string`

        - `audience: optional array of string`

        - `ip_address: optional string or null`

        - `user_agent: optional string or null`

      - `FederatedActor object`

        An external identity asserted by a trusted provider — a cloud-provider
        gateway or a customer-registered federation issuer — acting without an
        Anthropic-provisioned account or service account.

        - `type: optional "federated_actor"`

          default: federated_actor

        - `provider: Aws or Azure or Gcp or Oidc`

          - `Aws object`

            Asserting party: the AWS account the organization is bound to.

            - `type: optional "aws"`

              default: aws

            - `account_id: string`

            - `signed_principal: string`

              The AWS-signed ARN of the IAM principal that requested the token.

          - `Azure object`

            Asserting party: the Azure subscription the organization is bound to.

            - `type: optional "azure"`

              default: azure

            - `subscription_id: string`

          - `Gcp object`

            Asserting party: the GCP project the organization is bound to.

            - `type: optional "gcp"`

              default: gcp

            - `project_number: string`

          - `Oidc object`

            Asserting party: a customer-registered OIDC federation issuer.

            - `type: optional "oidc"`

              default: oidc

            - `issuer: optional string or null`

              The federation issuer's URL. Null when the presented credential failed verification.

        - `ip_address: optional string or null`

        - `subject: optional string or null`

          The provider's verified identifier for the caller; its form depends on the provider.

        - `user_agent: optional string or null`

      - `AttestedDeviceActor object`

        An attested mobile device authenticated via Apple App Attest.

        - `type: optional "attested_device_actor"`

          default: attested_device_actor

        - `external_client_id: string`

        - `kid_hash: string`

        - `ip_address: optional string or null`

        - `user_agent: optional string or null`

    - `resource_id: string`

      ID of the resource

    - `resource_type: string`

      Type of resource the permission applied to

    - `role_id: string`

      Tagged ID of the role

    - `id: optional string`

      Unique identifier for the activity e.g. 'activity_abcd1234'

    - `created_at: optional string`

      When this activity occurred.

      format: date-time

    - `organization_id: optional string or null`

      Organization ID this activity is associated with

    - `organization_uuid: optional string or null`

      Organization UUID where the activity occurred. Null when the activity is not tied to an organization (for example, login and logout events or calls to the Compliance API).

  - `RbacRoleUnassigned object`

    Admin unassigned an RBAC custom role from a principal.

    - `type: optional "rbac_role_unassigned"`

      default: rbac_role_unassigned

    - `actor: APIActor or UserActor or UnauthenticatedUserActor or 9 more`

      - `APIActor object`

        - `type: optional "api_actor"`

          default: api_actor

        - `api_key_id: string`

        - `ip_address: string`

        - `user_agent: string`

      - `UserActor object`

        - `type: optional "user_actor"`

          default: user_actor

        - `email_address: string`

          format: email

        - `ip_address: string`

        - `user_agent: string`

        - `user_id: string`

      - `UnauthenticatedUserActor object`

        - `type: optional "unauthenticated_user_actor"`

          default: unauthenticated_user_actor

        - `ip_address: string`

        - `user_agent: string`

        - `unauthenticated_email_address: optional string or null`

          format: email

      - `AnthropicActor object`

        - `type: optional "anthropic_actor"`

          default: anthropic_actor

        - `email_address: optional string or null`

          format: email

      - `SystemActor object`

        Automated background processing performed by Anthropic systems, acting
        without a user or customer credential.

        - `type: optional "system_actor"`

          default: system_actor

        - `service: optional string or null`

          Name of the automated process that performed the action, when known.

      - `AgentActor object`

        An agent acting under its own identity rather than a user's.

        - `type: optional "agent_actor"`

          default: agent_actor

        - `agent_id: string`

          The agent's ID, such as "cagt_01HX...".

      - `AdminAPIKeyActor object`

        - `type: optional "admin_api_key_actor"`

          default: admin_api_key_actor

        - `admin_api_key_id: string`

        - `ip_address: string`

        - `user_agent: string`

      - `ServiceAccountActor object`

        - `type: optional "service_account_actor"`

          default: service_account_actor

        - `ip_address: string`

        - `service_account_id: string`

        - `user_agent: string`

      - `ScimDirectorySyncActor object`

        - `type: optional "scim_directory_sync_actor"`

          default: scim_directory_sync_actor

        - `directory_id: string`

        - `workos_event_id: string`

        - `idp_connection_type: optional string or null`

      - `FederatedIdentityActor object`

        A federated external workload authenticated via a verified OIDC token.

        Carries the verified issuer, subject, and audience claims from the
        presented JWT.

        - `type: optional "federated_identity_actor"`

          default: federated_identity_actor

        - `issuer: string`

        - `subject: string`

        - `audience: optional array of string`

        - `ip_address: optional string or null`

        - `user_agent: optional string or null`

      - `FederatedActor object`

        An external identity asserted by a trusted provider — a cloud-provider
        gateway or a customer-registered federation issuer — acting without an
        Anthropic-provisioned account or service account.

        - `type: optional "federated_actor"`

          default: federated_actor

        - `provider: Aws or Azure or Gcp or Oidc`

          - `Aws object`

            Asserting party: the AWS account the organization is bound to.

            - `type: optional "aws"`

              default: aws

            - `account_id: string`

            - `signed_principal: string`

              The AWS-signed ARN of the IAM principal that requested the token.

          - `Azure object`

            Asserting party: the Azure subscription the organization is bound to.

            - `type: optional "azure"`

              default: azure

            - `subscription_id: string`

          - `Gcp object`

            Asserting party: the GCP project the organization is bound to.

            - `type: optional "gcp"`

              default: gcp

            - `project_number: string`

          - `Oidc object`

            Asserting party: a customer-registered OIDC federation issuer.

            - `type: optional "oidc"`

              default: oidc

            - `issuer: optional string or null`

              The federation issuer's URL. Null when the presented credential failed verification.

        - `ip_address: optional string or null`

        - `subject: optional string or null`

          The provider's verified identifier for the caller; its form depends on the provider.

        - `user_agent: optional string or null`

      - `AttestedDeviceActor object`

        An attested mobile device authenticated via Apple App Attest.

        - `type: optional "attested_device_actor"`

          default: attested_device_actor

        - `external_client_id: string`

        - `kid_hash: string`

        - `ip_address: optional string or null`

        - `user_agent: optional string or null`

    - `principal_id: string`

      Tagged ID of the principal

    - `principal_type: string`

      Type of principal: account, group, or service_account

    - `role_id: string`

      Tagged ID of the role

    - `id: optional string`

      Unique identifier for the activity e.g. 'activity_abcd1234'

    - `created_at: optional string`

      When this activity occurred.

      format: date-time

    - `organization_id: optional string or null`

      Organization ID this activity is associated with

    - `organization_uuid: optional string or null`

      Organization UUID where the activity occurred. Null when the activity is not tied to an organization (for example, login and logout events or calls to the Compliance API).

  - `RbacRoleUpdated object`

    Admin updated an RBAC custom role.

    - `type: optional "rbac_role_updated"`

      default: rbac_role_updated

    - `actor: APIActor or UserActor or UnauthenticatedUserActor or 9 more`

      - `APIActor object`

        - `type: optional "api_actor"`

          default: api_actor

        - `api_key_id: string`

        - `ip_address: string`

        - `user_agent: string`

      - `UserActor object`

        - `type: optional "user_actor"`

          default: user_actor

        - `email_address: string`

          format: email

        - `ip_address: string`

        - `user_agent: string`

        - `user_id: string`

      - `UnauthenticatedUserActor object`

        - `type: optional "unauthenticated_user_actor"`

          default: unauthenticated_user_actor

        - `ip_address: string`

        - `user_agent: string`

        - `unauthenticated_email_address: optional string or null`

          format: email

      - `AnthropicActor object`

        - `type: optional "anthropic_actor"`

          default: anthropic_actor

        - `email_address: optional string or null`

          format: email

      - `SystemActor object`

        Automated background processing performed by Anthropic systems, acting
        without a user or customer credential.

        - `type: optional "system_actor"`

          default: system_actor

        - `service: optional string or null`

          Name of the automated process that performed the action, when known.

      - `AgentActor object`

        An agent acting under its own identity rather than a user's.

        - `type: optional "agent_actor"`

          default: agent_actor

        - `agent_id: string`

          The agent's ID, such as "cagt_01HX...".

      - `AdminAPIKeyActor object`

        - `type: optional "admin_api_key_actor"`

          default: admin_api_key_actor

        - `admin_api_key_id: string`

        - `ip_address: string`

        - `user_agent: string`

      - `ServiceAccountActor object`

        - `type: optional "service_account_actor"`

          default: service_account_actor

        - `ip_address: string`

        - `service_account_id: string`

        - `user_agent: string`

      - `ScimDirectorySyncActor object`

        - `type: optional "scim_directory_sync_actor"`

          default: scim_directory_sync_actor

        - `directory_id: string`

        - `workos_event_id: string`

        - `idp_connection_type: optional string or null`

      - `FederatedIdentityActor object`

        A federated external workload authenticated via a verified OIDC token.

        Carries the verified issuer, subject, and audience claims from the
        presented JWT.

        - `type: optional "federated_identity_actor"`

          default: federated_identity_actor

        - `issuer: string`

        - `subject: string`

        - `audience: optional array of string`

        - `ip_address: optional string or null`

        - `user_agent: optional string or null`

      - `FederatedActor object`

        An external identity asserted by a trusted provider — a cloud-provider
        gateway or a customer-registered federation issuer — acting without an
        Anthropic-provisioned account or service account.

        - `type: optional "federated_actor"`

          default: federated_actor

        - `provider: Aws or Azure or Gcp or Oidc`

          - `Aws object`

            Asserting party: the AWS account the organization is bound to.

            - `type: optional "aws"`

              default: aws

            - `account_id: string`

            - `signed_principal: string`

              The AWS-signed ARN of the IAM principal that requested the token.

          - `Azure object`

            Asserting party: the Azure subscription the organization is bound to.

            - `type: optional "azure"`

              default: azure

            - `subscription_id: string`

          - `Gcp object`

            Asserting party: the GCP project the organization is bound to.

            - `type: optional "gcp"`

              default: gcp

            - `project_number: string`

          - `Oidc object`

            Asserting party: a customer-registered OIDC federation issuer.

            - `type: optional "oidc"`

              default: oidc

            - `issuer: optional string or null`

              The federation issuer's URL. Null when the presented credential failed verification.

        - `ip_address: optional string or null`

        - `subject: optional string or null`

          The provider's verified identifier for the caller; its form depends on the provider.

        - `user_agent: optional string or null`

      - `AttestedDeviceActor object`

        An attested mobile device authenticated via Apple App Attest.

        - `type: optional "attested_device_actor"`

          default: attested_device_actor

        - `external_client_id: string`

        - `kid_hash: string`

        - `ip_address: optional string or null`

        - `user_agent: optional string or null`

    - `role_id: string`

      Tagged ID of the updated role

    - `id: optional string`

      Unique identifier for the activity e.g. 'activity_abcd1234'

    - `created_at: optional string`

      When this activity occurred.

      format: date-time

    - `organization_id: optional string or null`

      Organization ID this activity is associated with

    - `organization_uuid: optional string or null`

      Organization UUID where the activity occurred. Null when the activity is not tied to an organization (for example, login and logout events or calls to the Compliance API).

  - `RoleAssignmentGranted object`

    Role assignment was granted.

    - `type: optional "role_assignment_granted"`

      default: role_assignment_granted

    - `actor: APIActor or UserActor or UnauthenticatedUserActor or 9 more`

      - `APIActor object`

        - `type: optional "api_actor"`

          default: api_actor

        - `api_key_id: string`

        - `ip_address: string`

        - `user_agent: string`

      - `UserActor object`

        - `type: optional "user_actor"`

          default: user_actor

        - `email_address: string`

          format: email

        - `ip_address: string`

        - `user_agent: string`

        - `user_id: string`

      - `UnauthenticatedUserActor object`

        - `type: optional "unauthenticated_user_actor"`

          default: unauthenticated_user_actor

        - `ip_address: string`

        - `user_agent: string`

        - `unauthenticated_email_address: optional string or null`

          format: email

      - `AnthropicActor object`

        - `type: optional "anthropic_actor"`

          default: anthropic_actor

        - `email_address: optional string or null`

          format: email

      - `SystemActor object`

        Automated background processing performed by Anthropic systems, acting
        without a user or customer credential.

        - `type: optional "system_actor"`

          default: system_actor

        - `service: optional string or null`

          Name of the automated process that performed the action, when known.

      - `AgentActor object`

        An agent acting under its own identity rather than a user's.

        - `type: optional "agent_actor"`

          default: agent_actor

        - `agent_id: string`

          The agent's ID, such as "cagt_01HX...".

      - `AdminAPIKeyActor object`

        - `type: optional "admin_api_key_actor"`

          default: admin_api_key_actor

        - `admin_api_key_id: string`

        - `ip_address: string`

        - `user_agent: string`

      - `ServiceAccountActor object`

        - `type: optional "service_account_actor"`

          default: service_account_actor

        - `ip_address: string`

        - `service_account_id: string`

        - `user_agent: string`

      - `ScimDirectorySyncActor object`

        - `type: optional "scim_directory_sync_actor"`

          default: scim_directory_sync_actor

        - `directory_id: string`

        - `workos_event_id: string`

        - `idp_connection_type: optional string or null`

      - `FederatedIdentityActor object`

        A federated external workload authenticated via a verified OIDC token.

        Carries the verified issuer, subject, and audience claims from the
        presented JWT.

        - `type: optional "federated_identity_actor"`

          default: federated_identity_actor

        - `issuer: string`

        - `subject: string`

        - `audience: optional array of string`

        - `ip_address: optional string or null`

        - `user_agent: optional string or null`

      - `FederatedActor object`

        An external identity asserted by a trusted provider — a cloud-provider
        gateway or a customer-registered federation issuer — acting without an
        Anthropic-provisioned account or service account.

        - `type: optional "federated_actor"`

          default: federated_actor

        - `provider: Aws or Azure or Gcp or Oidc`

          - `Aws object`

            Asserting party: the AWS account the organization is bound to.

            - `type: optional "aws"`

              default: aws

            - `account_id: string`

            - `signed_principal: string`

              The AWS-signed ARN of the IAM principal that requested the token.

          - `Azure object`

            Asserting party: the Azure subscription the organization is bound to.

            - `type: optional "azure"`

              default: azure

            - `subscription_id: string`

          - `Gcp object`

            Asserting party: the GCP project the organization is bound to.

            - `type: optional "gcp"`

              default: gcp

            - `project_number: string`

          - `Oidc object`

            Asserting party: a customer-registered OIDC federation issuer.

            - `type: optional "oidc"`

              default: oidc

            - `issuer: optional string or null`

              The federation issuer's URL. Null when the presented credential failed verification.

        - `ip_address: optional string or null`

        - `subject: optional string or null`

          The provider's verified identifier for the caller; its form depends on the provider.

        - `user_agent: optional string or null`

      - `AttestedDeviceActor object`

        An attested mobile device authenticated via Apple App Attest.

        - `type: optional "attested_device_actor"`

          default: attested_device_actor

        - `external_client_id: string`

        - `kid_hash: string`

        - `ip_address: optional string or null`

        - `user_agent: optional string or null`

    - `id: optional string`

      Unique identifier for the activity e.g. 'activity_abcd1234'

    - `basis: optional string or null`

      Why the role was granted automatically rather than by someone sharing the resource. For example, "meeting_invitee" is a person invited to a meeting, where the project holds that meeting's Claude Meetings notes, "meeting_owner" is the member for whom such a project was created, "meeting_sender" is the member whose request or Auto-join setting created such a project for someone else, and "desktop_project_move" is the owner of a local project that Claude Desktop moved to their Claude account as a private project. Absent otherwise, for example on a direct share or for the owner of any other new project. Automatic grants recorded before this field existed (September 2026), and moves recorded before this value existed (November 2026), also omit it.

    - `created_at: optional string`

      When this activity occurred.

      format: date-time

    - `organization_id: optional string or null`

      Organization ID this activity is associated with

    - `organization_uuid: optional string or null`

      Organization UUID where the activity occurred. Null when the activity is not tied to an organization (for example, login and logout events or calls to the Compliance API).

    - `resource_id: optional string or null`

      ID of the resource the role is on.

    - `resource_type: optional string or null`

      What kind of resource the role is on, for example "chat_project", "skill", or "plugin".

    - `role: optional string or null`

      The role that was granted, for example "skill:viewer" or "plugin:viewer".

    - `target_email: optional string or null`

      Email address of the person who received the role when they are an invitee identified by email address or an account outside the organization; absent or null for members and groups.

    - `target_id: optional string or null`

      ID of the grantee: a user ID for a member or for an account outside the organization, a group ID for a group, the organization ID for an organization-wide grant, or an opaque "email:" key for an invitee identified only by email address.

    - `target_type: optional string or null`

      What kind of grantee received the role, for example "organization_member", "group", "organization", "account" (an account outside the organization), or "email" (an invitee identified by email address).

  - `RoleAssignmentRevoked object`

    Role assignment was revoked.

    - `type: optional "role_assignment_revoked"`

      default: role_assignment_revoked

    - `actor: APIActor or UserActor or UnauthenticatedUserActor or 9 more`

      - `APIActor object`

        - `type: optional "api_actor"`

          default: api_actor

        - `api_key_id: string`

        - `ip_address: string`

        - `user_agent: string`

      - `UserActor object`

        - `type: optional "user_actor"`

          default: user_actor

        - `email_address: string`

          format: email

        - `ip_address: string`

        - `user_agent: string`

        - `user_id: string`

      - `UnauthenticatedUserActor object`

        - `type: optional "unauthenticated_user_actor"`

          default: unauthenticated_user_actor

        - `ip_address: string`

        - `user_agent: string`

        - `unauthenticated_email_address: optional string or null`

          format: email

      - `AnthropicActor object`

        - `type: optional "anthropic_actor"`

          default: anthropic_actor

        - `email_address: optional string or null`

          format: email

      - `SystemActor object`

        Automated background processing performed by Anthropic systems, acting
        without a user or customer credential.

        - `type: optional "system_actor"`

          default: system_actor

        - `service: optional string or null`

          Name of the automated process that performed the action, when known.

      - `AgentActor object`

        An agent acting under its own identity rather than a user's.

        - `type: optional "agent_actor"`

          default: agent_actor

        - `agent_id: string`

          The agent's ID, such as "cagt_01HX...".

      - `AdminAPIKeyActor object`

        - `type: optional "admin_api_key_actor"`

          default: admin_api_key_actor

        - `admin_api_key_id: string`

        - `ip_address: string`

        - `user_agent: string`

      - `ServiceAccountActor object`

        - `type: optional "service_account_actor"`

          default: service_account_actor

        - `ip_address: string`

        - `service_account_id: string`

        - `user_agent: string`

      - `ScimDirectorySyncActor object`

        - `type: optional "scim_directory_sync_actor"`

          default: scim_directory_sync_actor

        - `directory_id: string`

        - `workos_event_id: string`

        - `idp_connection_type: optional string or null`

      - `FederatedIdentityActor object`

        A federated external workload authenticated via a verified OIDC token.

        Carries the verified issuer, subject, and audience claims from the
        presented JWT.

        - `type: optional "federated_identity_actor"`

          default: federated_identity_actor

        - `issuer: string`

        - `subject: string`

        - `audience: optional array of string`

        - `ip_address: optional string or null`

        - `user_agent: optional string or null`

      - `FederatedActor object`

        An external identity asserted by a trusted provider — a cloud-provider
        gateway or a customer-registered federation issuer — acting without an
        Anthropic-provisioned account or service account.

        - `type: optional "federated_actor"`

          default: federated_actor

        - `provider: Aws or Azure or Gcp or Oidc`

          - `Aws object`

            Asserting party: the AWS account the organization is bound to.

            - `type: optional "aws"`

              default: aws

            - `account_id: string`

            - `signed_principal: string`

              The AWS-signed ARN of the IAM principal that requested the token.

          - `Azure object`

            Asserting party: the Azure subscription the organization is bound to.

            - `type: optional "azure"`

              default: azure

            - `subscription_id: string`

          - `Gcp object`

            Asserting party: the GCP project the organization is bound to.

            - `type: optional "gcp"`

              default: gcp

            - `project_number: string`

          - `Oidc object`

            Asserting party: a customer-registered OIDC federation issuer.

            - `type: optional "oidc"`

              default: oidc

            - `issuer: optional string or null`

              The federation issuer's URL. Null when the presented credential failed verification.

        - `ip_address: optional string or null`

        - `subject: optional string or null`

          The provider's verified identifier for the caller; its form depends on the provider.

        - `user_agent: optional string or null`

      - `AttestedDeviceActor object`

        An attested mobile device authenticated via Apple App Attest.

        - `type: optional "attested_device_actor"`

          default: attested_device_actor

        - `external_client_id: string`

        - `kid_hash: string`

        - `ip_address: optional string or null`

        - `user_agent: optional string or null`

    - `id: optional string`

      Unique identifier for the activity e.g. 'activity_abcd1234'

    - `created_at: optional string`

      When this activity occurred.

      format: date-time

    - `organization_id: optional string or null`

      Organization ID this activity is associated with

    - `organization_uuid: optional string or null`

      Organization UUID where the activity occurred. Null when the activity is not tied to an organization (for example, login and logout events or calls to the Compliance API).

    - `resource_id: optional string or null`

      ID of the resource the role was on.

    - `resource_type: optional string or null`

      What kind of resource the role was on, for example "chat_project", "skill", or "plugin".

    - `role: optional string or null`

      The role that was revoked, for example "skill:viewer" or "plugin:viewer".

    - `target_email: optional string or null`

      Email address of the person who held the role when they are an invitee identified by email address or an account outside the organization; absent or null for members and groups.

    - `target_id: optional string or null`

      ID of the grantee that held the role: a user ID for a member or for an account outside the organization, a group ID for a group, the organization ID for an organization-wide grant, or an opaque "email:" key for an invitee identified only by email address.

    - `target_type: optional string or null`

      What kind of grantee held the role, for example "organization_member", "group", "organization", "account" (an account outside the organization), or "email" (an invitee identified by email address).

  - `SSOLoginFailed object`

    An SSO sign-in attempt failed.

    - `type: optional "sso_login_failed"`

      default: sso_login_failed

    - `actor: APIActor or UserActor or UnauthenticatedUserActor or 9 more`

      - `APIActor object`

        - `type: optional "api_actor"`

          default: api_actor

        - `api_key_id: string`

        - `ip_address: string`

        - `user_agent: string`

      - `UserActor object`

        - `type: optional "user_actor"`

          default: user_actor

        - `email_address: string`

          format: email

        - `ip_address: string`

        - `user_agent: string`

        - `user_id: string`

      - `UnauthenticatedUserActor object`

        - `type: optional "unauthenticated_user_actor"`

          default: unauthenticated_user_actor

        - `ip_address: string`

        - `user_agent: string`

        - `unauthenticated_email_address: optional string or null`

          format: email

      - `AnthropicActor object`

        - `type: optional "anthropic_actor"`

          default: anthropic_actor

        - `email_address: optional string or null`

          format: email

      - `SystemActor object`

        Automated background processing performed by Anthropic systems, acting
        without a user or customer credential.

        - `type: optional "system_actor"`

          default: system_actor

        - `service: optional string or null`

          Name of the automated process that performed the action, when known.

      - `AgentActor object`

        An agent acting under its own identity rather than a user's.

        - `type: optional "agent_actor"`

          default: agent_actor

        - `agent_id: string`

          The agent's ID, such as "cagt_01HX...".

      - `AdminAPIKeyActor object`

        - `type: optional "admin_api_key_actor"`

          default: admin_api_key_actor

        - `admin_api_key_id: string`

        - `ip_address: string`

        - `user_agent: string`

      - `ServiceAccountActor object`

        - `type: optional "service_account_actor"`

          default: service_account_actor

        - `ip_address: string`

        - `service_account_id: string`

        - `user_agent: string`

      - `ScimDirectorySyncActor object`

        - `type: optional "scim_directory_sync_actor"`

          default: scim_directory_sync_actor

        - `directory_id: string`

        - `workos_event_id: string`

        - `idp_connection_type: optional string or null`

      - `FederatedIdentityActor object`

        A federated external workload authenticated via a verified OIDC token.

        Carries the verified issuer, subject, and audience claims from the
        presented JWT.

        - `type: optional "federated_identity_actor"`

          default: federated_identity_actor

        - `issuer: string`

        - `subject: string`

        - `audience: optional array of string`

        - `ip_address: optional string or null`

        - `user_agent: optional string or null`

      - `FederatedActor object`

        An external identity asserted by a trusted provider — a cloud-provider
        gateway or a customer-registered federation issuer — acting without an
        Anthropic-provisioned account or service account.

        - `type: optional "federated_actor"`

          default: federated_actor

        - `provider: Aws or Azure or Gcp or Oidc`

          - `Aws object`

            Asserting party: the AWS account the organization is bound to.

            - `type: optional "aws"`

              default: aws

            - `account_id: string`

            - `signed_principal: string`

              The AWS-signed ARN of the IAM principal that requested the token.

          - `Azure object`

            Asserting party: the Azure subscription the organization is bound to.

            - `type: optional "azure"`

              default: azure

            - `subscription_id: string`

          - `Gcp object`

            Asserting party: the GCP project the organization is bound to.

            - `type: optional "gcp"`

              default: gcp

            - `project_number: string`

          - `Oidc object`

            Asserting party: a customer-registered OIDC federation issuer.

            - `type: optional "oidc"`

              default: oidc

            - `issuer: optional string or null`

              The federation issuer's URL. Null when the presented credential failed verification.

        - `ip_address: optional string or null`

        - `subject: optional string or null`

          The provider's verified identifier for the caller; its form depends on the provider.

        - `user_agent: optional string or null`

      - `AttestedDeviceActor object`

        An attested mobile device authenticated via Apple App Attest.

        - `type: optional "attested_device_actor"`

          default: attested_device_actor

        - `external_client_id: string`

        - `kid_hash: string`

        - `ip_address: optional string or null`

        - `user_agent: optional string or null`

    - `id: optional string`

      Unique identifier for the activity e.g. 'activity_abcd1234'

    - `created_at: optional string`

      When this activity occurred.

      format: date-time

    - `idp_connection_id: optional string or null`

      Identifies the identity provider connection the sign-in came through. `null` or absent when the sign-in was not matched to one of the parent organization's identity provider connections. Absent on activities recorded before this field was introduced.

    - `organization_id: optional string or null`

      Organization ID this activity is associated with

    - `organization_uuid: optional string or null`

      Organization UUID where the activity occurred. Null when the activity is not tied to an organization (for example, login and logout events or calls to the Compliance API).

  - `SSOLoginInitiated object`

    A user started an SSO sign-in flow.

    - `type: optional "sso_login_initiated"`

      default: sso_login_initiated

    - `actor: APIActor or UserActor or UnauthenticatedUserActor or 9 more`

      - `APIActor object`

        - `type: optional "api_actor"`

          default: api_actor

        - `api_key_id: string`

        - `ip_address: string`

        - `user_agent: string`

      - `UserActor object`

        - `type: optional "user_actor"`

          default: user_actor

        - `email_address: string`

          format: email

        - `ip_address: string`

        - `user_agent: string`

        - `user_id: string`

      - `UnauthenticatedUserActor object`

        - `type: optional "unauthenticated_user_actor"`

          default: unauthenticated_user_actor

        - `ip_address: string`

        - `user_agent: string`

        - `unauthenticated_email_address: optional string or null`

          format: email

      - `AnthropicActor object`

        - `type: optional "anthropic_actor"`

          default: anthropic_actor

        - `email_address: optional string or null`

          format: email

      - `SystemActor object`

        Automated background processing performed by Anthropic systems, acting
        without a user or customer credential.

        - `type: optional "system_actor"`

          default: system_actor

        - `service: optional string or null`

          Name of the automated process that performed the action, when known.

      - `AgentActor object`

        An agent acting under its own identity rather than a user's.

        - `type: optional "agent_actor"`

          default: agent_actor

        - `agent_id: string`

          The agent's ID, such as "cagt_01HX...".

      - `AdminAPIKeyActor object`

        - `type: optional "admin_api_key_actor"`

          default: admin_api_key_actor

        - `admin_api_key_id: string`

        - `ip_address: string`

        - `user_agent: string`

      - `ServiceAccountActor object`

        - `type: optional "service_account_actor"`

          default: service_account_actor

        - `ip_address: string`

        - `service_account_id: string`

        - `user_agent: string`

      - `ScimDirectorySyncActor object`

        - `type: optional "scim_directory_sync_actor"`

          default: scim_directory_sync_actor

        - `directory_id: string`

        - `workos_event_id: string`

        - `idp_connection_type: optional string or null`

      - `FederatedIdentityActor object`

        A federated external workload authenticated via a verified OIDC token.

        Carries the verified issuer, subject, and audience claims from the
        presented JWT.

        - `type: optional "federated_identity_actor"`

          default: federated_identity_actor

        - `issuer: string`

        - `subject: string`

        - `audience: optional array of string`

        - `ip_address: optional string or null`

        - `user_agent: optional string or null`

      - `FederatedActor object`

        An external identity asserted by a trusted provider — a cloud-provider
        gateway or a customer-registered federation issuer — acting without an
        Anthropic-provisioned account or service account.

        - `type: optional "federated_actor"`

          default: federated_actor

        - `provider: Aws or Azure or Gcp or Oidc`

          - `Aws object`

            Asserting party: the AWS account the organization is bound to.

            - `type: optional "aws"`

              default: aws

            - `account_id: string`

            - `signed_principal: string`

              The AWS-signed ARN of the IAM principal that requested the token.

          - `Azure object`

            Asserting party: the Azure subscription the organization is bound to.

            - `type: optional "azure"`

              default: azure

            - `subscription_id: string`

          - `Gcp object`

            Asserting party: the GCP project the organization is bound to.

            - `type: optional "gcp"`

              default: gcp

            - `project_number: string`

          - `Oidc object`

            Asserting party: a customer-registered OIDC federation issuer.

            - `type: optional "oidc"`

              default: oidc

            - `issuer: optional string or null`

              The federation issuer's URL. Null when the presented credential failed verification.

        - `ip_address: optional string or null`

        - `subject: optional string or null`

          The provider's verified identifier for the caller; its form depends on the provider.

        - `user_agent: optional string or null`

      - `AttestedDeviceActor object`

        An attested mobile device authenticated via Apple App Attest.

        - `type: optional "attested_device_actor"`

          default: attested_device_actor

        - `external_client_id: string`

        - `kid_hash: string`

        - `ip_address: optional string or null`

        - `user_agent: optional string or null`

    - `id: optional string`

      Unique identifier for the activity e.g. 'activity_abcd1234'

    - `created_at: optional string`

      When this activity occurred.

      format: date-time

    - `idp_connection_id: optional string or null`

      Identifies the identity provider connection the user was sent to. `null` or absent when the user was not sent to a single connection, for example when they choose one on the next page. Absent on activities recorded before this field was introduced.

    - `organization_id: optional string or null`

      Organization ID this activity is associated with

    - `organization_uuid: optional string or null`

      Organization UUID where the activity occurred. Null when the activity is not tied to an organization (for example, login and logout events or calls to the Compliance API).

  - `SSOLoginSucceeded object`

    A user successfully signed in with SSO.

    - `type: optional "sso_login_succeeded"`

      default: sso_login_succeeded

    - `actor: APIActor or UserActor or UnauthenticatedUserActor or 9 more`

      - `APIActor object`

        - `type: optional "api_actor"`

          default: api_actor

        - `api_key_id: string`

        - `ip_address: string`

        - `user_agent: string`

      - `UserActor object`

        - `type: optional "user_actor"`

          default: user_actor

        - `email_address: string`

          format: email

        - `ip_address: string`

        - `user_agent: string`

        - `user_id: string`

      - `UnauthenticatedUserActor object`

        - `type: optional "unauthenticated_user_actor"`

          default: unauthenticated_user_actor

        - `ip_address: string`

        - `user_agent: string`

        - `unauthenticated_email_address: optional string or null`

          format: email

      - `AnthropicActor object`

        - `type: optional "anthropic_actor"`

          default: anthropic_actor

        - `email_address: optional string or null`

          format: email

      - `SystemActor object`

        Automated background processing performed by Anthropic systems, acting
        without a user or customer credential.

        - `type: optional "system_actor"`

          default: system_actor

        - `service: optional string or null`

          Name of the automated process that performed the action, when known.

      - `AgentActor object`

        An agent acting under its own identity rather than a user's.

        - `type: optional "agent_actor"`

          default: agent_actor

        - `agent_id: string`

          The agent's ID, such as "cagt_01HX...".

      - `AdminAPIKeyActor object`

        - `type: optional "admin_api_key_actor"`

          default: admin_api_key_actor

        - `admin_api_key_id: string`

        - `ip_address: string`

        - `user_agent: string`

      - `ServiceAccountActor object`

        - `type: optional "service_account_actor"`

          default: service_account_actor

        - `ip_address: string`

        - `service_account_id: string`

        - `user_agent: string`

      - `ScimDirectorySyncActor object`

        - `type: optional "scim_directory_sync_actor"`

          default: scim_directory_sync_actor

        - `directory_id: string`

        - `workos_event_id: string`

        - `idp_connection_type: optional string or null`

      - `FederatedIdentityActor object`

        A federated external workload authenticated via a verified OIDC token.

        Carries the verified issuer, subject, and audience claims from the
        presented JWT.

        - `type: optional "federated_identity_actor"`

          default: federated_identity_actor

        - `issuer: string`

        - `subject: string`

        - `audience: optional array of string`

        - `ip_address: optional string or null`

        - `user_agent: optional string or null`

      - `FederatedActor object`

        An external identity asserted by a trusted provider — a cloud-provider
        gateway or a customer-registered federation issuer — acting without an
        Anthropic-provisioned account or service account.

        - `type: optional "federated_actor"`

          default: federated_actor

        - `provider: Aws or Azure or Gcp or Oidc`

          - `Aws object`

            Asserting party: the AWS account the organization is bound to.

            - `type: optional "aws"`

              default: aws

            - `account_id: string`

            - `signed_principal: string`

              The AWS-signed ARN of the IAM principal that requested the token.

          - `Azure object`

            Asserting party: the Azure subscription the organization is bound to.

            - `type: optional "azure"`

              default: azure

            - `subscription_id: string`

          - `Gcp object`

            Asserting party: the GCP project the organization is bound to.

            - `type: optional "gcp"`

              default: gcp

            - `project_number: string`

          - `Oidc object`

            Asserting party: a customer-registered OIDC federation issuer.

            - `type: optional "oidc"`

              default: oidc

            - `issuer: optional string or null`

              The federation issuer's URL. Null when the presented credential failed verification.

        - `ip_address: optional string or null`

        - `subject: optional string or null`

          The provider's verified identifier for the caller; its form depends on the provider.

        - `user_agent: optional string or null`

      - `AttestedDeviceActor object`

        An attested mobile device authenticated via Apple App Attest.

        - `type: optional "attested_device_actor"`

          default: attested_device_actor

        - `external_client_id: string`

        - `kid_hash: string`

        - `ip_address: optional string or null`

        - `user_agent: optional string or null`

    - `id: optional string`

      Unique identifier for the activity e.g. 'activity_abcd1234'

    - `auth_method: optional "sso" or "unspecified" or null`

      The method the user used to authenticate. May be absent on activities recorded before this field was introduced.

      - `"sso"`

      - `"unspecified"`

    - `created_at: optional string`

      When this activity occurred.

      format: date-time

    - `idp_connection_id: optional string or null`

      Identifies the identity provider connection the user signed in through. `null` or absent when the sign-in was not matched to one of the parent organization's identity provider connections. Absent on activities recorded before this field was introduced.

    - `mfa_method: optional "not_used" or "unspecified" or null`

      The second authentication factor performed during this login, if any. `null` when the second-factor status is not recorded on this event — for example, when authentication was delegated to an external identity provider and any second factor is not visible to Anthropic, or when this event is one step of a multistep login whose MFA is reported on another activity. May be absent on activities recorded before this field was introduced.

      - `"not_used"`

      - `"unspecified"`

    - `organization_id: optional string or null`

      Organization ID this activity is associated with

    - `organization_uuid: optional string or null`

      Organization UUID where the activity occurred. Null when the activity is not tied to an organization (for example, login and logout events or calls to the Compliance API).

  - `SSOSecondFactorMagicLink object`

    SSO second factor magic link was used.

    - `type: optional "sso_second_factor_magic_link"`

      default: sso_second_factor_magic_link

    - `actor: APIActor or UserActor or UnauthenticatedUserActor or 9 more`

      - `APIActor object`

        - `type: optional "api_actor"`

          default: api_actor

        - `api_key_id: string`

        - `ip_address: string`

        - `user_agent: string`

      - `UserActor object`

        - `type: optional "user_actor"`

          default: user_actor

        - `email_address: string`

          format: email

        - `ip_address: string`

        - `user_agent: string`

        - `user_id: string`

      - `UnauthenticatedUserActor object`

        - `type: optional "unauthenticated_user_actor"`

          default: unauthenticated_user_actor

        - `ip_address: string`

        - `user_agent: string`

        - `unauthenticated_email_address: optional string or null`

          format: email

      - `AnthropicActor object`

        - `type: optional "anthropic_actor"`

          default: anthropic_actor

        - `email_address: optional string or null`

          format: email

      - `SystemActor object`

        Automated background processing performed by Anthropic systems, acting
        without a user or customer credential.

        - `type: optional "system_actor"`

          default: system_actor

        - `service: optional string or null`

          Name of the automated process that performed the action, when known.

      - `AgentActor object`

        An agent acting under its own identity rather than a user's.

        - `type: optional "agent_actor"`

          default: agent_actor

        - `agent_id: string`

          The agent's ID, such as "cagt_01HX...".

      - `AdminAPIKeyActor object`

        - `type: optional "admin_api_key_actor"`

          default: admin_api_key_actor

        - `admin_api_key_id: string`

        - `ip_address: string`

        - `user_agent: string`

      - `ServiceAccountActor object`

        - `type: optional "service_account_actor"`

          default: service_account_actor

        - `ip_address: string`

        - `service_account_id: string`

        - `user_agent: string`

      - `ScimDirectorySyncActor object`

        - `type: optional "scim_directory_sync_actor"`

          default: scim_directory_sync_actor

        - `directory_id: string`

        - `workos_event_id: string`

        - `idp_connection_type: optional string or null`

      - `FederatedIdentityActor object`

        A federated external workload authenticated via a verified OIDC token.

        Carries the verified issuer, subject, and audience claims from the
        presented JWT.

        - `type: optional "federated_identity_actor"`

          default: federated_identity_actor

        - `issuer: string`

        - `subject: string`

        - `audience: optional array of string`

        - `ip_address: optional string or null`

        - `user_agent: optional string or null`

      - `FederatedActor object`

        An external identity asserted by a trusted provider — a cloud-provider
        gateway or a customer-registered federation issuer — acting without an
        Anthropic-provisioned account or service account.

        - `type: optional "federated_actor"`

          default: federated_actor

        - `provider: Aws or Azure or Gcp or Oidc`

          - `Aws object`

            Asserting party: the AWS account the organization is bound to.

            - `type: optional "aws"`

              default: aws

            - `account_id: string`

            - `signed_principal: string`

              The AWS-signed ARN of the IAM principal that requested the token.

          - `Azure object`

            Asserting party: the Azure subscription the organization is bound to.

            - `type: optional "azure"`

              default: azure

            - `subscription_id: string`

          - `Gcp object`

            Asserting party: the GCP project the organization is bound to.

            - `type: optional "gcp"`

              default: gcp

            - `project_number: string`

          - `Oidc object`

            Asserting party: a customer-registered OIDC federation issuer.

            - `type: optional "oidc"`

              default: oidc

            - `issuer: optional string or null`

              The federation issuer's URL. Null when the presented credential failed verification.

        - `ip_address: optional string or null`

        - `subject: optional string or null`

          The provider's verified identifier for the caller; its form depends on the provider.

        - `user_agent: optional string or null`

      - `AttestedDeviceActor object`

        An attested mobile device authenticated via Apple App Attest.

        - `type: optional "attested_device_actor"`

          default: attested_device_actor

        - `external_client_id: string`

        - `kid_hash: string`

        - `ip_address: optional string or null`

        - `user_agent: optional string or null`

    - `id: optional string`

      Unique identifier for the activity e.g. 'activity_abcd1234'

    - `created_at: optional string`

      When this activity occurred.

      format: date-time

    - `organization_id: optional string or null`

      Organization ID this activity is associated with

    - `organization_uuid: optional string or null`

      Organization UUID where the activity occurred. Null when the activity is not tied to an organization (for example, login and logout events or calls to the Compliance API).

  - `ScimUserCreated object`

    A SCIM user was provisioned.

    - `type: optional "scim_user_created"`

      default: scim_user_created

    - `actor: APIActor or UserActor or UnauthenticatedUserActor or 9 more`

      - `APIActor object`

        - `type: optional "api_actor"`

          default: api_actor

        - `api_key_id: string`

        - `ip_address: string`

        - `user_agent: string`

      - `UserActor object`

        - `type: optional "user_actor"`

          default: user_actor

        - `email_address: string`

          format: email

        - `ip_address: string`

        - `user_agent: string`

        - `user_id: string`

      - `UnauthenticatedUserActor object`

        - `type: optional "unauthenticated_user_actor"`

          default: unauthenticated_user_actor

        - `ip_address: string`

        - `user_agent: string`

        - `unauthenticated_email_address: optional string or null`

          format: email

      - `AnthropicActor object`

        - `type: optional "anthropic_actor"`

          default: anthropic_actor

        - `email_address: optional string or null`

          format: email

      - `SystemActor object`

        Automated background processing performed by Anthropic systems, acting
        without a user or customer credential.

        - `type: optional "system_actor"`

          default: system_actor

        - `service: optional string or null`

          Name of the automated process that performed the action, when known.

      - `AgentActor object`

        An agent acting under its own identity rather than a user's.

        - `type: optional "agent_actor"`

          default: agent_actor

        - `agent_id: string`

          The agent's ID, such as "cagt_01HX...".

      - `AdminAPIKeyActor object`

        - `type: optional "admin_api_key_actor"`

          default: admin_api_key_actor

        - `admin_api_key_id: string`

        - `ip_address: string`

        - `user_agent: string`

      - `ServiceAccountActor object`

        - `type: optional "service_account_actor"`

          default: service_account_actor

        - `ip_address: string`

        - `service_account_id: string`

        - `user_agent: string`

      - `ScimDirectorySyncActor object`

        - `type: optional "scim_directory_sync_actor"`

          default: scim_directory_sync_actor

        - `directory_id: string`

        - `workos_event_id: string`

        - `idp_connection_type: optional string or null`

      - `FederatedIdentityActor object`

        A federated external workload authenticated via a verified OIDC token.

        Carries the verified issuer, subject, and audience claims from the
        presented JWT.

        - `type: optional "federated_identity_actor"`

          default: federated_identity_actor

        - `issuer: string`

        - `subject: string`

        - `audience: optional array of string`

        - `ip_address: optional string or null`

        - `user_agent: optional string or null`

      - `FederatedActor object`

        An external identity asserted by a trusted provider — a cloud-provider
        gateway or a customer-registered federation issuer — acting without an
        Anthropic-provisioned account or service account.

        - `type: optional "federated_actor"`

          default: federated_actor

        - `provider: Aws or Azure or Gcp or Oidc`

          - `Aws object`

            Asserting party: the AWS account the organization is bound to.

            - `type: optional "aws"`

              default: aws

            - `account_id: string`

            - `signed_principal: string`

              The AWS-signed ARN of the IAM principal that requested the token.

          - `Azure object`

            Asserting party: the Azure subscription the organization is bound to.

            - `type: optional "azure"`

              default: azure

            - `subscription_id: string`

          - `Gcp object`

            Asserting party: the GCP project the organization is bound to.

            - `type: optional "gcp"`

              default: gcp

            - `project_number: string`

          - `Oidc object`

            Asserting party: a customer-registered OIDC federation issuer.

            - `type: optional "oidc"`

              default: oidc

            - `issuer: optional string or null`

              The federation issuer's URL. Null when the presented credential failed verification.

        - `ip_address: optional string or null`

        - `subject: optional string or null`

          The provider's verified identifier for the caller; its form depends on the provider.

        - `user_agent: optional string or null`

      - `AttestedDeviceActor object`

        An attested mobile device authenticated via Apple App Attest.

        - `type: optional "attested_device_actor"`

          default: attested_device_actor

        - `external_client_id: string`

        - `kid_hash: string`

        - `ip_address: optional string or null`

        - `user_agent: optional string or null`

    - `user_id: string`

    - `id: optional string`

      Unique identifier for the activity e.g. 'activity_abcd1234'

    - `created_at: optional string`

      When this activity occurred.

      format: date-time

    - `organization_id: optional string or null`

      Organization ID this activity is associated with

    - `organization_uuid: optional string or null`

      Organization UUID where the activity occurred. Null when the activity is not tied to an organization (for example, login and logout events or calls to the Compliance API).

  - `ScimUserDeleted object`

    A SCIM user was deleted.

    - `type: optional "scim_user_deleted"`

      default: scim_user_deleted

    - `actor: APIActor or UserActor or UnauthenticatedUserActor or 9 more`

      - `APIActor object`

        - `type: optional "api_actor"`

          default: api_actor

        - `api_key_id: string`

        - `ip_address: string`

        - `user_agent: string`

      - `UserActor object`

        - `type: optional "user_actor"`

          default: user_actor

        - `email_address: string`

          format: email

        - `ip_address: string`

        - `user_agent: string`

        - `user_id: string`

      - `UnauthenticatedUserActor object`

        - `type: optional "unauthenticated_user_actor"`

          default: unauthenticated_user_actor

        - `ip_address: string`

        - `user_agent: string`

        - `unauthenticated_email_address: optional string or null`

          format: email

      - `AnthropicActor object`

        - `type: optional "anthropic_actor"`

          default: anthropic_actor

        - `email_address: optional string or null`

          format: email

      - `SystemActor object`

        Automated background processing performed by Anthropic systems, acting
        without a user or customer credential.

        - `type: optional "system_actor"`

          default: system_actor

        - `service: optional string or null`

          Name of the automated process that performed the action, when known.

      - `AgentActor object`

        An agent acting under its own identity rather than a user's.

        - `type: optional "agent_actor"`

          default: agent_actor

        - `agent_id: string`

          The agent's ID, such as "cagt_01HX...".

      - `AdminAPIKeyActor object`

        - `type: optional "admin_api_key_actor"`

          default: admin_api_key_actor

        - `admin_api_key_id: string`

        - `ip_address: string`

        - `user_agent: string`

      - `ServiceAccountActor object`

        - `type: optional "service_account_actor"`

          default: service_account_actor

        - `ip_address: string`

        - `service_account_id: string`

        - `user_agent: string`

      - `ScimDirectorySyncActor object`

        - `type: optional "scim_directory_sync_actor"`

          default: scim_directory_sync_actor

        - `directory_id: string`

        - `workos_event_id: string`

        - `idp_connection_type: optional string or null`

      - `FederatedIdentityActor object`

        A federated external workload authenticated via a verified OIDC token.

        Carries the verified issuer, subject, and audience claims from the
        presented JWT.

        - `type: optional "federated_identity_actor"`

          default: federated_identity_actor

        - `issuer: string`

        - `subject: string`

        - `audience: optional array of string`

        - `ip_address: optional string or null`

        - `user_agent: optional string or null`

      - `FederatedActor object`

        An external identity asserted by a trusted provider — a cloud-provider
        gateway or a customer-registered federation issuer — acting without an
        Anthropic-provisioned account or service account.

        - `type: optional "federated_actor"`

          default: federated_actor

        - `provider: Aws or Azure or Gcp or Oidc`

          - `Aws object`

            Asserting party: the AWS account the organization is bound to.

            - `type: optional "aws"`

              default: aws

            - `account_id: string`

            - `signed_principal: string`

              The AWS-signed ARN of the IAM principal that requested the token.

          - `Azure object`

            Asserting party: the Azure subscription the organization is bound to.

            - `type: optional "azure"`

              default: azure

            - `subscription_id: string`

          - `Gcp object`

            Asserting party: the GCP project the organization is bound to.

            - `type: optional "gcp"`

              default: gcp

            - `project_number: string`

          - `Oidc object`

            Asserting party: a customer-registered OIDC federation issuer.

            - `type: optional "oidc"`

              default: oidc

            - `issuer: optional string or null`

              The federation issuer's URL. Null when the presented credential failed verification.

        - `ip_address: optional string or null`

        - `subject: optional string or null`

          The provider's verified identifier for the caller; its form depends on the provider.

        - `user_agent: optional string or null`

      - `AttestedDeviceActor object`

        An attested mobile device authenticated via Apple App Attest.

        - `type: optional "attested_device_actor"`

          default: attested_device_actor

        - `external_client_id: string`

        - `kid_hash: string`

        - `ip_address: optional string or null`

        - `user_agent: optional string or null`

    - `user_id: string`

    - `id: optional string`

      Unique identifier for the activity e.g. 'activity_abcd1234'

    - `created_at: optional string`

      When this activity occurred.

      format: date-time

    - `organization_id: optional string or null`

      Organization ID this activity is associated with

    - `organization_uuid: optional string or null`

      Organization UUID where the activity occurred. Null when the activity is not tied to an organization (for example, login and logout events or calls to the Compliance API).

    - `retained_by_another_directory: optional boolean or null`

      `true` if this deletion did not remove any of the user's organization memberships because another SCIM directory still lists the user. `null` or absent if it removed a membership, the user did not have any to remove, or this was not determined.

    - `retained_by_idp_connection_ids: optional array of string`

      The identity provider connections (e.g. "idpc_01Ab...") whose SCIM directories still list the user. Empty or absent unless `retained_by_another_directory` is `true`.

  - `ScimUserUpdated object`

    A SCIM user was updated.

    - `type: optional "scim_user_updated"`

      default: scim_user_updated

    - `actor: APIActor or UserActor or UnauthenticatedUserActor or 9 more`

      - `APIActor object`

        - `type: optional "api_actor"`

          default: api_actor

        - `api_key_id: string`

        - `ip_address: string`

        - `user_agent: string`

      - `UserActor object`

        - `type: optional "user_actor"`

          default: user_actor

        - `email_address: string`

          format: email

        - `ip_address: string`

        - `user_agent: string`

        - `user_id: string`

      - `UnauthenticatedUserActor object`

        - `type: optional "unauthenticated_user_actor"`

          default: unauthenticated_user_actor

        - `ip_address: string`

        - `user_agent: string`

        - `unauthenticated_email_address: optional string or null`

          format: email

      - `AnthropicActor object`

        - `type: optional "anthropic_actor"`

          default: anthropic_actor

        - `email_address: optional string or null`

          format: email

      - `SystemActor object`

        Automated background processing performed by Anthropic systems, acting
        without a user or customer credential.

        - `type: optional "system_actor"`

          default: system_actor

        - `service: optional string or null`

          Name of the automated process that performed the action, when known.

      - `AgentActor object`

        An agent acting under its own identity rather than a user's.

        - `type: optional "agent_actor"`

          default: agent_actor

        - `agent_id: string`

          The agent's ID, such as "cagt_01HX...".

      - `AdminAPIKeyActor object`

        - `type: optional "admin_api_key_actor"`

          default: admin_api_key_actor

        - `admin_api_key_id: string`

        - `ip_address: string`

        - `user_agent: string`

      - `ServiceAccountActor object`

        - `type: optional "service_account_actor"`

          default: service_account_actor

        - `ip_address: string`

        - `service_account_id: string`

        - `user_agent: string`

      - `ScimDirectorySyncActor object`

        - `type: optional "scim_directory_sync_actor"`

          default: scim_directory_sync_actor

        - `directory_id: string`

        - `workos_event_id: string`

        - `idp_connection_type: optional string or null`

      - `FederatedIdentityActor object`

        A federated external workload authenticated via a verified OIDC token.

        Carries the verified issuer, subject, and audience claims from the
        presented JWT.

        - `type: optional "federated_identity_actor"`

          default: federated_identity_actor

        - `issuer: string`

        - `subject: string`

        - `audience: optional array of string`

        - `ip_address: optional string or null`

        - `user_agent: optional string or null`

      - `FederatedActor object`

        An external identity asserted by a trusted provider — a cloud-provider
        gateway or a customer-registered federation issuer — acting without an
        Anthropic-provisioned account or service account.

        - `type: optional "federated_actor"`

          default: federated_actor

        - `provider: Aws or Azure or Gcp or Oidc`

          - `Aws object`

            Asserting party: the AWS account the organization is bound to.

            - `type: optional "aws"`

              default: aws

            - `account_id: string`

            - `signed_principal: string`

              The AWS-signed ARN of the IAM principal that requested the token.

          - `Azure object`

            Asserting party: the Azure subscription the organization is bound to.

            - `type: optional "azure"`

              default: azure

            - `subscription_id: string`

          - `Gcp object`

            Asserting party: the GCP project the organization is bound to.

            - `type: optional "gcp"`

              default: gcp

            - `project_number: string`

          - `Oidc object`

            Asserting party: a customer-registered OIDC federation issuer.

            - `type: optional "oidc"`

              default: oidc

            - `issuer: optional string or null`

              The federation issuer's URL. Null when the presented credential failed verification.

        - `ip_address: optional string or null`

        - `subject: optional string or null`

          The provider's verified identifier for the caller; its form depends on the provider.

        - `user_agent: optional string or null`

      - `AttestedDeviceActor object`

        An attested mobile device authenticated via Apple App Attest.

        - `type: optional "attested_device_actor"`

          default: attested_device_actor

        - `external_client_id: string`

        - `kid_hash: string`

        - `ip_address: optional string or null`

        - `user_agent: optional string or null`

    - `user_id: string`

    - `id: optional string`

      Unique identifier for the activity e.g. 'activity_abcd1234'

    - `created_at: optional string`

      When this activity occurred.

      format: date-time

    - `organization_id: optional string or null`

      Organization ID this activity is associated with

    - `organization_uuid: optional string or null`

      Organization UUID where the activity occurred. Null when the activity is not tied to an organization (for example, login and logout events or calls to the Compliance API).

  - `ScopedAPIKeyDeleted object`

    A scoped API key was deleted.

    - `type: optional "scoped_api_key_deleted"`

      default: scoped_api_key_deleted

    - `actor: APIActor or UserActor or UnauthenticatedUserActor or 9 more`

      - `APIActor object`

        - `type: optional "api_actor"`

          default: api_actor

        - `api_key_id: string`

        - `ip_address: string`

        - `user_agent: string`

      - `UserActor object`

        - `type: optional "user_actor"`

          default: user_actor

        - `email_address: string`

          format: email

        - `ip_address: string`

        - `user_agent: string`

        - `user_id: string`

      - `UnauthenticatedUserActor object`

        - `type: optional "unauthenticated_user_actor"`

          default: unauthenticated_user_actor

        - `ip_address: string`

        - `user_agent: string`

        - `unauthenticated_email_address: optional string or null`

          format: email

      - `AnthropicActor object`

        - `type: optional "anthropic_actor"`

          default: anthropic_actor

        - `email_address: optional string or null`

          format: email

      - `SystemActor object`

        Automated background processing performed by Anthropic systems, acting
        without a user or customer credential.

        - `type: optional "system_actor"`

          default: system_actor

        - `service: optional string or null`

          Name of the automated process that performed the action, when known.

      - `AgentActor object`

        An agent acting under its own identity rather than a user's.

        - `type: optional "agent_actor"`

          default: agent_actor

        - `agent_id: string`

          The agent's ID, such as "cagt_01HX...".

      - `AdminAPIKeyActor object`

        - `type: optional "admin_api_key_actor"`

          default: admin_api_key_actor

        - `admin_api_key_id: string`

        - `ip_address: string`

        - `user_agent: string`

      - `ServiceAccountActor object`

        - `type: optional "service_account_actor"`

          default: service_account_actor

        - `ip_address: string`

        - `service_account_id: string`

        - `user_agent: string`

      - `ScimDirectorySyncActor object`

        - `type: optional "scim_directory_sync_actor"`

          default: scim_directory_sync_actor

        - `directory_id: string`

        - `workos_event_id: string`

        - `idp_connection_type: optional string or null`

      - `FederatedIdentityActor object`

        A federated external workload authenticated via a verified OIDC token.

        Carries the verified issuer, subject, and audience claims from the
        presented JWT.

        - `type: optional "federated_identity_actor"`

          default: federated_identity_actor

        - `issuer: string`

        - `subject: string`

        - `audience: optional array of string`

        - `ip_address: optional string or null`

        - `user_agent: optional string or null`

      - `FederatedActor object`

        An external identity asserted by a trusted provider — a cloud-provider
        gateway or a customer-registered federation issuer — acting without an
        Anthropic-provisioned account or service account.

        - `type: optional "federated_actor"`

          default: federated_actor

        - `provider: Aws or Azure or Gcp or Oidc`

          - `Aws object`

            Asserting party: the AWS account the organization is bound to.

            - `type: optional "aws"`

              default: aws

            - `account_id: string`

            - `signed_principal: string`

              The AWS-signed ARN of the IAM principal that requested the token.

          - `Azure object`

            Asserting party: the Azure subscription the organization is bound to.

            - `type: optional "azure"`

              default: azure

            - `subscription_id: string`

          - `Gcp object`

            Asserting party: the GCP project the organization is bound to.

            - `type: optional "gcp"`

              default: gcp

            - `project_number: string`

          - `Oidc object`

            Asserting party: a customer-registered OIDC federation issuer.

            - `type: optional "oidc"`

              default: oidc

            - `issuer: optional string or null`

              The federation issuer's URL. Null when the presented credential failed verification.

        - `ip_address: optional string or null`

        - `subject: optional string or null`

          The provider's verified identifier for the caller; its form depends on the provider.

        - `user_agent: optional string or null`

      - `AttestedDeviceActor object`

        An attested mobile device authenticated via Apple App Attest.

        - `type: optional "attested_device_actor"`

          default: attested_device_actor

        - `external_client_id: string`

        - `kid_hash: string`

        - `ip_address: optional string or null`

        - `user_agent: optional string or null`

    - `api_key_id: string`

      Tagged ID of the deleted scoped API key

    - `api_key_name: string`

      Name of the deleted scoped API key

    - `id: optional string`

      Unique identifier for the activity e.g. 'activity_abcd1234'

    - `created_at: optional string`

      When this activity occurred.

      format: date-time

    - `organization_id: optional string or null`

      Organization ID this activity is associated with

    - `organization_uuid: optional string or null`

      Organization UUID where the activity occurred. Null when the activity is not tied to an organization (for example, login and logout events or calls to the Compliance API).

    - `scopes: optional array of string`

      Scopes the deleted key had

  - `ScopedAPIKeyUpdated object`

    A scoped API key was renamed or its activation state changed.

    - `type: optional "scoped_api_key_updated"`

      default: scoped_api_key_updated

    - `actor: APIActor or UserActor or UnauthenticatedUserActor or 9 more`

      - `APIActor object`

        - `type: optional "api_actor"`

          default: api_actor

        - `api_key_id: string`

        - `ip_address: string`

        - `user_agent: string`

      - `UserActor object`

        - `type: optional "user_actor"`

          default: user_actor

        - `email_address: string`

          format: email

        - `ip_address: string`

        - `user_agent: string`

        - `user_id: string`

      - `UnauthenticatedUserActor object`

        - `type: optional "unauthenticated_user_actor"`

          default: unauthenticated_user_actor

        - `ip_address: string`

        - `user_agent: string`

        - `unauthenticated_email_address: optional string or null`

          format: email

      - `AnthropicActor object`

        - `type: optional "anthropic_actor"`

          default: anthropic_actor

        - `email_address: optional string or null`

          format: email

      - `SystemActor object`

        Automated background processing performed by Anthropic systems, acting
        without a user or customer credential.

        - `type: optional "system_actor"`

          default: system_actor

        - `service: optional string or null`

          Name of the automated process that performed the action, when known.

      - `AgentActor object`

        An agent acting under its own identity rather than a user's.

        - `type: optional "agent_actor"`

          default: agent_actor

        - `agent_id: string`

          The agent's ID, such as "cagt_01HX...".

      - `AdminAPIKeyActor object`

        - `type: optional "admin_api_key_actor"`

          default: admin_api_key_actor

        - `admin_api_key_id: string`

        - `ip_address: string`

        - `user_agent: string`

      - `ServiceAccountActor object`

        - `type: optional "service_account_actor"`

          default: service_account_actor

        - `ip_address: string`

        - `service_account_id: string`

        - `user_agent: string`

      - `ScimDirectorySyncActor object`

        - `type: optional "scim_directory_sync_actor"`

          default: scim_directory_sync_actor

        - `directory_id: string`

        - `workos_event_id: string`

        - `idp_connection_type: optional string or null`

      - `FederatedIdentityActor object`

        A federated external workload authenticated via a verified OIDC token.

        Carries the verified issuer, subject, and audience claims from the
        presented JWT.

        - `type: optional "federated_identity_actor"`

          default: federated_identity_actor

        - `issuer: string`

        - `subject: string`

        - `audience: optional array of string`

        - `ip_address: optional string or null`

        - `user_agent: optional string or null`

      - `FederatedActor object`

        An external identity asserted by a trusted provider — a cloud-provider
        gateway or a customer-registered federation issuer — acting without an
        Anthropic-provisioned account or service account.

        - `type: optional "federated_actor"`

          default: federated_actor

        - `provider: Aws or Azure or Gcp or Oidc`

          - `Aws object`

            Asserting party: the AWS account the organization is bound to.

            - `type: optional "aws"`

              default: aws

            - `account_id: string`

            - `signed_principal: string`

              The AWS-signed ARN of the IAM principal that requested the token.

          - `Azure object`

            Asserting party: the Azure subscription the organization is bound to.

            - `type: optional "azure"`

              default: azure

            - `subscription_id: string`

          - `Gcp object`

            Asserting party: the GCP project the organization is bound to.

            - `type: optional "gcp"`

              default: gcp

            - `project_number: string`

          - `Oidc object`

            Asserting party: a customer-registered OIDC federation issuer.

            - `type: optional "oidc"`

              default: oidc

            - `issuer: optional string or null`

              The federation issuer's URL. Null when the presented credential failed verification.

        - `ip_address: optional string or null`

        - `subject: optional string or null`

          The provider's verified identifier for the caller; its form depends on the provider.

        - `user_agent: optional string or null`

      - `AttestedDeviceActor object`

        An attested mobile device authenticated via Apple App Attest.

        - `type: optional "attested_device_actor"`

          default: attested_device_actor

        - `external_client_id: string`

        - `kid_hash: string`

        - `ip_address: optional string or null`

        - `user_agent: optional string or null`

    - `api_key_id: string`

      Tagged ID of the updated scoped API key

    - `id: optional string`

      Unique identifier for the activity e.g. 'activity_abcd1234'

    - `created_at: optional string`

      When this activity occurred.

      format: date-time

    - `organization_id: optional string or null`

      Organization ID this activity is associated with

    - `organization_uuid: optional string or null`

      Organization UUID where the activity occurred. Null when the activity is not tied to an organization (for example, login and logout events or calls to the Compliance API).

    - `updates: optional array of object`

      The field-level changes applied in this update

      - `type: "activation_state" or "name" or "unspecified"`

        The scoped API key field that changed

        - `"activation_state"`

        - `"name"`

        - `"unspecified"`

      - `current_value: string`

        Field value immediately after this change

      - `previous_value: string`

        Field value immediately before this change

  - `SeatTierChangesCancelled object`

    Scheduled seat tier downgrades were cancelled.

    - `type: optional "seat_tier_changes_cancelled"`

      default: seat_tier_changes_cancelled

    - `actor: APIActor or UserActor or UnauthenticatedUserActor or 9 more`

      - `APIActor object`

        - `type: optional "api_actor"`

          default: api_actor

        - `api_key_id: string`

        - `ip_address: string`

        - `user_agent: string`

      - `UserActor object`

        - `type: optional "user_actor"`

          default: user_actor

        - `email_address: string`

          format: email

        - `ip_address: string`

        - `user_agent: string`

        - `user_id: string`

      - `UnauthenticatedUserActor object`

        - `type: optional "unauthenticated_user_actor"`

          default: unauthenticated_user_actor

        - `ip_address: string`

        - `user_agent: string`

        - `unauthenticated_email_address: optional string or null`

          format: email

      - `AnthropicActor object`

        - `type: optional "anthropic_actor"`

          default: anthropic_actor

        - `email_address: optional string or null`

          format: email

      - `SystemActor object`

        Automated background processing performed by Anthropic systems, acting
        without a user or customer credential.

        - `type: optional "system_actor"`

          default: system_actor

        - `service: optional string or null`

          Name of the automated process that performed the action, when known.

      - `AgentActor object`

        An agent acting under its own identity rather than a user's.

        - `type: optional "agent_actor"`

          default: agent_actor

        - `agent_id: string`

          The agent's ID, such as "cagt_01HX...".

      - `AdminAPIKeyActor object`

        - `type: optional "admin_api_key_actor"`

          default: admin_api_key_actor

        - `admin_api_key_id: string`

        - `ip_address: string`

        - `user_agent: string`

      - `ServiceAccountActor object`

        - `type: optional "service_account_actor"`

          default: service_account_actor

        - `ip_address: string`

        - `service_account_id: string`

        - `user_agent: string`

      - `ScimDirectorySyncActor object`

        - `type: optional "scim_directory_sync_actor"`

          default: scim_directory_sync_actor

        - `directory_id: string`

        - `workos_event_id: string`

        - `idp_connection_type: optional string or null`

      - `FederatedIdentityActor object`

        A federated external workload authenticated via a verified OIDC token.

        Carries the verified issuer, subject, and audience claims from the
        presented JWT.

        - `type: optional "federated_identity_actor"`

          default: federated_identity_actor

        - `issuer: string`

        - `subject: string`

        - `audience: optional array of string`

        - `ip_address: optional string or null`

        - `user_agent: optional string or null`

      - `FederatedActor object`

        An external identity asserted by a trusted provider — a cloud-provider
        gateway or a customer-registered federation issuer — acting without an
        Anthropic-provisioned account or service account.

        - `type: optional "federated_actor"`

          default: federated_actor

        - `provider: Aws or Azure or Gcp or Oidc`

          - `Aws object`

            Asserting party: the AWS account the organization is bound to.

            - `type: optional "aws"`

              default: aws

            - `account_id: string`

            - `signed_principal: string`

              The AWS-signed ARN of the IAM principal that requested the token.

          - `Azure object`

            Asserting party: the Azure subscription the organization is bound to.

            - `type: optional "azure"`

              default: azure

            - `subscription_id: string`

          - `Gcp object`

            Asserting party: the GCP project the organization is bound to.

            - `type: optional "gcp"`

              default: gcp

            - `project_number: string`

          - `Oidc object`

            Asserting party: a customer-registered OIDC federation issuer.

            - `type: optional "oidc"`

              default: oidc

            - `issuer: optional string or null`

              The federation issuer's URL. Null when the presented credential failed verification.

        - `ip_address: optional string or null`

        - `subject: optional string or null`

          The provider's verified identifier for the caller; its form depends on the provider.

        - `user_agent: optional string or null`

      - `AttestedDeviceActor object`

        An attested mobile device authenticated via Apple App Attest.

        - `type: optional "attested_device_actor"`

          default: attested_device_actor

        - `external_client_id: string`

        - `kid_hash: string`

        - `ip_address: optional string or null`

        - `user_agent: optional string or null`

    - `id: optional string`

      Unique identifier for the activity e.g. 'activity_abcd1234'

    - `created_at: optional string`

      When this activity occurred.

      format: date-time

    - `organization_id: optional string or null`

      Organization ID this activity is associated with

    - `organization_uuid: optional string or null`

      Organization UUID where the activity occurred. Null when the activity is not tied to an organization (for example, login and logout events or calls to the Compliance API).

  - `SeatTiersPurchased object`

    Seat tiers were purchased or upgraded on a subscription.

    - `type: optional "seat_tiers_purchased"`

      default: seat_tiers_purchased

    - `actor: APIActor or UserActor or UnauthenticatedUserActor or 9 more`

      - `APIActor object`

        - `type: optional "api_actor"`

          default: api_actor

        - `api_key_id: string`

        - `ip_address: string`

        - `user_agent: string`

      - `UserActor object`

        - `type: optional "user_actor"`

          default: user_actor

        - `email_address: string`

          format: email

        - `ip_address: string`

        - `user_agent: string`

        - `user_id: string`

      - `UnauthenticatedUserActor object`

        - `type: optional "unauthenticated_user_actor"`

          default: unauthenticated_user_actor

        - `ip_address: string`

        - `user_agent: string`

        - `unauthenticated_email_address: optional string or null`

          format: email

      - `AnthropicActor object`

        - `type: optional "anthropic_actor"`

          default: anthropic_actor

        - `email_address: optional string or null`

          format: email

      - `SystemActor object`

        Automated background processing performed by Anthropic systems, acting
        without a user or customer credential.

        - `type: optional "system_actor"`

          default: system_actor

        - `service: optional string or null`

          Name of the automated process that performed the action, when known.

      - `AgentActor object`

        An agent acting under its own identity rather than a user's.

        - `type: optional "agent_actor"`

          default: agent_actor

        - `agent_id: string`

          The agent's ID, such as "cagt_01HX...".

      - `AdminAPIKeyActor object`

        - `type: optional "admin_api_key_actor"`

          default: admin_api_key_actor

        - `admin_api_key_id: string`

        - `ip_address: string`

        - `user_agent: string`

      - `ServiceAccountActor object`

        - `type: optional "service_account_actor"`

          default: service_account_actor

        - `ip_address: string`

        - `service_account_id: string`

        - `user_agent: string`

      - `ScimDirectorySyncActor object`

        - `type: optional "scim_directory_sync_actor"`

          default: scim_directory_sync_actor

        - `directory_id: string`

        - `workos_event_id: string`

        - `idp_connection_type: optional string or null`

      - `FederatedIdentityActor object`

        A federated external workload authenticated via a verified OIDC token.

        Carries the verified issuer, subject, and audience claims from the
        presented JWT.

        - `type: optional "federated_identity_actor"`

          default: federated_identity_actor

        - `issuer: string`

        - `subject: string`

        - `audience: optional array of string`

        - `ip_address: optional string or null`

        - `user_agent: optional string or null`

      - `FederatedActor object`

        An external identity asserted by a trusted provider — a cloud-provider
        gateway or a customer-registered federation issuer — acting without an
        Anthropic-provisioned account or service account.

        - `type: optional "federated_actor"`

          default: federated_actor

        - `provider: Aws or Azure or Gcp or Oidc`

          - `Aws object`

            Asserting party: the AWS account the organization is bound to.

            - `type: optional "aws"`

              default: aws

            - `account_id: string`

            - `signed_principal: string`

              The AWS-signed ARN of the IAM principal that requested the token.

          - `Azure object`

            Asserting party: the Azure subscription the organization is bound to.

            - `type: optional "azure"`

              default: azure

            - `subscription_id: string`

          - `Gcp object`

            Asserting party: the GCP project the organization is bound to.

            - `type: optional "gcp"`

              default: gcp

            - `project_number: string`

          - `Oidc object`

            Asserting party: a customer-registered OIDC federation issuer.

            - `type: optional "oidc"`

              default: oidc

            - `issuer: optional string or null`

              The federation issuer's URL. Null when the presented credential failed verification.

        - `ip_address: optional string or null`

        - `subject: optional string or null`

          The provider's verified identifier for the caller; its form depends on the provider.

        - `user_agent: optional string or null`

      - `AttestedDeviceActor object`

        An attested mobile device authenticated via Apple App Attest.

        - `type: optional "attested_device_actor"`

          default: attested_device_actor

        - `external_client_id: string`

        - `kid_hash: string`

        - `ip_address: optional string or null`

        - `user_agent: optional string or null`

    - `id: optional string`

      Unique identifier for the activity e.g. 'activity_abcd1234'

    - `created_at: optional string`

      When this activity occurred.

      format: date-time

    - `item_allocations: optional map[number] or null`

      Desired seat tier allocations (item type to quantity).

    - `organization_id: optional string or null`

      Organization ID this activity is associated with

    - `organization_uuid: optional string or null`

      Organization UUID where the activity occurred. Null when the activity is not tied to an organization (for example, login and logout events or calls to the Compliance API).

  - `ServiceCreated object`

    Activity logged when an org service is explicitly created.

    - `type: optional "service_created"`

      default: service_created

    - `actor: APIActor or UserActor or UnauthenticatedUserActor or 9 more`

      - `APIActor object`

        - `type: optional "api_actor"`

          default: api_actor

        - `api_key_id: string`

        - `ip_address: string`

        - `user_agent: string`

      - `UserActor object`

        - `type: optional "user_actor"`

          default: user_actor

        - `email_address: string`

          format: email

        - `ip_address: string`

        - `user_agent: string`

        - `user_id: string`

      - `UnauthenticatedUserActor object`

        - `type: optional "unauthenticated_user_actor"`

          default: unauthenticated_user_actor

        - `ip_address: string`

        - `user_agent: string`

        - `unauthenticated_email_address: optional string or null`

          format: email

      - `AnthropicActor object`

        - `type: optional "anthropic_actor"`

          default: anthropic_actor

        - `email_address: optional string or null`

          format: email

      - `SystemActor object`

        Automated background processing performed by Anthropic systems, acting
        without a user or customer credential.

        - `type: optional "system_actor"`

          default: system_actor

        - `service: optional string or null`

          Name of the automated process that performed the action, when known.

      - `AgentActor object`

        An agent acting under its own identity rather than a user's.

        - `type: optional "agent_actor"`

          default: agent_actor

        - `agent_id: string`

          The agent's ID, such as "cagt_01HX...".

      - `AdminAPIKeyActor object`

        - `type: optional "admin_api_key_actor"`

          default: admin_api_key_actor

        - `admin_api_key_id: string`

        - `ip_address: string`

        - `user_agent: string`

      - `ServiceAccountActor object`

        - `type: optional "service_account_actor"`

          default: service_account_actor

        - `ip_address: string`

        - `service_account_id: string`

        - `user_agent: string`

      - `ScimDirectorySyncActor object`

        - `type: optional "scim_directory_sync_actor"`

          default: scim_directory_sync_actor

        - `directory_id: string`

        - `workos_event_id: string`

        - `idp_connection_type: optional string or null`

      - `FederatedIdentityActor object`

        A federated external workload authenticated via a verified OIDC token.

        Carries the verified issuer, subject, and audience claims from the
        presented JWT.

        - `type: optional "federated_identity_actor"`

          default: federated_identity_actor

        - `issuer: string`

        - `subject: string`

        - `audience: optional array of string`

        - `ip_address: optional string or null`

        - `user_agent: optional string or null`

      - `FederatedActor object`

        An external identity asserted by a trusted provider — a cloud-provider
        gateway or a customer-registered federation issuer — acting without an
        Anthropic-provisioned account or service account.

        - `type: optional "federated_actor"`

          default: federated_actor

        - `provider: Aws or Azure or Gcp or Oidc`

          - `Aws object`

            Asserting party: the AWS account the organization is bound to.

            - `type: optional "aws"`

              default: aws

            - `account_id: string`

            - `signed_principal: string`

              The AWS-signed ARN of the IAM principal that requested the token.

          - `Azure object`

            Asserting party: the Azure subscription the organization is bound to.

            - `type: optional "azure"`

              default: azure

            - `subscription_id: string`

          - `Gcp object`

            Asserting party: the GCP project the organization is bound to.

            - `type: optional "gcp"`

              default: gcp

            - `project_number: string`

          - `Oidc object`

            Asserting party: a customer-registered OIDC federation issuer.

            - `type: optional "oidc"`

              default: oidc

            - `issuer: optional string or null`

              The federation issuer's URL. Null when the presented credential failed verification.

        - `ip_address: optional string or null`

        - `subject: optional string or null`

          The provider's verified identifier for the caller; its form depends on the provider.

        - `user_agent: optional string or null`

      - `AttestedDeviceActor object`

        An attested mobile device authenticated via Apple App Attest.

        - `type: optional "attested_device_actor"`

          default: attested_device_actor

        - `external_client_id: string`

        - `kid_hash: string`

        - `ip_address: optional string or null`

        - `user_agent: optional string or null`

    - `service_name: string`

      The org service name (e.g., 'external:my-service')

    - `id: optional string`

      Unique identifier for the activity e.g. 'activity_abcd1234'

    - `created_at: optional string`

      When this activity occurred.

      format: date-time

    - `organization_id: optional string or null`

      Organization ID this activity is associated with

    - `organization_uuid: optional string or null`

      Organization UUID where the activity occurred. Null when the activity is not tied to an organization (for example, login and logout events or calls to the Compliance API).

  - `ServiceDeleted object`

    Activity logged when an org service is deleted.

    - `type: optional "service_deleted"`

      default: service_deleted

    - `actor: APIActor or UserActor or UnauthenticatedUserActor or 9 more`

      - `APIActor object`

        - `type: optional "api_actor"`

          default: api_actor

        - `api_key_id: string`

        - `ip_address: string`

        - `user_agent: string`

      - `UserActor object`

        - `type: optional "user_actor"`

          default: user_actor

        - `email_address: string`

          format: email

        - `ip_address: string`

        - `user_agent: string`

        - `user_id: string`

      - `UnauthenticatedUserActor object`

        - `type: optional "unauthenticated_user_actor"`

          default: unauthenticated_user_actor

        - `ip_address: string`

        - `user_agent: string`

        - `unauthenticated_email_address: optional string or null`

          format: email

      - `AnthropicActor object`

        - `type: optional "anthropic_actor"`

          default: anthropic_actor

        - `email_address: optional string or null`

          format: email

      - `SystemActor object`

        Automated background processing performed by Anthropic systems, acting
        without a user or customer credential.

        - `type: optional "system_actor"`

          default: system_actor

        - `service: optional string or null`

          Name of the automated process that performed the action, when known.

      - `AgentActor object`

        An agent acting under its own identity rather than a user's.

        - `type: optional "agent_actor"`

          default: agent_actor

        - `agent_id: string`

          The agent's ID, such as "cagt_01HX...".

      - `AdminAPIKeyActor object`

        - `type: optional "admin_api_key_actor"`

          default: admin_api_key_actor

        - `admin_api_key_id: string`

        - `ip_address: string`

        - `user_agent: string`

      - `ServiceAccountActor object`

        - `type: optional "service_account_actor"`

          default: service_account_actor

        - `ip_address: string`

        - `service_account_id: string`

        - `user_agent: string`

      - `ScimDirectorySyncActor object`

        - `type: optional "scim_directory_sync_actor"`

          default: scim_directory_sync_actor

        - `directory_id: string`

        - `workos_event_id: string`

        - `idp_connection_type: optional string or null`

      - `FederatedIdentityActor object`

        A federated external workload authenticated via a verified OIDC token.

        Carries the verified issuer, subject, and audience claims from the
        presented JWT.

        - `type: optional "federated_identity_actor"`

          default: federated_identity_actor

        - `issuer: string`

        - `subject: string`

        - `audience: optional array of string`

        - `ip_address: optional string or null`

        - `user_agent: optional string or null`

      - `FederatedActor object`

        An external identity asserted by a trusted provider — a cloud-provider
        gateway or a customer-registered federation issuer — acting without an
        Anthropic-provisioned account or service account.

        - `type: optional "federated_actor"`

          default: federated_actor

        - `provider: Aws or Azure or Gcp or Oidc`

          - `Aws object`

            Asserting party: the AWS account the organization is bound to.

            - `type: optional "aws"`

              default: aws

            - `account_id: string`

            - `signed_principal: string`

              The AWS-signed ARN of the IAM principal that requested the token.

          - `Azure object`

            Asserting party: the Azure subscription the organization is bound to.

            - `type: optional "azure"`

              default: azure

            - `subscription_id: string`

          - `Gcp object`

            Asserting party: the GCP project the organization is bound to.

            - `type: optional "gcp"`

              default: gcp

            - `project_number: string`

          - `Oidc object`

            Asserting party: a customer-registered OIDC federation issuer.

            - `type: optional "oidc"`

              default: oidc

            - `issuer: optional string or null`

              The federation issuer's URL. Null when the presented credential failed verification.

        - `ip_address: optional string or null`

        - `subject: optional string or null`

          The provider's verified identifier for the caller; its form depends on the provider.

        - `user_agent: optional string or null`

      - `AttestedDeviceActor object`

        An attested mobile device authenticated via Apple App Attest.

        - `type: optional "attested_device_actor"`

          default: attested_device_actor

        - `external_client_id: string`

        - `kid_hash: string`

        - `ip_address: optional string or null`

        - `user_agent: optional string or null`

    - `service_name: string`

      The org service name (e.g., 'external:my-service')

    - `id: optional string`

      Unique identifier for the activity e.g. 'activity_abcd1234'

    - `created_at: optional string`

      When this activity occurred.

      format: date-time

    - `organization_id: optional string or null`

      Organization ID this activity is associated with

    - `organization_uuid: optional string or null`

      Organization UUID where the activity occurred. Null when the activity is not tied to an organization (for example, login and logout events or calls to the Compliance API).

  - `ServiceKeyCreated object`

    Activity logged when a new org service key is created.

    - `type: optional "service_key_created"`

      default: service_key_created

    - `actor: APIActor or UserActor or UnauthenticatedUserActor or 9 more`

      - `APIActor object`

        - `type: optional "api_actor"`

          default: api_actor

        - `api_key_id: string`

        - `ip_address: string`

        - `user_agent: string`

      - `UserActor object`

        - `type: optional "user_actor"`

          default: user_actor

        - `email_address: string`

          format: email

        - `ip_address: string`

        - `user_agent: string`

        - `user_id: string`

      - `UnauthenticatedUserActor object`

        - `type: optional "unauthenticated_user_actor"`

          default: unauthenticated_user_actor

        - `ip_address: string`

        - `user_agent: string`

        - `unauthenticated_email_address: optional string or null`

          format: email

      - `AnthropicActor object`

        - `type: optional "anthropic_actor"`

          default: anthropic_actor

        - `email_address: optional string or null`

          format: email

      - `SystemActor object`

        Automated background processing performed by Anthropic systems, acting
        without a user or customer credential.

        - `type: optional "system_actor"`

          default: system_actor

        - `service: optional string or null`

          Name of the automated process that performed the action, when known.

      - `AgentActor object`

        An agent acting under its own identity rather than a user's.

        - `type: optional "agent_actor"`

          default: agent_actor

        - `agent_id: string`

          The agent's ID, such as "cagt_01HX...".

      - `AdminAPIKeyActor object`

        - `type: optional "admin_api_key_actor"`

          default: admin_api_key_actor

        - `admin_api_key_id: string`

        - `ip_address: string`

        - `user_agent: string`

      - `ServiceAccountActor object`

        - `type: optional "service_account_actor"`

          default: service_account_actor

        - `ip_address: string`

        - `service_account_id: string`

        - `user_agent: string`

      - `ScimDirectorySyncActor object`

        - `type: optional "scim_directory_sync_actor"`

          default: scim_directory_sync_actor

        - `directory_id: string`

        - `workos_event_id: string`

        - `idp_connection_type: optional string or null`

      - `FederatedIdentityActor object`

        A federated external workload authenticated via a verified OIDC token.

        Carries the verified issuer, subject, and audience claims from the
        presented JWT.

        - `type: optional "federated_identity_actor"`

          default: federated_identity_actor

        - `issuer: string`

        - `subject: string`

        - `audience: optional array of string`

        - `ip_address: optional string or null`

        - `user_agent: optional string or null`

      - `FederatedActor object`

        An external identity asserted by a trusted provider — a cloud-provider
        gateway or a customer-registered federation issuer — acting without an
        Anthropic-provisioned account or service account.

        - `type: optional "federated_actor"`

          default: federated_actor

        - `provider: Aws or Azure or Gcp or Oidc`

          - `Aws object`

            Asserting party: the AWS account the organization is bound to.

            - `type: optional "aws"`

              default: aws

            - `account_id: string`

            - `signed_principal: string`

              The AWS-signed ARN of the IAM principal that requested the token.

          - `Azure object`

            Asserting party: the Azure subscription the organization is bound to.

            - `type: optional "azure"`

              default: azure

            - `subscription_id: string`

          - `Gcp object`

            Asserting party: the GCP project the organization is bound to.

            - `type: optional "gcp"`

              default: gcp

            - `project_number: string`

          - `Oidc object`

            Asserting party: a customer-registered OIDC federation issuer.

            - `type: optional "oidc"`

              default: oidc

            - `issuer: optional string or null`

              The federation issuer's URL. Null when the presented credential failed verification.

        - `ip_address: optional string or null`

        - `subject: optional string or null`

          The provider's verified identifier for the caller; its form depends on the provider.

        - `user_agent: optional string or null`

      - `AttestedDeviceActor object`

        An attested mobile device authenticated via Apple App Attest.

        - `type: optional "attested_device_actor"`

          default: attested_device_actor

        - `external_client_id: string`

        - `kid_hash: string`

        - `ip_address: optional string or null`

        - `user_agent: optional string or null`

    - `is_service_created: boolean`

      Whether the org service was implicitly created in this request

    - `key_name: string`

      The human-readable name of the key

    - `service_name: string`

      The service name this key belongs to

    - `id: optional string`

      Unique identifier for the activity e.g. 'activity_abcd1234'

    - `created_at: optional string`

      When this activity occurred.

      format: date-time

    - `organization_id: optional string or null`

      Organization ID this activity is associated with

    - `organization_uuid: optional string or null`

      Organization UUID where the activity occurred. Null when the activity is not tied to an organization (for example, login and logout events or calls to the Compliance API).

    - `scopes: optional array of string`

      The scopes granted to this service key

    - `service_key_id: optional string or null`

      The ID of the created service key

  - `ServiceKeyRevoked object`

    Activity logged when an org service key is revoked.

    - `type: optional "service_key_revoked"`

      default: service_key_revoked

    - `actor: APIActor or UserActor or UnauthenticatedUserActor or 9 more`

      - `APIActor object`

        - `type: optional "api_actor"`

          default: api_actor

        - `api_key_id: string`

        - `ip_address: string`

        - `user_agent: string`

      - `UserActor object`

        - `type: optional "user_actor"`

          default: user_actor

        - `email_address: string`

          format: email

        - `ip_address: string`

        - `user_agent: string`

        - `user_id: string`

      - `UnauthenticatedUserActor object`

        - `type: optional "unauthenticated_user_actor"`

          default: unauthenticated_user_actor

        - `ip_address: string`

        - `user_agent: string`

        - `unauthenticated_email_address: optional string or null`

          format: email

      - `AnthropicActor object`

        - `type: optional "anthropic_actor"`

          default: anthropic_actor

        - `email_address: optional string or null`

          format: email

      - `SystemActor object`

        Automated background processing performed by Anthropic systems, acting
        without a user or customer credential.

        - `type: optional "system_actor"`

          default: system_actor

        - `service: optional string or null`

          Name of the automated process that performed the action, when known.

      - `AgentActor object`

        An agent acting under its own identity rather than a user's.

        - `type: optional "agent_actor"`

          default: agent_actor

        - `agent_id: string`

          The agent's ID, such as "cagt_01HX...".

      - `AdminAPIKeyActor object`

        - `type: optional "admin_api_key_actor"`

          default: admin_api_key_actor

        - `admin_api_key_id: string`

        - `ip_address: string`

        - `user_agent: string`

      - `ServiceAccountActor object`

        - `type: optional "service_account_actor"`

          default: service_account_actor

        - `ip_address: string`

        - `service_account_id: string`

        - `user_agent: string`

      - `ScimDirectorySyncActor object`

        - `type: optional "scim_directory_sync_actor"`

          default: scim_directory_sync_actor

        - `directory_id: string`

        - `workos_event_id: string`

        - `idp_connection_type: optional string or null`

      - `FederatedIdentityActor object`

        A federated external workload authenticated via a verified OIDC token.

        Carries the verified issuer, subject, and audience claims from the
        presented JWT.

        - `type: optional "federated_identity_actor"`

          default: federated_identity_actor

        - `issuer: string`

        - `subject: string`

        - `audience: optional array of string`

        - `ip_address: optional string or null`

        - `user_agent: optional string or null`

      - `FederatedActor object`

        An external identity asserted by a trusted provider — a cloud-provider
        gateway or a customer-registered federation issuer — acting without an
        Anthropic-provisioned account or service account.

        - `type: optional "federated_actor"`

          default: federated_actor

        - `provider: Aws or Azure or Gcp or Oidc`

          - `Aws object`

            Asserting party: the AWS account the organization is bound to.

            - `type: optional "aws"`

              default: aws

            - `account_id: string`

            - `signed_principal: string`

              The AWS-signed ARN of the IAM principal that requested the token.

          - `Azure object`

            Asserting party: the Azure subscription the organization is bound to.

            - `type: optional "azure"`

              default: azure

            - `subscription_id: string`

          - `Gcp object`

            Asserting party: the GCP project the organization is bound to.

            - `type: optional "gcp"`

              default: gcp

            - `project_number: string`

          - `Oidc object`

            Asserting party: a customer-registered OIDC federation issuer.

            - `type: optional "oidc"`

              default: oidc

            - `issuer: optional string or null`

              The federation issuer's URL. Null when the presented credential failed verification.

        - `ip_address: optional string or null`

        - `subject: optional string or null`

          The provider's verified identifier for the caller; its form depends on the provider.

        - `user_agent: optional string or null`

      - `AttestedDeviceActor object`

        An attested mobile device authenticated via Apple App Attest.

        - `type: optional "attested_device_actor"`

          default: attested_device_actor

        - `external_client_id: string`

        - `kid_hash: string`

        - `ip_address: optional string or null`

        - `user_agent: optional string or null`

    - `service_key_id: string`

      The tagged ID of the revoked service key

    - `service_name: string`

      The service name this key belongs to

    - `id: optional string`

      Unique identifier for the activity e.g. 'activity_abcd1234'

    - `created_at: optional string`

      When this activity occurred.

      format: date-time

    - `organization_id: optional string or null`

      Organization ID this activity is associated with

    - `organization_uuid: optional string or null`

      Organization UUID where the activity occurred. Null when the activity is not tied to an organization (for example, login and logout events or calls to the Compliance API).

  - `SessionRevoked object`

    User revoked a specific session.

    - `type: optional "session_revoked"`

      default: session_revoked

    - `actor: APIActor or UserActor or UnauthenticatedUserActor or 9 more`

      - `APIActor object`

        - `type: optional "api_actor"`

          default: api_actor

        - `api_key_id: string`

        - `ip_address: string`

        - `user_agent: string`

      - `UserActor object`

        - `type: optional "user_actor"`

          default: user_actor

        - `email_address: string`

          format: email

        - `ip_address: string`

        - `user_agent: string`

        - `user_id: string`

      - `UnauthenticatedUserActor object`

        - `type: optional "unauthenticated_user_actor"`

          default: unauthenticated_user_actor

        - `ip_address: string`

        - `user_agent: string`

        - `unauthenticated_email_address: optional string or null`

          format: email

      - `AnthropicActor object`

        - `type: optional "anthropic_actor"`

          default: anthropic_actor

        - `email_address: optional string or null`

          format: email

      - `SystemActor object`

        Automated background processing performed by Anthropic systems, acting
        without a user or customer credential.

        - `type: optional "system_actor"`

          default: system_actor

        - `service: optional string or null`

          Name of the automated process that performed the action, when known.

      - `AgentActor object`

        An agent acting under its own identity rather than a user's.

        - `type: optional "agent_actor"`

          default: agent_actor

        - `agent_id: string`

          The agent's ID, such as "cagt_01HX...".

      - `AdminAPIKeyActor object`

        - `type: optional "admin_api_key_actor"`

          default: admin_api_key_actor

        - `admin_api_key_id: string`

        - `ip_address: string`

        - `user_agent: string`

      - `ServiceAccountActor object`

        - `type: optional "service_account_actor"`

          default: service_account_actor

        - `ip_address: string`

        - `service_account_id: string`

        - `user_agent: string`

      - `ScimDirectorySyncActor object`

        - `type: optional "scim_directory_sync_actor"`

          default: scim_directory_sync_actor

        - `directory_id: string`

        - `workos_event_id: string`

        - `idp_connection_type: optional string or null`

      - `FederatedIdentityActor object`

        A federated external workload authenticated via a verified OIDC token.

        Carries the verified issuer, subject, and audience claims from the
        presented JWT.

        - `type: optional "federated_identity_actor"`

          default: federated_identity_actor

        - `issuer: string`

        - `subject: string`

        - `audience: optional array of string`

        - `ip_address: optional string or null`

        - `user_agent: optional string or null`

      - `FederatedActor object`

        An external identity asserted by a trusted provider — a cloud-provider
        gateway or a customer-registered federation issuer — acting without an
        Anthropic-provisioned account or service account.

        - `type: optional "federated_actor"`

          default: federated_actor

        - `provider: Aws or Azure or Gcp or Oidc`

          - `Aws object`

            Asserting party: the AWS account the organization is bound to.

            - `type: optional "aws"`

              default: aws

            - `account_id: string`

            - `signed_principal: string`

              The AWS-signed ARN of the IAM principal that requested the token.

          - `Azure object`

            Asserting party: the Azure subscription the organization is bound to.

            - `type: optional "azure"`

              default: azure

            - `subscription_id: string`

          - `Gcp object`

            Asserting party: the GCP project the organization is bound to.

            - `type: optional "gcp"`

              default: gcp

            - `project_number: string`

          - `Oidc object`

            Asserting party: a customer-registered OIDC federation issuer.

            - `type: optional "oidc"`

              default: oidc

            - `issuer: optional string or null`

              The federation issuer's URL. Null when the presented credential failed verification.

        - `ip_address: optional string or null`

        - `subject: optional string or null`

          The provider's verified identifier for the caller; its form depends on the provider.

        - `user_agent: optional string or null`

      - `AttestedDeviceActor object`

        An attested mobile device authenticated via Apple App Attest.

        - `type: optional "attested_device_actor"`

          default: attested_device_actor

        - `external_client_id: string`

        - `kid_hash: string`

        - `ip_address: optional string or null`

        - `user_agent: optional string or null`

    - `id: optional string`

      Unique identifier for the activity e.g. 'activity_abcd1234'

    - `created_at: optional string`

      When this activity occurred.

      format: date-time

    - `organization_id: optional string or null`

      Organization ID this activity is associated with

    - `organization_uuid: optional string or null`

      Organization UUID where the activity occurred. Null when the activity is not tied to an organization (for example, login and logout events or calls to the Compliance API).

  - `SessionShareAccessed object`

    Session share was accessed.

    - `type: optional "session_share_accessed"`

      default: session_share_accessed

    - `actor: APIActor or UserActor or UnauthenticatedUserActor or 9 more`

      - `APIActor object`

        - `type: optional "api_actor"`

          default: api_actor

        - `api_key_id: string`

        - `ip_address: string`

        - `user_agent: string`

      - `UserActor object`

        - `type: optional "user_actor"`

          default: user_actor

        - `email_address: string`

          format: email

        - `ip_address: string`

        - `user_agent: string`

        - `user_id: string`

      - `UnauthenticatedUserActor object`

        - `type: optional "unauthenticated_user_actor"`

          default: unauthenticated_user_actor

        - `ip_address: string`

        - `user_agent: string`

        - `unauthenticated_email_address: optional string or null`

          format: email

      - `AnthropicActor object`

        - `type: optional "anthropic_actor"`

          default: anthropic_actor

        - `email_address: optional string or null`

          format: email

      - `SystemActor object`

        Automated background processing performed by Anthropic systems, acting
        without a user or customer credential.

        - `type: optional "system_actor"`

          default: system_actor

        - `service: optional string or null`

          Name of the automated process that performed the action, when known.

      - `AgentActor object`

        An agent acting under its own identity rather than a user's.

        - `type: optional "agent_actor"`

          default: agent_actor

        - `agent_id: string`

          The agent's ID, such as "cagt_01HX...".

      - `AdminAPIKeyActor object`

        - `type: optional "admin_api_key_actor"`

          default: admin_api_key_actor

        - `admin_api_key_id: string`

        - `ip_address: string`

        - `user_agent: string`

      - `ServiceAccountActor object`

        - `type: optional "service_account_actor"`

          default: service_account_actor

        - `ip_address: string`

        - `service_account_id: string`

        - `user_agent: string`

      - `ScimDirectorySyncActor object`

        - `type: optional "scim_directory_sync_actor"`

          default: scim_directory_sync_actor

        - `directory_id: string`

        - `workos_event_id: string`

        - `idp_connection_type: optional string or null`

      - `FederatedIdentityActor object`

        A federated external workload authenticated via a verified OIDC token.

        Carries the verified issuer, subject, and audience claims from the
        presented JWT.

        - `type: optional "federated_identity_actor"`

          default: federated_identity_actor

        - `issuer: string`

        - `subject: string`

        - `audience: optional array of string`

        - `ip_address: optional string or null`

        - `user_agent: optional string or null`

      - `FederatedActor object`

        An external identity asserted by a trusted provider — a cloud-provider
        gateway or a customer-registered federation issuer — acting without an
        Anthropic-provisioned account or service account.

        - `type: optional "federated_actor"`

          default: federated_actor

        - `provider: Aws or Azure or Gcp or Oidc`

          - `Aws object`

            Asserting party: the AWS account the organization is bound to.

            - `type: optional "aws"`

              default: aws

            - `account_id: string`

            - `signed_principal: string`

              The AWS-signed ARN of the IAM principal that requested the token.

          - `Azure object`

            Asserting party: the Azure subscription the organization is bound to.

            - `type: optional "azure"`

              default: azure

            - `subscription_id: string`

          - `Gcp object`

            Asserting party: the GCP project the organization is bound to.

            - `type: optional "gcp"`

              default: gcp

            - `project_number: string`

          - `Oidc object`

            Asserting party: a customer-registered OIDC federation issuer.

            - `type: optional "oidc"`

              default: oidc

            - `issuer: optional string or null`

              The federation issuer's URL. Null when the presented credential failed verification.

        - `ip_address: optional string or null`

        - `subject: optional string or null`

          The provider's verified identifier for the caller; its form depends on the provider.

        - `user_agent: optional string or null`

      - `AttestedDeviceActor object`

        An attested mobile device authenticated via Apple App Attest.

        - `type: optional "attested_device_actor"`

          default: attested_device_actor

        - `external_client_id: string`

        - `kid_hash: string`

        - `ip_address: optional string or null`

        - `user_agent: optional string or null`

    - `id: optional string`

      Unique identifier for the activity e.g. 'activity_abcd1234'

    - `created_at: optional string`

      When this activity occurred.

      format: date-time

    - `organization_id: optional string or null`

      Organization ID this activity is associated with

    - `organization_uuid: optional string or null`

      Organization UUID where the activity occurred. Null when the activity is not tied to an organization (for example, login and logout events or calls to the Compliance API).

    - `share_id: optional string or null`

  - `SessionShareCreated object`

    Session share was created.

    - `type: optional "session_share_created"`

      default: session_share_created

    - `actor: APIActor or UserActor or UnauthenticatedUserActor or 9 more`

      - `APIActor object`

        - `type: optional "api_actor"`

          default: api_actor

        - `api_key_id: string`

        - `ip_address: string`

        - `user_agent: string`

      - `UserActor object`

        - `type: optional "user_actor"`

          default: user_actor

        - `email_address: string`

          format: email

        - `ip_address: string`

        - `user_agent: string`

        - `user_id: string`

      - `UnauthenticatedUserActor object`

        - `type: optional "unauthenticated_user_actor"`

          default: unauthenticated_user_actor

        - `ip_address: string`

        - `user_agent: string`

        - `unauthenticated_email_address: optional string or null`

          format: email

      - `AnthropicActor object`

        - `type: optional "anthropic_actor"`

          default: anthropic_actor

        - `email_address: optional string or null`

          format: email

      - `SystemActor object`

        Automated background processing performed by Anthropic systems, acting
        without a user or customer credential.

        - `type: optional "system_actor"`

          default: system_actor

        - `service: optional string or null`

          Name of the automated process that performed the action, when known.

      - `AgentActor object`

        An agent acting under its own identity rather than a user's.

        - `type: optional "agent_actor"`

          default: agent_actor

        - `agent_id: string`

          The agent's ID, such as "cagt_01HX...".

      - `AdminAPIKeyActor object`

        - `type: optional "admin_api_key_actor"`

          default: admin_api_key_actor

        - `admin_api_key_id: string`

        - `ip_address: string`

        - `user_agent: string`

      - `ServiceAccountActor object`

        - `type: optional "service_account_actor"`

          default: service_account_actor

        - `ip_address: string`

        - `service_account_id: string`

        - `user_agent: string`

      - `ScimDirectorySyncActor object`

        - `type: optional "scim_directory_sync_actor"`

          default: scim_directory_sync_actor

        - `directory_id: string`

        - `workos_event_id: string`

        - `idp_connection_type: optional string or null`

      - `FederatedIdentityActor object`

        A federated external workload authenticated via a verified OIDC token.

        Carries the verified issuer, subject, and audience claims from the
        presented JWT.

        - `type: optional "federated_identity_actor"`

          default: federated_identity_actor

        - `issuer: string`

        - `subject: string`

        - `audience: optional array of string`

        - `ip_address: optional string or null`

        - `user_agent: optional string or null`

      - `FederatedActor object`

        An external identity asserted by a trusted provider — a cloud-provider
        gateway or a customer-registered federation issuer — acting without an
        Anthropic-provisioned account or service account.

        - `type: optional "federated_actor"`

          default: federated_actor

        - `provider: Aws or Azure or Gcp or Oidc`

          - `Aws object`

            Asserting party: the AWS account the organization is bound to.

            - `type: optional "aws"`

              default: aws

            - `account_id: string`

            - `signed_principal: string`

              The AWS-signed ARN of the IAM principal that requested the token.

          - `Azure object`

            Asserting party: the Azure subscription the organization is bound to.

            - `type: optional "azure"`

              default: azure

            - `subscription_id: string`

          - `Gcp object`

            Asserting party: the GCP project the organization is bound to.

            - `type: optional "gcp"`

              default: gcp

            - `project_number: string`

          - `Oidc object`

            Asserting party: a customer-registered OIDC federation issuer.

            - `type: optional "oidc"`

              default: oidc

            - `issuer: optional string or null`

              The federation issuer's URL. Null when the presented credential failed verification.

        - `ip_address: optional string or null`

        - `subject: optional string or null`

          The provider's verified identifier for the caller; its form depends on the provider.

        - `user_agent: optional string or null`

      - `AttestedDeviceActor object`

        An attested mobile device authenticated via Apple App Attest.

        - `type: optional "attested_device_actor"`

          default: attested_device_actor

        - `external_client_id: string`

        - `kid_hash: string`

        - `ip_address: optional string or null`

        - `user_agent: optional string or null`

    - `id: optional string`

      Unique identifier for the activity e.g. 'activity_abcd1234'

    - `access_level: optional string or null`

      Access level granted for the share.

    - `created_at: optional string`

      When this activity occurred.

      format: date-time

    - `organization_id: optional string or null`

      Organization ID this activity is associated with

    - `organization_uuid: optional string or null`

      Organization UUID where the activity occurred. Null when the activity is not tied to an organization (for example, login and logout events or calls to the Compliance API).

    - `share_id: optional string or null`

  - `SessionShareRevoked object`

    Session share was revoked.

    - `type: optional "session_share_revoked"`

      default: session_share_revoked

    - `actor: APIActor or UserActor or UnauthenticatedUserActor or 9 more`

      - `APIActor object`

        - `type: optional "api_actor"`

          default: api_actor

        - `api_key_id: string`

        - `ip_address: string`

        - `user_agent: string`

      - `UserActor object`

        - `type: optional "user_actor"`

          default: user_actor

        - `email_address: string`

          format: email

        - `ip_address: string`

        - `user_agent: string`

        - `user_id: string`

      - `UnauthenticatedUserActor object`

        - `type: optional "unauthenticated_user_actor"`

          default: unauthenticated_user_actor

        - `ip_address: string`

        - `user_agent: string`

        - `unauthenticated_email_address: optional string or null`

          format: email

      - `AnthropicActor object`

        - `type: optional "anthropic_actor"`

          default: anthropic_actor

        - `email_address: optional string or null`

          format: email

      - `SystemActor object`

        Automated background processing performed by Anthropic systems, acting
        without a user or customer credential.

        - `type: optional "system_actor"`

          default: system_actor

        - `service: optional string or null`

          Name of the automated process that performed the action, when known.

      - `AgentActor object`

        An agent acting under its own identity rather than a user's.

        - `type: optional "agent_actor"`

          default: agent_actor

        - `agent_id: string`

          The agent's ID, such as "cagt_01HX...".

      - `AdminAPIKeyActor object`

        - `type: optional "admin_api_key_actor"`

          default: admin_api_key_actor

        - `admin_api_key_id: string`

        - `ip_address: string`

        - `user_agent: string`

      - `ServiceAccountActor object`

        - `type: optional "service_account_actor"`

          default: service_account_actor

        - `ip_address: string`

        - `service_account_id: string`

        - `user_agent: string`

      - `ScimDirectorySyncActor object`

        - `type: optional "scim_directory_sync_actor"`

          default: scim_directory_sync_actor

        - `directory_id: string`

        - `workos_event_id: string`

        - `idp_connection_type: optional string or null`

      - `FederatedIdentityActor object`

        A federated external workload authenticated via a verified OIDC token.

        Carries the verified issuer, subject, and audience claims from the
        presented JWT.

        - `type: optional "federated_identity_actor"`

          default: federated_identity_actor

        - `issuer: string`

        - `subject: string`

        - `audience: optional array of string`

        - `ip_address: optional string or null`

        - `user_agent: optional string or null`

      - `FederatedActor object`

        An external identity asserted by a trusted provider — a cloud-provider
        gateway or a customer-registered federation issuer — acting without an
        Anthropic-provisioned account or service account.

        - `type: optional "federated_actor"`

          default: federated_actor

        - `provider: Aws or Azure or Gcp or Oidc`

          - `Aws object`

            Asserting party: the AWS account the organization is bound to.

            - `type: optional "aws"`

              default: aws

            - `account_id: string`

            - `signed_principal: string`

              The AWS-signed ARN of the IAM principal that requested the token.

          - `Azure object`

            Asserting party: the Azure subscription the organization is bound to.

            - `type: optional "azure"`

              default: azure

            - `subscription_id: string`

          - `Gcp object`

            Asserting party: the GCP project the organization is bound to.

            - `type: optional "gcp"`

              default: gcp

            - `project_number: string`

          - `Oidc object`

            Asserting party: a customer-registered OIDC federation issuer.

            - `type: optional "oidc"`

              default: oidc

            - `issuer: optional string or null`

              The federation issuer's URL. Null when the presented credential failed verification.

        - `ip_address: optional string or null`

        - `subject: optional string or null`

          The provider's verified identifier for the caller; its form depends on the provider.

        - `user_agent: optional string or null`

      - `AttestedDeviceActor object`

        An attested mobile device authenticated via Apple App Attest.

        - `type: optional "attested_device_actor"`

          default: attested_device_actor

        - `external_client_id: string`

        - `kid_hash: string`

        - `ip_address: optional string or null`

        - `user_agent: optional string or null`

    - `id: optional string`

      Unique identifier for the activity e.g. 'activity_abcd1234'

    - `created_at: optional string`

      When this activity occurred.

      format: date-time

    - `organization_id: optional string or null`

      Organization ID this activity is associated with

    - `organization_uuid: optional string or null`

      Organization UUID where the activity occurred. Null when the activity is not tied to an organization (for example, login and logout events or calls to the Compliance API).

    - `reason: optional string or null`

      Why the share was revoked.

    - `share_id: optional string or null`

  - `ClaudeSkillCreated object`

    Skill was created.

    For a skill that works as a plugin, claude_plugin_created is recorded
    instead.

    - `type: optional "claude_skill_created"`

      default: claude_skill_created

    - `actor: APIActor or UserActor or UnauthenticatedUserActor or 9 more`

      - `APIActor object`

        - `type: optional "api_actor"`

          default: api_actor

        - `api_key_id: string`

        - `ip_address: string`

        - `user_agent: string`

      - `UserActor object`

        - `type: optional "user_actor"`

          default: user_actor

        - `email_address: string`

          format: email

        - `ip_address: string`

        - `user_agent: string`

        - `user_id: string`

      - `UnauthenticatedUserActor object`

        - `type: optional "unauthenticated_user_actor"`

          default: unauthenticated_user_actor

        - `ip_address: string`

        - `user_agent: string`

        - `unauthenticated_email_address: optional string or null`

          format: email

      - `AnthropicActor object`

        - `type: optional "anthropic_actor"`

          default: anthropic_actor

        - `email_address: optional string or null`

          format: email

      - `SystemActor object`

        Automated background processing performed by Anthropic systems, acting
        without a user or customer credential.

        - `type: optional "system_actor"`

          default: system_actor

        - `service: optional string or null`

          Name of the automated process that performed the action, when known.

      - `AgentActor object`

        An agent acting under its own identity rather than a user's.

        - `type: optional "agent_actor"`

          default: agent_actor

        - `agent_id: string`

          The agent's ID, such as "cagt_01HX...".

      - `AdminAPIKeyActor object`

        - `type: optional "admin_api_key_actor"`

          default: admin_api_key_actor

        - `admin_api_key_id: string`

        - `ip_address: string`

        - `user_agent: string`

      - `ServiceAccountActor object`

        - `type: optional "service_account_actor"`

          default: service_account_actor

        - `ip_address: string`

        - `service_account_id: string`

        - `user_agent: string`

      - `ScimDirectorySyncActor object`

        - `type: optional "scim_directory_sync_actor"`

          default: scim_directory_sync_actor

        - `directory_id: string`

        - `workos_event_id: string`

        - `idp_connection_type: optional string or null`

      - `FederatedIdentityActor object`

        A federated external workload authenticated via a verified OIDC token.

        Carries the verified issuer, subject, and audience claims from the
        presented JWT.

        - `type: optional "federated_identity_actor"`

          default: federated_identity_actor

        - `issuer: string`

        - `subject: string`

        - `audience: optional array of string`

        - `ip_address: optional string or null`

        - `user_agent: optional string or null`

      - `FederatedActor object`

        An external identity asserted by a trusted provider — a cloud-provider
        gateway or a customer-registered federation issuer — acting without an
        Anthropic-provisioned account or service account.

        - `type: optional "federated_actor"`

          default: federated_actor

        - `provider: Aws or Azure or Gcp or Oidc`

          - `Aws object`

            Asserting party: the AWS account the organization is bound to.

            - `type: optional "aws"`

              default: aws

            - `account_id: string`

            - `signed_principal: string`

              The AWS-signed ARN of the IAM principal that requested the token.

          - `Azure object`

            Asserting party: the Azure subscription the organization is bound to.

            - `type: optional "azure"`

              default: azure

            - `subscription_id: string`

          - `Gcp object`

            Asserting party: the GCP project the organization is bound to.

            - `type: optional "gcp"`

              default: gcp

            - `project_number: string`

          - `Oidc object`

            Asserting party: a customer-registered OIDC federation issuer.

            - `type: optional "oidc"`

              default: oidc

            - `issuer: optional string or null`

              The federation issuer's URL. Null when the presented credential failed verification.

        - `ip_address: optional string or null`

        - `subject: optional string or null`

          The provider's verified identifier for the caller; its form depends on the provider.

        - `user_agent: optional string or null`

      - `AttestedDeviceActor object`

        An attested mobile device authenticated via Apple App Attest.

        - `type: optional "attested_device_actor"`

          default: attested_device_actor

        - `external_client_id: string`

        - `kid_hash: string`

        - `ip_address: optional string or null`

        - `user_agent: optional string or null`

    - `id: optional string`

      Unique identifier for the activity e.g. 'activity_abcd1234'

    - `created_at: optional string`

      When this activity occurred.

      format: date-time

    - `organization_id: optional string or null`

      Organization ID this activity is associated with

    - `organization_uuid: optional string or null`

      Organization UUID where the activity occurred. Null when the activity is not tied to an organization (for example, login and logout events or calls to the Compliance API).

    - `owner_user_id: optional string or null`

      The member who owns the skill; unset for an organization-owned skill.

    - `scope: optional "organization" or "personal" or "unspecified" or null`

      Whether the skill is the member's own or the organization's.

      - `"organization"`

      - `"personal"`

      - `"unspecified"`

    - `skill_id: optional string or null`

    - `skill_name: optional string or null`

    - `skill_version: optional string or null`

      Version of the skill that was created.

  - `ClaudeSkillDeleted object`

    Skill was deleted.

    For a skill that works as a plugin, claude_plugin_deleted is recorded
    instead.

    - `type: optional "claude_skill_deleted"`

      default: claude_skill_deleted

    - `actor: APIActor or UserActor or UnauthenticatedUserActor or 9 more`

      - `APIActor object`

        - `type: optional "api_actor"`

          default: api_actor

        - `api_key_id: string`

        - `ip_address: string`

        - `user_agent: string`

      - `UserActor object`

        - `type: optional "user_actor"`

          default: user_actor

        - `email_address: string`

          format: email

        - `ip_address: string`

        - `user_agent: string`

        - `user_id: string`

      - `UnauthenticatedUserActor object`

        - `type: optional "unauthenticated_user_actor"`

          default: unauthenticated_user_actor

        - `ip_address: string`

        - `user_agent: string`

        - `unauthenticated_email_address: optional string or null`

          format: email

      - `AnthropicActor object`

        - `type: optional "anthropic_actor"`

          default: anthropic_actor

        - `email_address: optional string or null`

          format: email

      - `SystemActor object`

        Automated background processing performed by Anthropic systems, acting
        without a user or customer credential.

        - `type: optional "system_actor"`

          default: system_actor

        - `service: optional string or null`

          Name of the automated process that performed the action, when known.

      - `AgentActor object`

        An agent acting under its own identity rather than a user's.

        - `type: optional "agent_actor"`

          default: agent_actor

        - `agent_id: string`

          The agent's ID, such as "cagt_01HX...".

      - `AdminAPIKeyActor object`

        - `type: optional "admin_api_key_actor"`

          default: admin_api_key_actor

        - `admin_api_key_id: string`

        - `ip_address: string`

        - `user_agent: string`

      - `ServiceAccountActor object`

        - `type: optional "service_account_actor"`

          default: service_account_actor

        - `ip_address: string`

        - `service_account_id: string`

        - `user_agent: string`

      - `ScimDirectorySyncActor object`

        - `type: optional "scim_directory_sync_actor"`

          default: scim_directory_sync_actor

        - `directory_id: string`

        - `workos_event_id: string`

        - `idp_connection_type: optional string or null`

      - `FederatedIdentityActor object`

        A federated external workload authenticated via a verified OIDC token.

        Carries the verified issuer, subject, and audience claims from the
        presented JWT.

        - `type: optional "federated_identity_actor"`

          default: federated_identity_actor

        - `issuer: string`

        - `subject: string`

        - `audience: optional array of string`

        - `ip_address: optional string or null`

        - `user_agent: optional string or null`

      - `FederatedActor object`

        An external identity asserted by a trusted provider — a cloud-provider
        gateway or a customer-registered federation issuer — acting without an
        Anthropic-provisioned account or service account.

        - `type: optional "federated_actor"`

          default: federated_actor

        - `provider: Aws or Azure or Gcp or Oidc`

          - `Aws object`

            Asserting party: the AWS account the organization is bound to.

            - `type: optional "aws"`

              default: aws

            - `account_id: string`

            - `signed_principal: string`

              The AWS-signed ARN of the IAM principal that requested the token.

          - `Azure object`

            Asserting party: the Azure subscription the organization is bound to.

            - `type: optional "azure"`

              default: azure

            - `subscription_id: string`

          - `Gcp object`

            Asserting party: the GCP project the organization is bound to.

            - `type: optional "gcp"`

              default: gcp

            - `project_number: string`

          - `Oidc object`

            Asserting party: a customer-registered OIDC federation issuer.

            - `type: optional "oidc"`

              default: oidc

            - `issuer: optional string or null`

              The federation issuer's URL. Null when the presented credential failed verification.

        - `ip_address: optional string or null`

        - `subject: optional string or null`

          The provider's verified identifier for the caller; its form depends on the provider.

        - `user_agent: optional string or null`

      - `AttestedDeviceActor object`

        An attested mobile device authenticated via Apple App Attest.

        - `type: optional "attested_device_actor"`

          default: attested_device_actor

        - `external_client_id: string`

        - `kid_hash: string`

        - `ip_address: optional string or null`

        - `user_agent: optional string or null`

    - `id: optional string`

      Unique identifier for the activity e.g. 'activity_abcd1234'

    - `created_at: optional string`

      When this activity occurred.

      format: date-time

    - `deleted_version_ids: optional array of string`

    - `organization_id: optional string or null`

      Organization ID this activity is associated with

    - `organization_uuid: optional string or null`

      Organization UUID where the activity occurred. Null when the activity is not tied to an organization (for example, login and logout events or calls to the Compliance API).

    - `owner_user_id: optional string or null`

      The member who owns the skill; unset for an organization-owned skill.

    - `scope: optional "organization" or "personal" or "unspecified" or null`

      Whether the skill is the member's own or the organization's.

      - `"organization"`

      - `"personal"`

      - `"unspecified"`

    - `skill_id: optional string or null`

    - `skill_name: optional string or null`

    - `skill_version: optional string or null`

      Latest version of the skill when it was deleted.

    - `versions_deleted: optional number or null`

      Set when the deletion removed the skill's versions in the same request (the public API's cascading skill delete): one consolidated record of what went with the skill, reconcilable against earlier version-created records, rather than one version-deleted activity per row. versions_deleted is the exact count; deleted_version_ids lists at most the newest 1000 (truncated when versions_deleted exceeds its length).

  - `ClaudeSkillDisabled object`

    User disabled a skill for their account.

    For a skill that works as a plugin, claude_plugin_disabled is recorded
    instead.

    - `type: optional "claude_skill_disabled"`

      default: claude_skill_disabled

    - `actor: APIActor or UserActor or UnauthenticatedUserActor or 9 more`

      - `APIActor object`

        - `type: optional "api_actor"`

          default: api_actor

        - `api_key_id: string`

        - `ip_address: string`

        - `user_agent: string`

      - `UserActor object`

        - `type: optional "user_actor"`

          default: user_actor

        - `email_address: string`

          format: email

        - `ip_address: string`

        - `user_agent: string`

        - `user_id: string`

      - `UnauthenticatedUserActor object`

        - `type: optional "unauthenticated_user_actor"`

          default: unauthenticated_user_actor

        - `ip_address: string`

        - `user_agent: string`

        - `unauthenticated_email_address: optional string or null`

          format: email

      - `AnthropicActor object`

        - `type: optional "anthropic_actor"`

          default: anthropic_actor

        - `email_address: optional string or null`

          format: email

      - `SystemActor object`

        Automated background processing performed by Anthropic systems, acting
        without a user or customer credential.

        - `type: optional "system_actor"`

          default: system_actor

        - `service: optional string or null`

          Name of the automated process that performed the action, when known.

      - `AgentActor object`

        An agent acting under its own identity rather than a user's.

        - `type: optional "agent_actor"`

          default: agent_actor

        - `agent_id: string`

          The agent's ID, such as "cagt_01HX...".

      - `AdminAPIKeyActor object`

        - `type: optional "admin_api_key_actor"`

          default: admin_api_key_actor

        - `admin_api_key_id: string`

        - `ip_address: string`

        - `user_agent: string`

      - `ServiceAccountActor object`

        - `type: optional "service_account_actor"`

          default: service_account_actor

        - `ip_address: string`

        - `service_account_id: string`

        - `user_agent: string`

      - `ScimDirectorySyncActor object`

        - `type: optional "scim_directory_sync_actor"`

          default: scim_directory_sync_actor

        - `directory_id: string`

        - `workos_event_id: string`

        - `idp_connection_type: optional string or null`

      - `FederatedIdentityActor object`

        A federated external workload authenticated via a verified OIDC token.

        Carries the verified issuer, subject, and audience claims from the
        presented JWT.

        - `type: optional "federated_identity_actor"`

          default: federated_identity_actor

        - `issuer: string`

        - `subject: string`

        - `audience: optional array of string`

        - `ip_address: optional string or null`

        - `user_agent: optional string or null`

      - `FederatedActor object`

        An external identity asserted by a trusted provider — a cloud-provider
        gateway or a customer-registered federation issuer — acting without an
        Anthropic-provisioned account or service account.

        - `type: optional "federated_actor"`

          default: federated_actor

        - `provider: Aws or Azure or Gcp or Oidc`

          - `Aws object`

            Asserting party: the AWS account the organization is bound to.

            - `type: optional "aws"`

              default: aws

            - `account_id: string`

            - `signed_principal: string`

              The AWS-signed ARN of the IAM principal that requested the token.

          - `Azure object`

            Asserting party: the Azure subscription the organization is bound to.

            - `type: optional "azure"`

              default: azure

            - `subscription_id: string`

          - `Gcp object`

            Asserting party: the GCP project the organization is bound to.

            - `type: optional "gcp"`

              default: gcp

            - `project_number: string`

          - `Oidc object`

            Asserting party: a customer-registered OIDC federation issuer.

            - `type: optional "oidc"`

              default: oidc

            - `issuer: optional string or null`

              The federation issuer's URL. Null when the presented credential failed verification.

        - `ip_address: optional string or null`

        - `subject: optional string or null`

          The provider's verified identifier for the caller; its form depends on the provider.

        - `user_agent: optional string or null`

      - `AttestedDeviceActor object`

        An attested mobile device authenticated via Apple App Attest.

        - `type: optional "attested_device_actor"`

          default: attested_device_actor

        - `external_client_id: string`

        - `kid_hash: string`

        - `ip_address: optional string or null`

        - `user_agent: optional string or null`

    - `id: optional string`

      Unique identifier for the activity e.g. 'activity_abcd1234'

    - `created_at: optional string`

      When this activity occurred.

      format: date-time

    - `organization_id: optional string or null`

      Organization ID this activity is associated with

    - `organization_uuid: optional string or null`

      Organization UUID where the activity occurred. Null when the activity is not tied to an organization (for example, login and logout events or calls to the Compliance API).

    - `skill_id: optional string or null`

    - `skill_name: optional string or null`

  - `ClaudeSkillEnabled object`

    User enabled a skill for their account.

    For a skill that works as a plugin, claude_plugin_enabled is recorded
    instead.

    - `type: optional "claude_skill_enabled"`

      default: claude_skill_enabled

    - `actor: APIActor or UserActor or UnauthenticatedUserActor or 9 more`

      - `APIActor object`

        - `type: optional "api_actor"`

          default: api_actor

        - `api_key_id: string`

        - `ip_address: string`

        - `user_agent: string`

      - `UserActor object`

        - `type: optional "user_actor"`

          default: user_actor

        - `email_address: string`

          format: email

        - `ip_address: string`

        - `user_agent: string`

        - `user_id: string`

      - `UnauthenticatedUserActor object`

        - `type: optional "unauthenticated_user_actor"`

          default: unauthenticated_user_actor

        - `ip_address: string`

        - `user_agent: string`

        - `unauthenticated_email_address: optional string or null`

          format: email

      - `AnthropicActor object`

        - `type: optional "anthropic_actor"`

          default: anthropic_actor

        - `email_address: optional string or null`

          format: email

      - `SystemActor object`

        Automated background processing performed by Anthropic systems, acting
        without a user or customer credential.

        - `type: optional "system_actor"`

          default: system_actor

        - `service: optional string or null`

          Name of the automated process that performed the action, when known.

      - `AgentActor object`

        An agent acting under its own identity rather than a user's.

        - `type: optional "agent_actor"`

          default: agent_actor

        - `agent_id: string`

          The agent's ID, such as "cagt_01HX...".

      - `AdminAPIKeyActor object`

        - `type: optional "admin_api_key_actor"`

          default: admin_api_key_actor

        - `admin_api_key_id: string`

        - `ip_address: string`

        - `user_agent: string`

      - `ServiceAccountActor object`

        - `type: optional "service_account_actor"`

          default: service_account_actor

        - `ip_address: string`

        - `service_account_id: string`

        - `user_agent: string`

      - `ScimDirectorySyncActor object`

        - `type: optional "scim_directory_sync_actor"`

          default: scim_directory_sync_actor

        - `directory_id: string`

        - `workos_event_id: string`

        - `idp_connection_type: optional string or null`

      - `FederatedIdentityActor object`

        A federated external workload authenticated via a verified OIDC token.

        Carries the verified issuer, subject, and audience claims from the
        presented JWT.

        - `type: optional "federated_identity_actor"`

          default: federated_identity_actor

        - `issuer: string`

        - `subject: string`

        - `audience: optional array of string`

        - `ip_address: optional string or null`

        - `user_agent: optional string or null`

      - `FederatedActor object`

        An external identity asserted by a trusted provider — a cloud-provider
        gateway or a customer-registered federation issuer — acting without an
        Anthropic-provisioned account or service account.

        - `type: optional "federated_actor"`

          default: federated_actor

        - `provider: Aws or Azure or Gcp or Oidc`

          - `Aws object`

            Asserting party: the AWS account the organization is bound to.

            - `type: optional "aws"`

              default: aws

            - `account_id: string`

            - `signed_principal: string`

              The AWS-signed ARN of the IAM principal that requested the token.

          - `Azure object`

            Asserting party: the Azure subscription the organization is bound to.

            - `type: optional "azure"`

              default: azure

            - `subscription_id: string`

          - `Gcp object`

            Asserting party: the GCP project the organization is bound to.

            - `type: optional "gcp"`

              default: gcp

            - `project_number: string`

          - `Oidc object`

            Asserting party: a customer-registered OIDC federation issuer.

            - `type: optional "oidc"`

              default: oidc

            - `issuer: optional string or null`

              The federation issuer's URL. Null when the presented credential failed verification.

        - `ip_address: optional string or null`

        - `subject: optional string or null`

          The provider's verified identifier for the caller; its form depends on the provider.

        - `user_agent: optional string or null`

      - `AttestedDeviceActor object`

        An attested mobile device authenticated via Apple App Attest.

        - `type: optional "attested_device_actor"`

          default: attested_device_actor

        - `external_client_id: string`

        - `kid_hash: string`

        - `ip_address: optional string or null`

        - `user_agent: optional string or null`

    - `id: optional string`

      Unique identifier for the activity e.g. 'activity_abcd1234'

    - `created_at: optional string`

      When this activity occurred.

      format: date-time

    - `organization_id: optional string or null`

      Organization ID this activity is associated with

    - `organization_uuid: optional string or null`

      Organization UUID where the activity occurred. Null when the activity is not tied to an organization (for example, login and logout events or calls to the Compliance API).

    - `skill_id: optional string or null`

    - `skill_name: optional string or null`

  - `ClaudeSkillReplaced object`

    Skill was replaced.

    For a skill that works as a plugin, claude_plugin_version_created is
    recorded instead.

    - `type: optional "claude_skill_replaced"`

      default: claude_skill_replaced

    - `actor: APIActor or UserActor or UnauthenticatedUserActor or 9 more`

      - `APIActor object`

        - `type: optional "api_actor"`

          default: api_actor

        - `api_key_id: string`

        - `ip_address: string`

        - `user_agent: string`

      - `UserActor object`

        - `type: optional "user_actor"`

          default: user_actor

        - `email_address: string`

          format: email

        - `ip_address: string`

        - `user_agent: string`

        - `user_id: string`

      - `UnauthenticatedUserActor object`

        - `type: optional "unauthenticated_user_actor"`

          default: unauthenticated_user_actor

        - `ip_address: string`

        - `user_agent: string`

        - `unauthenticated_email_address: optional string or null`

          format: email

      - `AnthropicActor object`

        - `type: optional "anthropic_actor"`

          default: anthropic_actor

        - `email_address: optional string or null`

          format: email

      - `SystemActor object`

        Automated background processing performed by Anthropic systems, acting
        without a user or customer credential.

        - `type: optional "system_actor"`

          default: system_actor

        - `service: optional string or null`

          Name of the automated process that performed the action, when known.

      - `AgentActor object`

        An agent acting under its own identity rather than a user's.

        - `type: optional "agent_actor"`

          default: agent_actor

        - `agent_id: string`

          The agent's ID, such as "cagt_01HX...".

      - `AdminAPIKeyActor object`

        - `type: optional "admin_api_key_actor"`

          default: admin_api_key_actor

        - `admin_api_key_id: string`

        - `ip_address: string`

        - `user_agent: string`

      - `ServiceAccountActor object`

        - `type: optional "service_account_actor"`

          default: service_account_actor

        - `ip_address: string`

        - `service_account_id: string`

        - `user_agent: string`

      - `ScimDirectorySyncActor object`

        - `type: optional "scim_directory_sync_actor"`

          default: scim_directory_sync_actor

        - `directory_id: string`

        - `workos_event_id: string`

        - `idp_connection_type: optional string or null`

      - `FederatedIdentityActor object`

        A federated external workload authenticated via a verified OIDC token.

        Carries the verified issuer, subject, and audience claims from the
        presented JWT.

        - `type: optional "federated_identity_actor"`

          default: federated_identity_actor

        - `issuer: string`

        - `subject: string`

        - `audience: optional array of string`

        - `ip_address: optional string or null`

        - `user_agent: optional string or null`

      - `FederatedActor object`

        An external identity asserted by a trusted provider — a cloud-provider
        gateway or a customer-registered federation issuer — acting without an
        Anthropic-provisioned account or service account.

        - `type: optional "federated_actor"`

          default: federated_actor

        - `provider: Aws or Azure or Gcp or Oidc`

          - `Aws object`

            Asserting party: the AWS account the organization is bound to.

            - `type: optional "aws"`

              default: aws

            - `account_id: string`

            - `signed_principal: string`

              The AWS-signed ARN of the IAM principal that requested the token.

          - `Azure object`

            Asserting party: the Azure subscription the organization is bound to.

            - `type: optional "azure"`

              default: azure

            - `subscription_id: string`

          - `Gcp object`

            Asserting party: the GCP project the organization is bound to.

            - `type: optional "gcp"`

              default: gcp

            - `project_number: string`

          - `Oidc object`

            Asserting party: a customer-registered OIDC federation issuer.

            - `type: optional "oidc"`

              default: oidc

            - `issuer: optional string or null`

              The federation issuer's URL. Null when the presented credential failed verification.

        - `ip_address: optional string or null`

        - `subject: optional string or null`

          The provider's verified identifier for the caller; its form depends on the provider.

        - `user_agent: optional string or null`

      - `AttestedDeviceActor object`

        An attested mobile device authenticated via Apple App Attest.

        - `type: optional "attested_device_actor"`

          default: attested_device_actor

        - `external_client_id: string`

        - `kid_hash: string`

        - `ip_address: optional string or null`

        - `user_agent: optional string or null`

    - `id: optional string`

      Unique identifier for the activity e.g. 'activity_abcd1234'

    - `created_at: optional string`

      When this activity occurred.

      format: date-time

    - `organization_id: optional string or null`

      Organization ID this activity is associated with

    - `organization_uuid: optional string or null`

      Organization UUID where the activity occurred. Null when the activity is not tied to an organization (for example, login and logout events or calls to the Compliance API).

    - `owner_user_id: optional string or null`

      The member who owns the skill; unset for an organization-owned skill.

    - `scope: optional "organization" or "personal" or "unspecified" or null`

      Whether the skill is the member's own or the organization's.

      - `"organization"`

      - `"personal"`

      - `"unspecified"`

    - `skill_id: optional string or null`

    - `skill_name: optional string or null`

    - `skill_version: optional string or null`

      Version of the skill after it was replaced.

  - `ClaudeSkillSecurityScanCompleted object`

    A security scan of a skill completed and produced a verdict.

    For a skill that works as a plugin, claude_plugin_security_scan_completed
    is recorded instead.

    - `type: optional "claude_skill_security_scan_completed"`

      default: claude_skill_security_scan_completed

    - `actor: APIActor or UserActor or UnauthenticatedUserActor or 9 more`

      - `APIActor object`

        - `type: optional "api_actor"`

          default: api_actor

        - `api_key_id: string`

        - `ip_address: string`

        - `user_agent: string`

      - `UserActor object`

        - `type: optional "user_actor"`

          default: user_actor

        - `email_address: string`

          format: email

        - `ip_address: string`

        - `user_agent: string`

        - `user_id: string`

      - `UnauthenticatedUserActor object`

        - `type: optional "unauthenticated_user_actor"`

          default: unauthenticated_user_actor

        - `ip_address: string`

        - `user_agent: string`

        - `unauthenticated_email_address: optional string or null`

          format: email

      - `AnthropicActor object`

        - `type: optional "anthropic_actor"`

          default: anthropic_actor

        - `email_address: optional string or null`

          format: email

      - `SystemActor object`

        Automated background processing performed by Anthropic systems, acting
        without a user or customer credential.

        - `type: optional "system_actor"`

          default: system_actor

        - `service: optional string or null`

          Name of the automated process that performed the action, when known.

      - `AgentActor object`

        An agent acting under its own identity rather than a user's.

        - `type: optional "agent_actor"`

          default: agent_actor

        - `agent_id: string`

          The agent's ID, such as "cagt_01HX...".

      - `AdminAPIKeyActor object`

        - `type: optional "admin_api_key_actor"`

          default: admin_api_key_actor

        - `admin_api_key_id: string`

        - `ip_address: string`

        - `user_agent: string`

      - `ServiceAccountActor object`

        - `type: optional "service_account_actor"`

          default: service_account_actor

        - `ip_address: string`

        - `service_account_id: string`

        - `user_agent: string`

      - `ScimDirectorySyncActor object`

        - `type: optional "scim_directory_sync_actor"`

          default: scim_directory_sync_actor

        - `directory_id: string`

        - `workos_event_id: string`

        - `idp_connection_type: optional string or null`

      - `FederatedIdentityActor object`

        A federated external workload authenticated via a verified OIDC token.

        Carries the verified issuer, subject, and audience claims from the
        presented JWT.

        - `type: optional "federated_identity_actor"`

          default: federated_identity_actor

        - `issuer: string`

        - `subject: string`

        - `audience: optional array of string`

        - `ip_address: optional string or null`

        - `user_agent: optional string or null`

      - `FederatedActor object`

        An external identity asserted by a trusted provider — a cloud-provider
        gateway or a customer-registered federation issuer — acting without an
        Anthropic-provisioned account or service account.

        - `type: optional "federated_actor"`

          default: federated_actor

        - `provider: Aws or Azure or Gcp or Oidc`

          - `Aws object`

            Asserting party: the AWS account the organization is bound to.

            - `type: optional "aws"`

              default: aws

            - `account_id: string`

            - `signed_principal: string`

              The AWS-signed ARN of the IAM principal that requested the token.

          - `Azure object`

            Asserting party: the Azure subscription the organization is bound to.

            - `type: optional "azure"`

              default: azure

            - `subscription_id: string`

          - `Gcp object`

            Asserting party: the GCP project the organization is bound to.

            - `type: optional "gcp"`

              default: gcp

            - `project_number: string`

          - `Oidc object`

            Asserting party: a customer-registered OIDC federation issuer.

            - `type: optional "oidc"`

              default: oidc

            - `issuer: optional string or null`

              The federation issuer's URL. Null when the presented credential failed verification.

        - `ip_address: optional string or null`

        - `subject: optional string or null`

          The provider's verified identifier for the caller; its form depends on the provider.

        - `user_agent: optional string or null`

      - `AttestedDeviceActor object`

        An attested mobile device authenticated via Apple App Attest.

        - `type: optional "attested_device_actor"`

          default: attested_device_actor

        - `external_client_id: string`

        - `kid_hash: string`

        - `ip_address: optional string or null`

        - `user_agent: optional string or null`

    - `scan_id: string`

      Identifier of the security scan.

    - `verdict: "fail" or "pass" or "unknown" or 2 more`

      Verdict the scan produced.

      - `"fail"`

      - `"pass"`

      - `"unknown"`

      - `"unspecified"`

      - `"warn"`

    - `id: optional string`

      Unique identifier for the activity e.g. 'activity_abcd1234'

    - `created_at: optional string`

      When this activity occurred.

      format: date-time

    - `organization_id: optional string or null`

      Organization ID this activity is associated with

    - `organization_uuid: optional string or null`

      Organization UUID where the activity occurred. Null when the activity is not tied to an organization (for example, login and logout events or calls to the Compliance API).

    - `skill_id: optional string or null`

      Identifier of the skill that was scanned.

    - `skill_name: optional string or null`

      Name of the skill that was scanned.

    - `skill_version: optional string or null`

      Version of the skill that was scanned.

  - `SlackWorkspaceClaimRevoked object`

    A Slack workspace or Enterprise Grid organization was disconnected from the organization for Claude in Slack.

    - `type: optional "slack_workspace_claim_revoked"`

      default: slack_workspace_claim_revoked

    - `actor: APIActor or UserActor or UnauthenticatedUserActor or 9 more`

      - `APIActor object`

        - `type: optional "api_actor"`

          default: api_actor

        - `api_key_id: string`

        - `ip_address: string`

        - `user_agent: string`

      - `UserActor object`

        - `type: optional "user_actor"`

          default: user_actor

        - `email_address: string`

          format: email

        - `ip_address: string`

        - `user_agent: string`

        - `user_id: string`

      - `UnauthenticatedUserActor object`

        - `type: optional "unauthenticated_user_actor"`

          default: unauthenticated_user_actor

        - `ip_address: string`

        - `user_agent: string`

        - `unauthenticated_email_address: optional string or null`

          format: email

      - `AnthropicActor object`

        - `type: optional "anthropic_actor"`

          default: anthropic_actor

        - `email_address: optional string or null`

          format: email

      - `SystemActor object`

        Automated background processing performed by Anthropic systems, acting
        without a user or customer credential.

        - `type: optional "system_actor"`

          default: system_actor

        - `service: optional string or null`

          Name of the automated process that performed the action, when known.

      - `AgentActor object`

        An agent acting under its own identity rather than a user's.

        - `type: optional "agent_actor"`

          default: agent_actor

        - `agent_id: string`

          The agent's ID, such as "cagt_01HX...".

      - `AdminAPIKeyActor object`

        - `type: optional "admin_api_key_actor"`

          default: admin_api_key_actor

        - `admin_api_key_id: string`

        - `ip_address: string`

        - `user_agent: string`

      - `ServiceAccountActor object`

        - `type: optional "service_account_actor"`

          default: service_account_actor

        - `ip_address: string`

        - `service_account_id: string`

        - `user_agent: string`

      - `ScimDirectorySyncActor object`

        - `type: optional "scim_directory_sync_actor"`

          default: scim_directory_sync_actor

        - `directory_id: string`

        - `workos_event_id: string`

        - `idp_connection_type: optional string or null`

      - `FederatedIdentityActor object`

        A federated external workload authenticated via a verified OIDC token.

        Carries the verified issuer, subject, and audience claims from the
        presented JWT.

        - `type: optional "federated_identity_actor"`

          default: federated_identity_actor

        - `issuer: string`

        - `subject: string`

        - `audience: optional array of string`

        - `ip_address: optional string or null`

        - `user_agent: optional string or null`

      - `FederatedActor object`

        An external identity asserted by a trusted provider — a cloud-provider
        gateway or a customer-registered federation issuer — acting without an
        Anthropic-provisioned account or service account.

        - `type: optional "federated_actor"`

          default: federated_actor

        - `provider: Aws or Azure or Gcp or Oidc`

          - `Aws object`

            Asserting party: the AWS account the organization is bound to.

            - `type: optional "aws"`

              default: aws

            - `account_id: string`

            - `signed_principal: string`

              The AWS-signed ARN of the IAM principal that requested the token.

          - `Azure object`

            Asserting party: the Azure subscription the organization is bound to.

            - `type: optional "azure"`

              default: azure

            - `subscription_id: string`

          - `Gcp object`

            Asserting party: the GCP project the organization is bound to.

            - `type: optional "gcp"`

              default: gcp

            - `project_number: string`

          - `Oidc object`

            Asserting party: a customer-registered OIDC federation issuer.

            - `type: optional "oidc"`

              default: oidc

            - `issuer: optional string or null`

              The federation issuer's URL. Null when the presented credential failed verification.

        - `ip_address: optional string or null`

        - `subject: optional string or null`

          The provider's verified identifier for the caller; its form depends on the provider.

        - `user_agent: optional string or null`

      - `AttestedDeviceActor object`

        An attested mobile device authenticated via Apple App Attest.

        - `type: optional "attested_device_actor"`

          default: attested_device_actor

        - `external_client_id: string`

        - `kid_hash: string`

        - `ip_address: optional string or null`

        - `user_agent: optional string or null`

    - `slack_team_id: string`

      Claim subject: a Slack team id for scope 'workspace', or an Enterprise Grid org id for scope 'enterprise_grid'. Use the scope field to tell which — never the value's prefix (legacy workspaces exist with E-prefixed team ids)

    - `id: optional string`

      Unique identifier for the activity e.g. 'activity_abcd1234'

    - `created_at: optional string`

      When this activity occurred.

      format: date-time

    - `organization_id: optional string or null`

      Organization ID this activity is associated with

    - `organization_uuid: optional string or null`

      Organization UUID where the activity occurred. Null when the activity is not tied to an organization (for example, login and logout events or calls to the Compliance API).

    - `scope: optional string or null`

      Blast radius of the revocation: 'workspace' for one Slack workspace, 'enterprise_grid' for every workspace in a Slack Enterprise Grid organization

  - `SlackWorkspaceClaimed object`

    A Slack workspace or Enterprise Grid organization was connected to the organization for Claude in Slack.

    - `type: optional "slack_workspace_claimed"`

      default: slack_workspace_claimed

    - `actor: APIActor or UserActor or UnauthenticatedUserActor or 9 more`

      - `APIActor object`

        - `type: optional "api_actor"`

          default: api_actor

        - `api_key_id: string`

        - `ip_address: string`

        - `user_agent: string`

      - `UserActor object`

        - `type: optional "user_actor"`

          default: user_actor

        - `email_address: string`

          format: email

        - `ip_address: string`

        - `user_agent: string`

        - `user_id: string`

      - `UnauthenticatedUserActor object`

        - `type: optional "unauthenticated_user_actor"`

          default: unauthenticated_user_actor

        - `ip_address: string`

        - `user_agent: string`

        - `unauthenticated_email_address: optional string or null`

          format: email

      - `AnthropicActor object`

        - `type: optional "anthropic_actor"`

          default: anthropic_actor

        - `email_address: optional string or null`

          format: email

      - `SystemActor object`

        Automated background processing performed by Anthropic systems, acting
        without a user or customer credential.

        - `type: optional "system_actor"`

          default: system_actor

        - `service: optional string or null`

          Name of the automated process that performed the action, when known.

      - `AgentActor object`

        An agent acting under its own identity rather than a user's.

        - `type: optional "agent_actor"`

          default: agent_actor

        - `agent_id: string`

          The agent's ID, such as "cagt_01HX...".

      - `AdminAPIKeyActor object`

        - `type: optional "admin_api_key_actor"`

          default: admin_api_key_actor

        - `admin_api_key_id: string`

        - `ip_address: string`

        - `user_agent: string`

      - `ServiceAccountActor object`

        - `type: optional "service_account_actor"`

          default: service_account_actor

        - `ip_address: string`

        - `service_account_id: string`

        - `user_agent: string`

      - `ScimDirectorySyncActor object`

        - `type: optional "scim_directory_sync_actor"`

          default: scim_directory_sync_actor

        - `directory_id: string`

        - `workos_event_id: string`

        - `idp_connection_type: optional string or null`

      - `FederatedIdentityActor object`

        A federated external workload authenticated via a verified OIDC token.

        Carries the verified issuer, subject, and audience claims from the
        presented JWT.

        - `type: optional "federated_identity_actor"`

          default: federated_identity_actor

        - `issuer: string`

        - `subject: string`

        - `audience: optional array of string`

        - `ip_address: optional string or null`

        - `user_agent: optional string or null`

      - `FederatedActor object`

        An external identity asserted by a trusted provider — a cloud-provider
        gateway or a customer-registered federation issuer — acting without an
        Anthropic-provisioned account or service account.

        - `type: optional "federated_actor"`

          default: federated_actor

        - `provider: Aws or Azure or Gcp or Oidc`

          - `Aws object`

            Asserting party: the AWS account the organization is bound to.

            - `type: optional "aws"`

              default: aws

            - `account_id: string`

            - `signed_principal: string`

              The AWS-signed ARN of the IAM principal that requested the token.

          - `Azure object`

            Asserting party: the Azure subscription the organization is bound to.

            - `type: optional "azure"`

              default: azure

            - `subscription_id: string`

          - `Gcp object`

            Asserting party: the GCP project the organization is bound to.

            - `type: optional "gcp"`

              default: gcp

            - `project_number: string`

          - `Oidc object`

            Asserting party: a customer-registered OIDC federation issuer.

            - `type: optional "oidc"`

              default: oidc

            - `issuer: optional string or null`

              The federation issuer's URL. Null when the presented credential failed verification.

        - `ip_address: optional string or null`

        - `subject: optional string or null`

          The provider's verified identifier for the caller; its form depends on the provider.

        - `user_agent: optional string or null`

      - `AttestedDeviceActor object`

        An attested mobile device authenticated via Apple App Attest.

        - `type: optional "attested_device_actor"`

          default: attested_device_actor

        - `external_client_id: string`

        - `kid_hash: string`

        - `ip_address: optional string or null`

        - `user_agent: optional string or null`

    - `slack_team_id: string`

      Claim subject: a Slack team id for scope 'workspace', or an Enterprise Grid org id for scope 'enterprise_grid'. Use the scope field to tell which — never the value's prefix (legacy workspaces exist with E-prefixed team ids)

    - `id: optional string`

      Unique identifier for the activity e.g. 'activity_abcd1234'

    - `created_at: optional string`

      When this activity occurred.

      format: date-time

    - `organization_id: optional string or null`

      Organization ID this activity is associated with

    - `organization_uuid: optional string or null`

      Organization UUID where the activity occurred. Null when the activity is not tied to an organization (for example, login and logout events or calls to the Compliance API).

    - `scope: optional string or null`

      Blast radius of the claim: 'workspace' for one Slack workspace, 'enterprise_grid' for every workspace in a Slack Enterprise Grid organization

  - `SocialLoginSucceeded object`

    A user successfully signed in with a social identity provider (Google, Apple, or Microsoft).

    - `type: optional "social_login_succeeded"`

      default: social_login_succeeded

    - `actor: APIActor or UserActor or UnauthenticatedUserActor or 9 more`

      - `APIActor object`

        - `type: optional "api_actor"`

          default: api_actor

        - `api_key_id: string`

        - `ip_address: string`

        - `user_agent: string`

      - `UserActor object`

        - `type: optional "user_actor"`

          default: user_actor

        - `email_address: string`

          format: email

        - `ip_address: string`

        - `user_agent: string`

        - `user_id: string`

      - `UnauthenticatedUserActor object`

        - `type: optional "unauthenticated_user_actor"`

          default: unauthenticated_user_actor

        - `ip_address: string`

        - `user_agent: string`

        - `unauthenticated_email_address: optional string or null`

          format: email

      - `AnthropicActor object`

        - `type: optional "anthropic_actor"`

          default: anthropic_actor

        - `email_address: optional string or null`

          format: email

      - `SystemActor object`

        Automated background processing performed by Anthropic systems, acting
        without a user or customer credential.

        - `type: optional "system_actor"`

          default: system_actor

        - `service: optional string or null`

          Name of the automated process that performed the action, when known.

      - `AgentActor object`

        An agent acting under its own identity rather than a user's.

        - `type: optional "agent_actor"`

          default: agent_actor

        - `agent_id: string`

          The agent's ID, such as "cagt_01HX...".

      - `AdminAPIKeyActor object`

        - `type: optional "admin_api_key_actor"`

          default: admin_api_key_actor

        - `admin_api_key_id: string`

        - `ip_address: string`

        - `user_agent: string`

      - `ServiceAccountActor object`

        - `type: optional "service_account_actor"`

          default: service_account_actor

        - `ip_address: string`

        - `service_account_id: string`

        - `user_agent: string`

      - `ScimDirectorySyncActor object`

        - `type: optional "scim_directory_sync_actor"`

          default: scim_directory_sync_actor

        - `directory_id: string`

        - `workos_event_id: string`

        - `idp_connection_type: optional string or null`

      - `FederatedIdentityActor object`

        A federated external workload authenticated via a verified OIDC token.

        Carries the verified issuer, subject, and audience claims from the
        presented JWT.

        - `type: optional "federated_identity_actor"`

          default: federated_identity_actor

        - `issuer: string`

        - `subject: string`

        - `audience: optional array of string`

        - `ip_address: optional string or null`

        - `user_agent: optional string or null`

      - `FederatedActor object`

        An external identity asserted by a trusted provider — a cloud-provider
        gateway or a customer-registered federation issuer — acting without an
        Anthropic-provisioned account or service account.

        - `type: optional "federated_actor"`

          default: federated_actor

        - `provider: Aws or Azure or Gcp or Oidc`

          - `Aws object`

            Asserting party: the AWS account the organization is bound to.

            - `type: optional "aws"`

              default: aws

            - `account_id: string`

            - `signed_principal: string`

              The AWS-signed ARN of the IAM principal that requested the token.

          - `Azure object`

            Asserting party: the Azure subscription the organization is bound to.

            - `type: optional "azure"`

              default: azure

            - `subscription_id: string`

          - `Gcp object`

            Asserting party: the GCP project the organization is bound to.

            - `type: optional "gcp"`

              default: gcp

            - `project_number: string`

          - `Oidc object`

            Asserting party: a customer-registered OIDC federation issuer.

            - `type: optional "oidc"`

              default: oidc

            - `issuer: optional string or null`

              The federation issuer's URL. Null when the presented credential failed verification.

        - `ip_address: optional string or null`

        - `subject: optional string or null`

          The provider's verified identifier for the caller; its form depends on the provider.

        - `user_agent: optional string or null`

      - `AttestedDeviceActor object`

        An attested mobile device authenticated via Apple App Attest.

        - `type: optional "attested_device_actor"`

          default: attested_device_actor

        - `external_client_id: string`

        - `kid_hash: string`

        - `ip_address: optional string or null`

        - `user_agent: optional string or null`

    - `provider: "apple" or "google" or "microsoft" or "unspecified"`

      The social identity provider the user signed in with: "google", "apple", or "microsoft".

      - `"apple"`

      - `"google"`

      - `"microsoft"`

      - `"unspecified"`

    - `id: optional string`

      Unique identifier for the activity e.g. 'activity_abcd1234'

    - `auth_method: optional "social" or "unspecified" or null`

      The method the user used to authenticate. May be absent on activities recorded before this field was introduced.

      - `"social"`

      - `"unspecified"`

    - `created_at: optional string`

      When this activity occurred.

      format: date-time

    - `mfa_method: optional "not_used" or "unspecified" or null`

      The second authentication factor performed during this login, if any. `null` when the second-factor status is not recorded on this event — for example, when authentication was delegated to an external identity provider and any second factor is not visible to Anthropic, or when this event is one step of a multistep login whose MFA is reported on another activity. May be absent on activities recorded before this field was introduced.

      - `"not_used"`

      - `"unspecified"`

    - `organization_id: optional string or null`

      Organization ID this activity is associated with

    - `organization_uuid: optional string or null`

      Organization UUID where the activity occurred. Null when the activity is not tied to an organization (for example, login and logout events or calls to the Compliance API).

  - `StepUpAuthenticationFailed object`

    An additional identity check failed.

    - `type: optional "step_up_authentication_failed"`

      default: step_up_authentication_failed

    - `actor: APIActor or UserActor or UnauthenticatedUserActor or 9 more`

      - `APIActor object`

        - `type: optional "api_actor"`

          default: api_actor

        - `api_key_id: string`

        - `ip_address: string`

        - `user_agent: string`

      - `UserActor object`

        - `type: optional "user_actor"`

          default: user_actor

        - `email_address: string`

          format: email

        - `ip_address: string`

        - `user_agent: string`

        - `user_id: string`

      - `UnauthenticatedUserActor object`

        - `type: optional "unauthenticated_user_actor"`

          default: unauthenticated_user_actor

        - `ip_address: string`

        - `user_agent: string`

        - `unauthenticated_email_address: optional string or null`

          format: email

      - `AnthropicActor object`

        - `type: optional "anthropic_actor"`

          default: anthropic_actor

        - `email_address: optional string or null`

          format: email

      - `SystemActor object`

        Automated background processing performed by Anthropic systems, acting
        without a user or customer credential.

        - `type: optional "system_actor"`

          default: system_actor

        - `service: optional string or null`

          Name of the automated process that performed the action, when known.

      - `AgentActor object`

        An agent acting under its own identity rather than a user's.

        - `type: optional "agent_actor"`

          default: agent_actor

        - `agent_id: string`

          The agent's ID, such as "cagt_01HX...".

      - `AdminAPIKeyActor object`

        - `type: optional "admin_api_key_actor"`

          default: admin_api_key_actor

        - `admin_api_key_id: string`

        - `ip_address: string`

        - `user_agent: string`

      - `ServiceAccountActor object`

        - `type: optional "service_account_actor"`

          default: service_account_actor

        - `ip_address: string`

        - `service_account_id: string`

        - `user_agent: string`

      - `ScimDirectorySyncActor object`

        - `type: optional "scim_directory_sync_actor"`

          default: scim_directory_sync_actor

        - `directory_id: string`

        - `workos_event_id: string`

        - `idp_connection_type: optional string or null`

      - `FederatedIdentityActor object`

        A federated external workload authenticated via a verified OIDC token.

        Carries the verified issuer, subject, and audience claims from the
        presented JWT.

        - `type: optional "federated_identity_actor"`

          default: federated_identity_actor

        - `issuer: string`

        - `subject: string`

        - `audience: optional array of string`

        - `ip_address: optional string or null`

        - `user_agent: optional string or null`

      - `FederatedActor object`

        An external identity asserted by a trusted provider — a cloud-provider
        gateway or a customer-registered federation issuer — acting without an
        Anthropic-provisioned account or service account.

        - `type: optional "federated_actor"`

          default: federated_actor

        - `provider: Aws or Azure or Gcp or Oidc`

          - `Aws object`

            Asserting party: the AWS account the organization is bound to.

            - `type: optional "aws"`

              default: aws

            - `account_id: string`

            - `signed_principal: string`

              The AWS-signed ARN of the IAM principal that requested the token.

          - `Azure object`

            Asserting party: the Azure subscription the organization is bound to.

            - `type: optional "azure"`

              default: azure

            - `subscription_id: string`

          - `Gcp object`

            Asserting party: the GCP project the organization is bound to.

            - `type: optional "gcp"`

              default: gcp

            - `project_number: string`

          - `Oidc object`

            Asserting party: a customer-registered OIDC federation issuer.

            - `type: optional "oidc"`

              default: oidc

            - `issuer: optional string or null`

              The federation issuer's URL. Null when the presented credential failed verification.

        - `ip_address: optional string or null`

        - `subject: optional string or null`

          The provider's verified identifier for the caller; its form depends on the provider.

        - `user_agent: optional string or null`

      - `AttestedDeviceActor object`

        An attested mobile device authenticated via Apple App Attest.

        - `type: optional "attested_device_actor"`

          default: attested_device_actor

        - `external_client_id: string`

        - `kid_hash: string`

        - `ip_address: optional string or null`

        - `user_agent: optional string or null`

    - `method: "device_key" or "unspecified" or "webauthn"`

      The verification method the user attempted.

      - `"device_key"`

      - `"unspecified"`

      - `"webauthn"`

    - `reason: "challenge_rejected" or "unspecified" or "verification_failed"`

      Why the attempt failed.

      - `"challenge_rejected"`

      - `"unspecified"`

      - `"verification_failed"`

    - `id: optional string`

      Unique identifier for the activity e.g. 'activity_abcd1234'

    - `created_at: optional string`

      When this activity occurred.

      format: date-time

    - `organization_id: optional string or null`

      Organization ID this activity is associated with

    - `organization_uuid: optional string or null`

      Organization UUID where the activity occurred. Null when the activity is not tied to an organization (for example, login and logout events or calls to the Compliance API).

    - `trusted_device_id: optional string or null`

      Identifier of the trusted device the attempt referenced, e.g. "tdev_...". Present only for the device key method.

  - `StepUpAuthenticationSucceeded object`

    The user completed an additional identity check to confirm a sensitive action.

    - `type: optional "step_up_authentication_succeeded"`

      default: step_up_authentication_succeeded

    - `actor: APIActor or UserActor or UnauthenticatedUserActor or 9 more`

      - `APIActor object`

        - `type: optional "api_actor"`

          default: api_actor

        - `api_key_id: string`

        - `ip_address: string`

        - `user_agent: string`

      - `UserActor object`

        - `type: optional "user_actor"`

          default: user_actor

        - `email_address: string`

          format: email

        - `ip_address: string`

        - `user_agent: string`

        - `user_id: string`

      - `UnauthenticatedUserActor object`

        - `type: optional "unauthenticated_user_actor"`

          default: unauthenticated_user_actor

        - `ip_address: string`

        - `user_agent: string`

        - `unauthenticated_email_address: optional string or null`

          format: email

      - `AnthropicActor object`

        - `type: optional "anthropic_actor"`

          default: anthropic_actor

        - `email_address: optional string or null`

          format: email

      - `SystemActor object`

        Automated background processing performed by Anthropic systems, acting
        without a user or customer credential.

        - `type: optional "system_actor"`

          default: system_actor

        - `service: optional string or null`

          Name of the automated process that performed the action, when known.

      - `AgentActor object`

        An agent acting under its own identity rather than a user's.

        - `type: optional "agent_actor"`

          default: agent_actor

        - `agent_id: string`

          The agent's ID, such as "cagt_01HX...".

      - `AdminAPIKeyActor object`

        - `type: optional "admin_api_key_actor"`

          default: admin_api_key_actor

        - `admin_api_key_id: string`

        - `ip_address: string`

        - `user_agent: string`

      - `ServiceAccountActor object`

        - `type: optional "service_account_actor"`

          default: service_account_actor

        - `ip_address: string`

        - `service_account_id: string`

        - `user_agent: string`

      - `ScimDirectorySyncActor object`

        - `type: optional "scim_directory_sync_actor"`

          default: scim_directory_sync_actor

        - `directory_id: string`

        - `workos_event_id: string`

        - `idp_connection_type: optional string or null`

      - `FederatedIdentityActor object`

        A federated external workload authenticated via a verified OIDC token.

        Carries the verified issuer, subject, and audience claims from the
        presented JWT.

        - `type: optional "federated_identity_actor"`

          default: federated_identity_actor

        - `issuer: string`

        - `subject: string`

        - `audience: optional array of string`

        - `ip_address: optional string or null`

        - `user_agent: optional string or null`

      - `FederatedActor object`

        An external identity asserted by a trusted provider — a cloud-provider
        gateway or a customer-registered federation issuer — acting without an
        Anthropic-provisioned account or service account.

        - `type: optional "federated_actor"`

          default: federated_actor

        - `provider: Aws or Azure or Gcp or Oidc`

          - `Aws object`

            Asserting party: the AWS account the organization is bound to.

            - `type: optional "aws"`

              default: aws

            - `account_id: string`

            - `signed_principal: string`

              The AWS-signed ARN of the IAM principal that requested the token.

          - `Azure object`

            Asserting party: the Azure subscription the organization is bound to.

            - `type: optional "azure"`

              default: azure

            - `subscription_id: string`

          - `Gcp object`

            Asserting party: the GCP project the organization is bound to.

            - `type: optional "gcp"`

              default: gcp

            - `project_number: string`

          - `Oidc object`

            Asserting party: a customer-registered OIDC federation issuer.

            - `type: optional "oidc"`

              default: oidc

            - `issuer: optional string or null`

              The federation issuer's URL. Null when the presented credential failed verification.

        - `ip_address: optional string or null`

        - `subject: optional string or null`

          The provider's verified identifier for the caller; its form depends on the provider.

        - `user_agent: optional string or null`

      - `AttestedDeviceActor object`

        An attested mobile device authenticated via Apple App Attest.

        - `type: optional "attested_device_actor"`

          default: attested_device_actor

        - `external_client_id: string`

        - `kid_hash: string`

        - `ip_address: optional string or null`

        - `user_agent: optional string or null`

    - `method: "device_key" or "unspecified" or "webauthn"`

      The verification method the user completed.

      - `"device_key"`

      - `"unspecified"`

      - `"webauthn"`

    - `id: optional string`

      Unique identifier for the activity e.g. 'activity_abcd1234'

    - `created_at: optional string`

      When this activity occurred.

      format: date-time

    - `organization_id: optional string or null`

      Organization ID this activity is associated with

    - `organization_uuid: optional string or null`

      Organization UUID where the activity occurred. Null when the activity is not tied to an organization (for example, login and logout events or calls to the Compliance API).

    - `trusted_device_id: optional string or null`

      Identifier of the trusted device used, e.g. "tdev_...". Present only for the device key method.

  - `StepUpCredentialEnrolled object`

    A user enrolled a passkey for confirming sensitive actions on their account.

    - `type: optional "step_up_credential_enrolled"`

      default: step_up_credential_enrolled

    - `actor: APIActor or UserActor or UnauthenticatedUserActor or 9 more`

      - `APIActor object`

        - `type: optional "api_actor"`

          default: api_actor

        - `api_key_id: string`

        - `ip_address: string`

        - `user_agent: string`

      - `UserActor object`

        - `type: optional "user_actor"`

          default: user_actor

        - `email_address: string`

          format: email

        - `ip_address: string`

        - `user_agent: string`

        - `user_id: string`

      - `UnauthenticatedUserActor object`

        - `type: optional "unauthenticated_user_actor"`

          default: unauthenticated_user_actor

        - `ip_address: string`

        - `user_agent: string`

        - `unauthenticated_email_address: optional string or null`

          format: email

      - `AnthropicActor object`

        - `type: optional "anthropic_actor"`

          default: anthropic_actor

        - `email_address: optional string or null`

          format: email

      - `SystemActor object`

        Automated background processing performed by Anthropic systems, acting
        without a user or customer credential.

        - `type: optional "system_actor"`

          default: system_actor

        - `service: optional string or null`

          Name of the automated process that performed the action, when known.

      - `AgentActor object`

        An agent acting under its own identity rather than a user's.

        - `type: optional "agent_actor"`

          default: agent_actor

        - `agent_id: string`

          The agent's ID, such as "cagt_01HX...".

      - `AdminAPIKeyActor object`

        - `type: optional "admin_api_key_actor"`

          default: admin_api_key_actor

        - `admin_api_key_id: string`

        - `ip_address: string`

        - `user_agent: string`

      - `ServiceAccountActor object`

        - `type: optional "service_account_actor"`

          default: service_account_actor

        - `ip_address: string`

        - `service_account_id: string`

        - `user_agent: string`

      - `ScimDirectorySyncActor object`

        - `type: optional "scim_directory_sync_actor"`

          default: scim_directory_sync_actor

        - `directory_id: string`

        - `workos_event_id: string`

        - `idp_connection_type: optional string or null`

      - `FederatedIdentityActor object`

        A federated external workload authenticated via a verified OIDC token.

        Carries the verified issuer, subject, and audience claims from the
        presented JWT.

        - `type: optional "federated_identity_actor"`

          default: federated_identity_actor

        - `issuer: string`

        - `subject: string`

        - `audience: optional array of string`

        - `ip_address: optional string or null`

        - `user_agent: optional string or null`

      - `FederatedActor object`

        An external identity asserted by a trusted provider — a cloud-provider
        gateway or a customer-registered federation issuer — acting without an
        Anthropic-provisioned account or service account.

        - `type: optional "federated_actor"`

          default: federated_actor

        - `provider: Aws or Azure or Gcp or Oidc`

          - `Aws object`

            Asserting party: the AWS account the organization is bound to.

            - `type: optional "aws"`

              default: aws

            - `account_id: string`

            - `signed_principal: string`

              The AWS-signed ARN of the IAM principal that requested the token.

          - `Azure object`

            Asserting party: the Azure subscription the organization is bound to.

            - `type: optional "azure"`

              default: azure

            - `subscription_id: string`

          - `Gcp object`

            Asserting party: the GCP project the organization is bound to.

            - `type: optional "gcp"`

              default: gcp

            - `project_number: string`

          - `Oidc object`

            Asserting party: a customer-registered OIDC federation issuer.

            - `type: optional "oidc"`

              default: oidc

            - `issuer: optional string or null`

              The federation issuer's URL. Null when the presented credential failed verification.

        - `ip_address: optional string or null`

        - `subject: optional string or null`

          The provider's verified identifier for the caller; its form depends on the provider.

        - `user_agent: optional string or null`

      - `AttestedDeviceActor object`

        An attested mobile device authenticated via Apple App Attest.

        - `type: optional "attested_device_actor"`

          default: attested_device_actor

        - `external_client_id: string`

        - `kid_hash: string`

        - `ip_address: optional string or null`

        - `user_agent: optional string or null`

    - `credential_id: string`

      Identifier of the enrolled credential, e.g. "sucr_...".

    - `id: optional string`

      Unique identifier for the activity e.g. 'activity_abcd1234'

    - `created_at: optional string`

      When this activity occurred.

      format: date-time

    - `organization_id: optional string or null`

      Organization ID this activity is associated with

    - `organization_uuid: optional string or null`

      Organization UUID where the activity occurred. Null when the activity is not tied to an organization (for example, login and logout events or calls to the Compliance API).

  - `StepUpCredentialRevoked object`

    A passkey for confirming sensitive actions was removed from a user's account.

    - `type: optional "step_up_credential_revoked"`

      default: step_up_credential_revoked

    - `actor: APIActor or UserActor or UnauthenticatedUserActor or 9 more`

      - `APIActor object`

        - `type: optional "api_actor"`

          default: api_actor

        - `api_key_id: string`

        - `ip_address: string`

        - `user_agent: string`

      - `UserActor object`

        - `type: optional "user_actor"`

          default: user_actor

        - `email_address: string`

          format: email

        - `ip_address: string`

        - `user_agent: string`

        - `user_id: string`

      - `UnauthenticatedUserActor object`

        - `type: optional "unauthenticated_user_actor"`

          default: unauthenticated_user_actor

        - `ip_address: string`

        - `user_agent: string`

        - `unauthenticated_email_address: optional string or null`

          format: email

      - `AnthropicActor object`

        - `type: optional "anthropic_actor"`

          default: anthropic_actor

        - `email_address: optional string or null`

          format: email

      - `SystemActor object`

        Automated background processing performed by Anthropic systems, acting
        without a user or customer credential.

        - `type: optional "system_actor"`

          default: system_actor

        - `service: optional string or null`

          Name of the automated process that performed the action, when known.

      - `AgentActor object`

        An agent acting under its own identity rather than a user's.

        - `type: optional "agent_actor"`

          default: agent_actor

        - `agent_id: string`

          The agent's ID, such as "cagt_01HX...".

      - `AdminAPIKeyActor object`

        - `type: optional "admin_api_key_actor"`

          default: admin_api_key_actor

        - `admin_api_key_id: string`

        - `ip_address: string`

        - `user_agent: string`

      - `ServiceAccountActor object`

        - `type: optional "service_account_actor"`

          default: service_account_actor

        - `ip_address: string`

        - `service_account_id: string`

        - `user_agent: string`

      - `ScimDirectorySyncActor object`

        - `type: optional "scim_directory_sync_actor"`

          default: scim_directory_sync_actor

        - `directory_id: string`

        - `workos_event_id: string`

        - `idp_connection_type: optional string or null`

      - `FederatedIdentityActor object`

        A federated external workload authenticated via a verified OIDC token.

        Carries the verified issuer, subject, and audience claims from the
        presented JWT.

        - `type: optional "federated_identity_actor"`

          default: federated_identity_actor

        - `issuer: string`

        - `subject: string`

        - `audience: optional array of string`

        - `ip_address: optional string or null`

        - `user_agent: optional string or null`

      - `FederatedActor object`

        An external identity asserted by a trusted provider — a cloud-provider
        gateway or a customer-registered federation issuer — acting without an
        Anthropic-provisioned account or service account.

        - `type: optional "federated_actor"`

          default: federated_actor

        - `provider: Aws or Azure or Gcp or Oidc`

          - `Aws object`

            Asserting party: the AWS account the organization is bound to.

            - `type: optional "aws"`

              default: aws

            - `account_id: string`

            - `signed_principal: string`

              The AWS-signed ARN of the IAM principal that requested the token.

          - `Azure object`

            Asserting party: the Azure subscription the organization is bound to.

            - `type: optional "azure"`

              default: azure

            - `subscription_id: string`

          - `Gcp object`

            Asserting party: the GCP project the organization is bound to.

            - `type: optional "gcp"`

              default: gcp

            - `project_number: string`

          - `Oidc object`

            Asserting party: a customer-registered OIDC federation issuer.

            - `type: optional "oidc"`

              default: oidc

            - `issuer: optional string or null`

              The federation issuer's URL. Null when the presented credential failed verification.

        - `ip_address: optional string or null`

        - `subject: optional string or null`

          The provider's verified identifier for the caller; its form depends on the provider.

        - `user_agent: optional string or null`

      - `AttestedDeviceActor object`

        An attested mobile device authenticated via Apple App Attest.

        - `type: optional "attested_device_actor"`

          default: attested_device_actor

        - `external_client_id: string`

        - `kid_hash: string`

        - `ip_address: optional string or null`

        - `user_agent: optional string or null`

    - `credential_id: string`

      Identifier of the removed credential, e.g. "sucr_...".

    - `id: optional string`

      Unique identifier for the activity e.g. 'activity_abcd1234'

    - `created_at: optional string`

      When this activity occurred.

      format: date-time

    - `organization_id: optional string or null`

      Organization ID this activity is associated with

    - `organization_uuid: optional string or null`

      Organization UUID where the activity occurred. Null when the activity is not tied to an organization (for example, login and logout events or calls to the Compliance API).

  - `SubscriptionCancellationScheduled object`

    Subscription cancellation was scheduled at end of billing period.

    - `type: optional "subscription_cancellation_scheduled"`

      default: subscription_cancellation_scheduled

    - `actor: APIActor or UserActor or UnauthenticatedUserActor or 9 more`

      - `APIActor object`

        - `type: optional "api_actor"`

          default: api_actor

        - `api_key_id: string`

        - `ip_address: string`

        - `user_agent: string`

      - `UserActor object`

        - `type: optional "user_actor"`

          default: user_actor

        - `email_address: string`

          format: email

        - `ip_address: string`

        - `user_agent: string`

        - `user_id: string`

      - `UnauthenticatedUserActor object`

        - `type: optional "unauthenticated_user_actor"`

          default: unauthenticated_user_actor

        - `ip_address: string`

        - `user_agent: string`

        - `unauthenticated_email_address: optional string or null`

          format: email

      - `AnthropicActor object`

        - `type: optional "anthropic_actor"`

          default: anthropic_actor

        - `email_address: optional string or null`

          format: email

      - `SystemActor object`

        Automated background processing performed by Anthropic systems, acting
        without a user or customer credential.

        - `type: optional "system_actor"`

          default: system_actor

        - `service: optional string or null`

          Name of the automated process that performed the action, when known.

      - `AgentActor object`

        An agent acting under its own identity rather than a user's.

        - `type: optional "agent_actor"`

          default: agent_actor

        - `agent_id: string`

          The agent's ID, such as "cagt_01HX...".

      - `AdminAPIKeyActor object`

        - `type: optional "admin_api_key_actor"`

          default: admin_api_key_actor

        - `admin_api_key_id: string`

        - `ip_address: string`

        - `user_agent: string`

      - `ServiceAccountActor object`

        - `type: optional "service_account_actor"`

          default: service_account_actor

        - `ip_address: string`

        - `service_account_id: string`

        - `user_agent: string`

      - `ScimDirectorySyncActor object`

        - `type: optional "scim_directory_sync_actor"`

          default: scim_directory_sync_actor

        - `directory_id: string`

        - `workos_event_id: string`

        - `idp_connection_type: optional string or null`

      - `FederatedIdentityActor object`

        A federated external workload authenticated via a verified OIDC token.

        Carries the verified issuer, subject, and audience claims from the
        presented JWT.

        - `type: optional "federated_identity_actor"`

          default: federated_identity_actor

        - `issuer: string`

        - `subject: string`

        - `audience: optional array of string`

        - `ip_address: optional string or null`

        - `user_agent: optional string or null`

      - `FederatedActor object`

        An external identity asserted by a trusted provider — a cloud-provider
        gateway or a customer-registered federation issuer — acting without an
        Anthropic-provisioned account or service account.

        - `type: optional "federated_actor"`

          default: federated_actor

        - `provider: Aws or Azure or Gcp or Oidc`

          - `Aws object`

            Asserting party: the AWS account the organization is bound to.

            - `type: optional "aws"`

              default: aws

            - `account_id: string`

            - `signed_principal: string`

              The AWS-signed ARN of the IAM principal that requested the token.

          - `Azure object`

            Asserting party: the Azure subscription the organization is bound to.

            - `type: optional "azure"`

              default: azure

            - `subscription_id: string`

          - `Gcp object`

            Asserting party: the GCP project the organization is bound to.

            - `type: optional "gcp"`

              default: gcp

            - `project_number: string`

          - `Oidc object`

            Asserting party: a customer-registered OIDC federation issuer.

            - `type: optional "oidc"`

              default: oidc

            - `issuer: optional string or null`

              The federation issuer's URL. Null when the presented credential failed verification.

        - `ip_address: optional string or null`

        - `subject: optional string or null`

          The provider's verified identifier for the caller; its form depends on the provider.

        - `user_agent: optional string or null`

      - `AttestedDeviceActor object`

        An attested mobile device authenticated via Apple App Attest.

        - `type: optional "attested_device_actor"`

          default: attested_device_actor

        - `external_client_id: string`

        - `kid_hash: string`

        - `ip_address: optional string or null`

        - `user_agent: optional string or null`

    - `id: optional string`

      Unique identifier for the activity e.g. 'activity_abcd1234'

    - `created_at: optional string`

      When this activity occurred.

      format: date-time

    - `organization_id: optional string or null`

      Organization ID this activity is associated with

    - `organization_uuid: optional string or null`

      Organization UUID where the activity occurred. Null when the activity is not tied to an organization (for example, login and logout events or calls to the Compliance API).

  - `SubscriptionQuantityUpdated object`

    Contracted subscription seat quantity was updated.

    - `type: optional "subscription_quantity_updated"`

      default: subscription_quantity_updated

    - `actor: APIActor or UserActor or UnauthenticatedUserActor or 9 more`

      - `APIActor object`

        - `type: optional "api_actor"`

          default: api_actor

        - `api_key_id: string`

        - `ip_address: string`

        - `user_agent: string`

      - `UserActor object`

        - `type: optional "user_actor"`

          default: user_actor

        - `email_address: string`

          format: email

        - `ip_address: string`

        - `user_agent: string`

        - `user_id: string`

      - `UnauthenticatedUserActor object`

        - `type: optional "unauthenticated_user_actor"`

          default: unauthenticated_user_actor

        - `ip_address: string`

        - `user_agent: string`

        - `unauthenticated_email_address: optional string or null`

          format: email

      - `AnthropicActor object`

        - `type: optional "anthropic_actor"`

          default: anthropic_actor

        - `email_address: optional string or null`

          format: email

      - `SystemActor object`

        Automated background processing performed by Anthropic systems, acting
        without a user or customer credential.

        - `type: optional "system_actor"`

          default: system_actor

        - `service: optional string or null`

          Name of the automated process that performed the action, when known.

      - `AgentActor object`

        An agent acting under its own identity rather than a user's.

        - `type: optional "agent_actor"`

          default: agent_actor

        - `agent_id: string`

          The agent's ID, such as "cagt_01HX...".

      - `AdminAPIKeyActor object`

        - `type: optional "admin_api_key_actor"`

          default: admin_api_key_actor

        - `admin_api_key_id: string`

        - `ip_address: string`

        - `user_agent: string`

      - `ServiceAccountActor object`

        - `type: optional "service_account_actor"`

          default: service_account_actor

        - `ip_address: string`

        - `service_account_id: string`

        - `user_agent: string`

      - `ScimDirectorySyncActor object`

        - `type: optional "scim_directory_sync_actor"`

          default: scim_directory_sync_actor

        - `directory_id: string`

        - `workos_event_id: string`

        - `idp_connection_type: optional string or null`

      - `FederatedIdentityActor object`

        A federated external workload authenticated via a verified OIDC token.

        Carries the verified issuer, subject, and audience claims from the
        presented JWT.

        - `type: optional "federated_identity_actor"`

          default: federated_identity_actor

        - `issuer: string`

        - `subject: string`

        - `audience: optional array of string`

        - `ip_address: optional string or null`

        - `user_agent: optional string or null`

      - `FederatedActor object`

        An external identity asserted by a trusted provider — a cloud-provider
        gateway or a customer-registered federation issuer — acting without an
        Anthropic-provisioned account or service account.

        - `type: optional "federated_actor"`

          default: federated_actor

        - `provider: Aws or Azure or Gcp or Oidc`

          - `Aws object`

            Asserting party: the AWS account the organization is bound to.

            - `type: optional "aws"`

              default: aws

            - `account_id: string`

            - `signed_principal: string`

              The AWS-signed ARN of the IAM principal that requested the token.

          - `Azure object`

            Asserting party: the Azure subscription the organization is bound to.

            - `type: optional "azure"`

              default: azure

            - `subscription_id: string`

          - `Gcp object`

            Asserting party: the GCP project the organization is bound to.

            - `type: optional "gcp"`

              default: gcp

            - `project_number: string`

          - `Oidc object`

            Asserting party: a customer-registered OIDC federation issuer.

            - `type: optional "oidc"`

              default: oidc

            - `issuer: optional string or null`

              The federation issuer's URL. Null when the presented credential failed verification.

        - `ip_address: optional string or null`

        - `subject: optional string or null`

          The provider's verified identifier for the caller; its form depends on the provider.

        - `user_agent: optional string or null`

      - `AttestedDeviceActor object`

        An attested mobile device authenticated via Apple App Attest.

        - `type: optional "attested_device_actor"`

          default: attested_device_actor

        - `external_client_id: string`

        - `kid_hash: string`

        - `ip_address: optional string or null`

        - `user_agent: optional string or null`

    - `added_seats: number`

      The number of seats added by this change.

    - `new_quantity: number`

      The contracted seat quantity after this change.

    - `id: optional string`

      Unique identifier for the activity e.g. 'activity_abcd1234'

    - `created_at: optional string`

      When this activity occurred.

      format: date-time

    - `organization_id: optional string or null`

      Organization ID this activity is associated with

    - `organization_uuid: optional string or null`

      Organization UUID where the activity occurred. Null when the activity is not tied to an organization (for example, login and logout events or calls to the Compliance API).

    - `previous_quantity: optional number or null`

      The contracted seat quantity before this change.

  - `SubscriptionRenewed object`

    A subscription was renewed.

    - `type: optional "subscription_renewed"`

      default: subscription_renewed

    - `actor: APIActor or UserActor or UnauthenticatedUserActor or 9 more`

      - `APIActor object`

        - `type: optional "api_actor"`

          default: api_actor

        - `api_key_id: string`

        - `ip_address: string`

        - `user_agent: string`

      - `UserActor object`

        - `type: optional "user_actor"`

          default: user_actor

        - `email_address: string`

          format: email

        - `ip_address: string`

        - `user_agent: string`

        - `user_id: string`

      - `UnauthenticatedUserActor object`

        - `type: optional "unauthenticated_user_actor"`

          default: unauthenticated_user_actor

        - `ip_address: string`

        - `user_agent: string`

        - `unauthenticated_email_address: optional string or null`

          format: email

      - `AnthropicActor object`

        - `type: optional "anthropic_actor"`

          default: anthropic_actor

        - `email_address: optional string or null`

          format: email

      - `SystemActor object`

        Automated background processing performed by Anthropic systems, acting
        without a user or customer credential.

        - `type: optional "system_actor"`

          default: system_actor

        - `service: optional string or null`

          Name of the automated process that performed the action, when known.

      - `AgentActor object`

        An agent acting under its own identity rather than a user's.

        - `type: optional "agent_actor"`

          default: agent_actor

        - `agent_id: string`

          The agent's ID, such as "cagt_01HX...".

      - `AdminAPIKeyActor object`

        - `type: optional "admin_api_key_actor"`

          default: admin_api_key_actor

        - `admin_api_key_id: string`

        - `ip_address: string`

        - `user_agent: string`

      - `ServiceAccountActor object`

        - `type: optional "service_account_actor"`

          default: service_account_actor

        - `ip_address: string`

        - `service_account_id: string`

        - `user_agent: string`

      - `ScimDirectorySyncActor object`

        - `type: optional "scim_directory_sync_actor"`

          default: scim_directory_sync_actor

        - `directory_id: string`

        - `workos_event_id: string`

        - `idp_connection_type: optional string or null`

      - `FederatedIdentityActor object`

        A federated external workload authenticated via a verified OIDC token.

        Carries the verified issuer, subject, and audience claims from the
        presented JWT.

        - `type: optional "federated_identity_actor"`

          default: federated_identity_actor

        - `issuer: string`

        - `subject: string`

        - `audience: optional array of string`

        - `ip_address: optional string or null`

        - `user_agent: optional string or null`

      - `FederatedActor object`

        An external identity asserted by a trusted provider — a cloud-provider
        gateway or a customer-registered federation issuer — acting without an
        Anthropic-provisioned account or service account.

        - `type: optional "federated_actor"`

          default: federated_actor

        - `provider: Aws or Azure or Gcp or Oidc`

          - `Aws object`

            Asserting party: the AWS account the organization is bound to.

            - `type: optional "aws"`

              default: aws

            - `account_id: string`

            - `signed_principal: string`

              The AWS-signed ARN of the IAM principal that requested the token.

          - `Azure object`

            Asserting party: the Azure subscription the organization is bound to.

            - `type: optional "azure"`

              default: azure

            - `subscription_id: string`

          - `Gcp object`

            Asserting party: the GCP project the organization is bound to.

            - `type: optional "gcp"`

              default: gcp

            - `project_number: string`

          - `Oidc object`

            Asserting party: a customer-registered OIDC federation issuer.

            - `type: optional "oidc"`

              default: oidc

            - `issuer: optional string or null`

              The federation issuer's URL. Null when the presented credential failed verification.

        - `ip_address: optional string or null`

        - `subject: optional string or null`

          The provider's verified identifier for the caller; its form depends on the provider.

        - `user_agent: optional string or null`

      - `AttestedDeviceActor object`

        An attested mobile device authenticated via Apple App Attest.

        - `type: optional "attested_device_actor"`

          default: attested_device_actor

        - `external_client_id: string`

        - `kid_hash: string`

        - `ip_address: optional string or null`

        - `user_agent: optional string or null`

    - `id: optional string`

      Unique identifier for the activity e.g. 'activity_abcd1234'

    - `billing_interval: optional string or null`

      Billing interval (e.g. monthly, annual).

    - `created_at: optional string`

      When this activity occurred.

      format: date-time

    - `organization_id: optional string or null`

      Organization ID this activity is associated with

    - `organization_uuid: optional string or null`

      Organization UUID where the activity occurred. Null when the activity is not tied to an organization (for example, login and logout events or calls to the Compliance API).

    - `plan_type: optional string or null`

      Plan type being renewed into (e.g. team).

  - `SubscriptionResumed object`

    A scheduled subscription cancellation was reversed.

    - `type: optional "subscription_resumed"`

      default: subscription_resumed

    - `actor: APIActor or UserActor or UnauthenticatedUserActor or 9 more`

      - `APIActor object`

        - `type: optional "api_actor"`

          default: api_actor

        - `api_key_id: string`

        - `ip_address: string`

        - `user_agent: string`

      - `UserActor object`

        - `type: optional "user_actor"`

          default: user_actor

        - `email_address: string`

          format: email

        - `ip_address: string`

        - `user_agent: string`

        - `user_id: string`

      - `UnauthenticatedUserActor object`

        - `type: optional "unauthenticated_user_actor"`

          default: unauthenticated_user_actor

        - `ip_address: string`

        - `user_agent: string`

        - `unauthenticated_email_address: optional string or null`

          format: email

      - `AnthropicActor object`

        - `type: optional "anthropic_actor"`

          default: anthropic_actor

        - `email_address: optional string or null`

          format: email

      - `SystemActor object`

        Automated background processing performed by Anthropic systems, acting
        without a user or customer credential.

        - `type: optional "system_actor"`

          default: system_actor

        - `service: optional string or null`

          Name of the automated process that performed the action, when known.

      - `AgentActor object`

        An agent acting under its own identity rather than a user's.

        - `type: optional "agent_actor"`

          default: agent_actor

        - `agent_id: string`

          The agent's ID, such as "cagt_01HX...".

      - `AdminAPIKeyActor object`

        - `type: optional "admin_api_key_actor"`

          default: admin_api_key_actor

        - `admin_api_key_id: string`

        - `ip_address: string`

        - `user_agent: string`

      - `ServiceAccountActor object`

        - `type: optional "service_account_actor"`

          default: service_account_actor

        - `ip_address: string`

        - `service_account_id: string`

        - `user_agent: string`

      - `ScimDirectorySyncActor object`

        - `type: optional "scim_directory_sync_actor"`

          default: scim_directory_sync_actor

        - `directory_id: string`

        - `workos_event_id: string`

        - `idp_connection_type: optional string or null`

      - `FederatedIdentityActor object`

        A federated external workload authenticated via a verified OIDC token.

        Carries the verified issuer, subject, and audience claims from the
        presented JWT.

        - `type: optional "federated_identity_actor"`

          default: federated_identity_actor

        - `issuer: string`

        - `subject: string`

        - `audience: optional array of string`

        - `ip_address: optional string or null`

        - `user_agent: optional string or null`

      - `FederatedActor object`

        An external identity asserted by a trusted provider — a cloud-provider
        gateway or a customer-registered federation issuer — acting without an
        Anthropic-provisioned account or service account.

        - `type: optional "federated_actor"`

          default: federated_actor

        - `provider: Aws or Azure or Gcp or Oidc`

          - `Aws object`

            Asserting party: the AWS account the organization is bound to.

            - `type: optional "aws"`

              default: aws

            - `account_id: string`

            - `signed_principal: string`

              The AWS-signed ARN of the IAM principal that requested the token.

          - `Azure object`

            Asserting party: the Azure subscription the organization is bound to.

            - `type: optional "azure"`

              default: azure

            - `subscription_id: string`

          - `Gcp object`

            Asserting party: the GCP project the organization is bound to.

            - `type: optional "gcp"`

              default: gcp

            - `project_number: string`

          - `Oidc object`

            Asserting party: a customer-registered OIDC federation issuer.

            - `type: optional "oidc"`

              default: oidc

            - `issuer: optional string or null`

              The federation issuer's URL. Null when the presented credential failed verification.

        - `ip_address: optional string or null`

        - `subject: optional string or null`

          The provider's verified identifier for the caller; its form depends on the provider.

        - `user_agent: optional string or null`

      - `AttestedDeviceActor object`

        An attested mobile device authenticated via Apple App Attest.

        - `type: optional "attested_device_actor"`

          default: attested_device_actor

        - `external_client_id: string`

        - `kid_hash: string`

        - `ip_address: optional string or null`

        - `user_agent: optional string or null`

    - `id: optional string`

      Unique identifier for the activity e.g. 'activity_abcd1234'

    - `created_at: optional string`

      When this activity occurred.

      format: date-time

    - `organization_id: optional string or null`

      Organization ID this activity is associated with

    - `organization_uuid: optional string or null`

      Organization UUID where the activity occurred. Null when the activity is not tied to an organization (for example, login and logout events or calls to the Compliance API).

  - `SubscriptionStarted object`

    A new subscription was created (Team or Enterprise).

    - `type: optional "subscription_started"`

      default: subscription_started

    - `actor: APIActor or UserActor or UnauthenticatedUserActor or 9 more`

      - `APIActor object`

        - `type: optional "api_actor"`

          default: api_actor

        - `api_key_id: string`

        - `ip_address: string`

        - `user_agent: string`

      - `UserActor object`

        - `type: optional "user_actor"`

          default: user_actor

        - `email_address: string`

          format: email

        - `ip_address: string`

        - `user_agent: string`

        - `user_id: string`

      - `UnauthenticatedUserActor object`

        - `type: optional "unauthenticated_user_actor"`

          default: unauthenticated_user_actor

        - `ip_address: string`

        - `user_agent: string`

        - `unauthenticated_email_address: optional string or null`

          format: email

      - `AnthropicActor object`

        - `type: optional "anthropic_actor"`

          default: anthropic_actor

        - `email_address: optional string or null`

          format: email

      - `SystemActor object`

        Automated background processing performed by Anthropic systems, acting
        without a user or customer credential.

        - `type: optional "system_actor"`

          default: system_actor

        - `service: optional string or null`

          Name of the automated process that performed the action, when known.

      - `AgentActor object`

        An agent acting under its own identity rather than a user's.

        - `type: optional "agent_actor"`

          default: agent_actor

        - `agent_id: string`

          The agent's ID, such as "cagt_01HX...".

      - `AdminAPIKeyActor object`

        - `type: optional "admin_api_key_actor"`

          default: admin_api_key_actor

        - `admin_api_key_id: string`

        - `ip_address: string`

        - `user_agent: string`

      - `ServiceAccountActor object`

        - `type: optional "service_account_actor"`

          default: service_account_actor

        - `ip_address: string`

        - `service_account_id: string`

        - `user_agent: string`

      - `ScimDirectorySyncActor object`

        - `type: optional "scim_directory_sync_actor"`

          default: scim_directory_sync_actor

        - `directory_id: string`

        - `workos_event_id: string`

        - `idp_connection_type: optional string or null`

      - `FederatedIdentityActor object`

        A federated external workload authenticated via a verified OIDC token.

        Carries the verified issuer, subject, and audience claims from the
        presented JWT.

        - `type: optional "federated_identity_actor"`

          default: federated_identity_actor

        - `issuer: string`

        - `subject: string`

        - `audience: optional array of string`

        - `ip_address: optional string or null`

        - `user_agent: optional string or null`

      - `FederatedActor object`

        An external identity asserted by a trusted provider — a cloud-provider
        gateway or a customer-registered federation issuer — acting without an
        Anthropic-provisioned account or service account.

        - `type: optional "federated_actor"`

          default: federated_actor

        - `provider: Aws or Azure or Gcp or Oidc`

          - `Aws object`

            Asserting party: the AWS account the organization is bound to.

            - `type: optional "aws"`

              default: aws

            - `account_id: string`

            - `signed_principal: string`

              The AWS-signed ARN of the IAM principal that requested the token.

          - `Azure object`

            Asserting party: the Azure subscription the organization is bound to.

            - `type: optional "azure"`

              default: azure

            - `subscription_id: string`

          - `Gcp object`

            Asserting party: the GCP project the organization is bound to.

            - `type: optional "gcp"`

              default: gcp

            - `project_number: string`

          - `Oidc object`

            Asserting party: a customer-registered OIDC federation issuer.

            - `type: optional "oidc"`

              default: oidc

            - `issuer: optional string or null`

              The federation issuer's URL. Null when the presented credential failed verification.

        - `ip_address: optional string or null`

        - `subject: optional string or null`

          The provider's verified identifier for the caller; its form depends on the provider.

        - `user_agent: optional string or null`

      - `AttestedDeviceActor object`

        An attested mobile device authenticated via Apple App Attest.

        - `type: optional "attested_device_actor"`

          default: attested_device_actor

        - `external_client_id: string`

        - `kid_hash: string`

        - `ip_address: optional string or null`

        - `user_agent: optional string or null`

    - `id: optional string`

      Unique identifier for the activity e.g. 'activity_abcd1234'

    - `billing_interval: optional string or null`

      Billing interval (e.g. monthly, annual).

    - `created_at: optional string`

      When this activity occurred.

      format: date-time

    - `organization_id: optional string or null`

      Organization ID this activity is associated with

    - `organization_uuid: optional string or null`

      Organization UUID where the activity occurred. Null when the activity is not tied to an organization (for example, login and logout events or calls to the Compliance API).

    - `plan_type: optional string or null`

      Type of subscription started (e.g. team, enterprise).

    - `seat_count: optional number or null`

      Number of seats purchased.

  - `SubscriptionUpgraded object`

    Subscription plan was upgraded (e.g. Team to Enterprise).

    - `type: optional "subscription_upgraded"`

      default: subscription_upgraded

    - `actor: APIActor or UserActor or UnauthenticatedUserActor or 9 more`

      - `APIActor object`

        - `type: optional "api_actor"`

          default: api_actor

        - `api_key_id: string`

        - `ip_address: string`

        - `user_agent: string`

      - `UserActor object`

        - `type: optional "user_actor"`

          default: user_actor

        - `email_address: string`

          format: email

        - `ip_address: string`

        - `user_agent: string`

        - `user_id: string`

      - `UnauthenticatedUserActor object`

        - `type: optional "unauthenticated_user_actor"`

          default: unauthenticated_user_actor

        - `ip_address: string`

        - `user_agent: string`

        - `unauthenticated_email_address: optional string or null`

          format: email

      - `AnthropicActor object`

        - `type: optional "anthropic_actor"`

          default: anthropic_actor

        - `email_address: optional string or null`

          format: email

      - `SystemActor object`

        Automated background processing performed by Anthropic systems, acting
        without a user or customer credential.

        - `type: optional "system_actor"`

          default: system_actor

        - `service: optional string or null`

          Name of the automated process that performed the action, when known.

      - `AgentActor object`

        An agent acting under its own identity rather than a user's.

        - `type: optional "agent_actor"`

          default: agent_actor

        - `agent_id: string`

          The agent's ID, such as "cagt_01HX...".

      - `AdminAPIKeyActor object`

        - `type: optional "admin_api_key_actor"`

          default: admin_api_key_actor

        - `admin_api_key_id: string`

        - `ip_address: string`

        - `user_agent: string`

      - `ServiceAccountActor object`

        - `type: optional "service_account_actor"`

          default: service_account_actor

        - `ip_address: string`

        - `service_account_id: string`

        - `user_agent: string`

      - `ScimDirectorySyncActor object`

        - `type: optional "scim_directory_sync_actor"`

          default: scim_directory_sync_actor

        - `directory_id: string`

        - `workos_event_id: string`

        - `idp_connection_type: optional string or null`

      - `FederatedIdentityActor object`

        A federated external workload authenticated via a verified OIDC token.

        Carries the verified issuer, subject, and audience claims from the
        presented JWT.

        - `type: optional "federated_identity_actor"`

          default: federated_identity_actor

        - `issuer: string`

        - `subject: string`

        - `audience: optional array of string`

        - `ip_address: optional string or null`

        - `user_agent: optional string or null`

      - `FederatedActor object`

        An external identity asserted by a trusted provider — a cloud-provider
        gateway or a customer-registered federation issuer — acting without an
        Anthropic-provisioned account or service account.

        - `type: optional "federated_actor"`

          default: federated_actor

        - `provider: Aws or Azure or Gcp or Oidc`

          - `Aws object`

            Asserting party: the AWS account the organization is bound to.

            - `type: optional "aws"`

              default: aws

            - `account_id: string`

            - `signed_principal: string`

              The AWS-signed ARN of the IAM principal that requested the token.

          - `Azure object`

            Asserting party: the Azure subscription the organization is bound to.

            - `type: optional "azure"`

              default: azure

            - `subscription_id: string`

          - `Gcp object`

            Asserting party: the GCP project the organization is bound to.

            - `type: optional "gcp"`

              default: gcp

            - `project_number: string`

          - `Oidc object`

            Asserting party: a customer-registered OIDC federation issuer.

            - `type: optional "oidc"`

              default: oidc

            - `issuer: optional string or null`

              The federation issuer's URL. Null when the presented credential failed verification.

        - `ip_address: optional string or null`

        - `subject: optional string or null`

          The provider's verified identifier for the caller; its form depends on the provider.

        - `user_agent: optional string or null`

      - `AttestedDeviceActor object`

        An attested mobile device authenticated via Apple App Attest.

        - `type: optional "attested_device_actor"`

          default: attested_device_actor

        - `external_client_id: string`

        - `kid_hash: string`

        - `ip_address: optional string or null`

        - `user_agent: optional string or null`

    - `id: optional string`

      Unique identifier for the activity e.g. 'activity_abcd1234'

    - `created_at: optional string`

      When this activity occurred.

      format: date-time

    - `new_plan: optional string or null`

      New plan type after upgrade.

    - `old_plan: optional string or null`

      Previous plan type.

    - `organization_id: optional string or null`

      Organization ID this activity is associated with

    - `organization_uuid: optional string or null`

      Organization UUID where the activity occurred. Null when the activity is not tied to an organization (for example, login and logout events or calls to the Compliance API).

  - `TrustedDeviceCredentialRotated object`

    The identity-verification credential of a trusted device was rotated to a new key.

    - `type: optional "trusted_device_credential_rotated"`

      default: trusted_device_credential_rotated

    - `actor: APIActor or UserActor or UnauthenticatedUserActor or 9 more`

      - `APIActor object`

        - `type: optional "api_actor"`

          default: api_actor

        - `api_key_id: string`

        - `ip_address: string`

        - `user_agent: string`

      - `UserActor object`

        - `type: optional "user_actor"`

          default: user_actor

        - `email_address: string`

          format: email

        - `ip_address: string`

        - `user_agent: string`

        - `user_id: string`

      - `UnauthenticatedUserActor object`

        - `type: optional "unauthenticated_user_actor"`

          default: unauthenticated_user_actor

        - `ip_address: string`

        - `user_agent: string`

        - `unauthenticated_email_address: optional string or null`

          format: email

      - `AnthropicActor object`

        - `type: optional "anthropic_actor"`

          default: anthropic_actor

        - `email_address: optional string or null`

          format: email

      - `SystemActor object`

        Automated background processing performed by Anthropic systems, acting
        without a user or customer credential.

        - `type: optional "system_actor"`

          default: system_actor

        - `service: optional string or null`

          Name of the automated process that performed the action, when known.

      - `AgentActor object`

        An agent acting under its own identity rather than a user's.

        - `type: optional "agent_actor"`

          default: agent_actor

        - `agent_id: string`

          The agent's ID, such as "cagt_01HX...".

      - `AdminAPIKeyActor object`

        - `type: optional "admin_api_key_actor"`

          default: admin_api_key_actor

        - `admin_api_key_id: string`

        - `ip_address: string`

        - `user_agent: string`

      - `ServiceAccountActor object`

        - `type: optional "service_account_actor"`

          default: service_account_actor

        - `ip_address: string`

        - `service_account_id: string`

        - `user_agent: string`

      - `ScimDirectorySyncActor object`

        - `type: optional "scim_directory_sync_actor"`

          default: scim_directory_sync_actor

        - `directory_id: string`

        - `workos_event_id: string`

        - `idp_connection_type: optional string or null`

      - `FederatedIdentityActor object`

        A federated external workload authenticated via a verified OIDC token.

        Carries the verified issuer, subject, and audience claims from the
        presented JWT.

        - `type: optional "federated_identity_actor"`

          default: federated_identity_actor

        - `issuer: string`

        - `subject: string`

        - `audience: optional array of string`

        - `ip_address: optional string or null`

        - `user_agent: optional string or null`

      - `FederatedActor object`

        An external identity asserted by a trusted provider — a cloud-provider
        gateway or a customer-registered federation issuer — acting without an
        Anthropic-provisioned account or service account.

        - `type: optional "federated_actor"`

          default: federated_actor

        - `provider: Aws or Azure or Gcp or Oidc`

          - `Aws object`

            Asserting party: the AWS account the organization is bound to.

            - `type: optional "aws"`

              default: aws

            - `account_id: string`

            - `signed_principal: string`

              The AWS-signed ARN of the IAM principal that requested the token.

          - `Azure object`

            Asserting party: the Azure subscription the organization is bound to.

            - `type: optional "azure"`

              default: azure

            - `subscription_id: string`

          - `Gcp object`

            Asserting party: the GCP project the organization is bound to.

            - `type: optional "gcp"`

              default: gcp

            - `project_number: string`

          - `Oidc object`

            Asserting party: a customer-registered OIDC federation issuer.

            - `type: optional "oidc"`

              default: oidc

            - `issuer: optional string or null`

              The federation issuer's URL. Null when the presented credential failed verification.

        - `ip_address: optional string or null`

        - `subject: optional string or null`

          The provider's verified identifier for the caller; its form depends on the provider.

        - `user_agent: optional string or null`

      - `AttestedDeviceActor object`

        An attested mobile device authenticated via Apple App Attest.

        - `type: optional "attested_device_actor"`

          default: attested_device_actor

        - `external_client_id: string`

        - `kid_hash: string`

        - `ip_address: optional string or null`

        - `user_agent: optional string or null`

    - `trusted_device_id: string`

      Identifier of the device whose credential was rotated, e.g. "tdev_...".

    - `id: optional string`

      Unique identifier for the activity e.g. 'activity_abcd1234'

    - `created_at: optional string`

      When this activity occurred.

      format: date-time

    - `organization_id: optional string or null`

      Organization ID this activity is associated with

    - `organization_uuid: optional string or null`

      Organization UUID where the activity occurred. Null when the activity is not tied to an organization (for example, login and logout events or calls to the Compliance API).

  - `TrustedDeviceEnrolled object`

    A device was enrolled as a trusted device for the user's account. Trusted devices can be used to confirm the user's identity for sensitive actions.

    - `type: optional "trusted_device_enrolled"`

      default: trusted_device_enrolled

    - `actor: APIActor or UserActor or UnauthenticatedUserActor or 9 more`

      - `APIActor object`

        - `type: optional "api_actor"`

          default: api_actor

        - `api_key_id: string`

        - `ip_address: string`

        - `user_agent: string`

      - `UserActor object`

        - `type: optional "user_actor"`

          default: user_actor

        - `email_address: string`

          format: email

        - `ip_address: string`

        - `user_agent: string`

        - `user_id: string`

      - `UnauthenticatedUserActor object`

        - `type: optional "unauthenticated_user_actor"`

          default: unauthenticated_user_actor

        - `ip_address: string`

        - `user_agent: string`

        - `unauthenticated_email_address: optional string or null`

          format: email

      - `AnthropicActor object`

        - `type: optional "anthropic_actor"`

          default: anthropic_actor

        - `email_address: optional string or null`

          format: email

      - `SystemActor object`

        Automated background processing performed by Anthropic systems, acting
        without a user or customer credential.

        - `type: optional "system_actor"`

          default: system_actor

        - `service: optional string or null`

          Name of the automated process that performed the action, when known.

      - `AgentActor object`

        An agent acting under its own identity rather than a user's.

        - `type: optional "agent_actor"`

          default: agent_actor

        - `agent_id: string`

          The agent's ID, such as "cagt_01HX...".

      - `AdminAPIKeyActor object`

        - `type: optional "admin_api_key_actor"`

          default: admin_api_key_actor

        - `admin_api_key_id: string`

        - `ip_address: string`

        - `user_agent: string`

      - `ServiceAccountActor object`

        - `type: optional "service_account_actor"`

          default: service_account_actor

        - `ip_address: string`

        - `service_account_id: string`

        - `user_agent: string`

      - `ScimDirectorySyncActor object`

        - `type: optional "scim_directory_sync_actor"`

          default: scim_directory_sync_actor

        - `directory_id: string`

        - `workos_event_id: string`

        - `idp_connection_type: optional string or null`

      - `FederatedIdentityActor object`

        A federated external workload authenticated via a verified OIDC token.

        Carries the verified issuer, subject, and audience claims from the
        presented JWT.

        - `type: optional "federated_identity_actor"`

          default: federated_identity_actor

        - `issuer: string`

        - `subject: string`

        - `audience: optional array of string`

        - `ip_address: optional string or null`

        - `user_agent: optional string or null`

      - `FederatedActor object`

        An external identity asserted by a trusted provider — a cloud-provider
        gateway or a customer-registered federation issuer — acting without an
        Anthropic-provisioned account or service account.

        - `type: optional "federated_actor"`

          default: federated_actor

        - `provider: Aws or Azure or Gcp or Oidc`

          - `Aws object`

            Asserting party: the AWS account the organization is bound to.

            - `type: optional "aws"`

              default: aws

            - `account_id: string`

            - `signed_principal: string`

              The AWS-signed ARN of the IAM principal that requested the token.

          - `Azure object`

            Asserting party: the Azure subscription the organization is bound to.

            - `type: optional "azure"`

              default: azure

            - `subscription_id: string`

          - `Gcp object`

            Asserting party: the GCP project the organization is bound to.

            - `type: optional "gcp"`

              default: gcp

            - `project_number: string`

          - `Oidc object`

            Asserting party: a customer-registered OIDC federation issuer.

            - `type: optional "oidc"`

              default: oidc

            - `issuer: optional string or null`

              The federation issuer's URL. Null when the presented credential failed verification.

        - `ip_address: optional string or null`

        - `subject: optional string or null`

          The provider's verified identifier for the caller; its form depends on the provider.

        - `user_agent: optional string or null`

      - `AttestedDeviceActor object`

        An attested mobile device authenticated via Apple App Attest.

        - `type: optional "attested_device_actor"`

          default: attested_device_actor

        - `external_client_id: string`

        - `kid_hash: string`

        - `ip_address: optional string or null`

        - `user_agent: optional string or null`

    - `enrollment_method: "oauth" or "session" or "unspecified"`

      How the user confirmed their identity when enrolling the device.

      - `"oauth"`

      - `"session"`

      - `"unspecified"`

    - `platform: "android" or "claude_in_slack" or "desktop_app" or 4 more`

      The kind of client the enrollment request came from.

      - `"android"`

      - `"claude_in_slack"`

      - `"desktop_app"`

      - `"ios"`

      - `"unspecified"`

      - `"web_claude_ai"`

      - `"web_console"`

    - `trusted_device_id: string`

      Identifier of the device that was enrolled, e.g. "tdev_...".

    - `id: optional string`

      Unique identifier for the activity e.g. 'activity_abcd1234'

    - `created_at: optional string`

      When this activity occurred.

      format: date-time

    - `organization_id: optional string or null`

      Organization ID this activity is associated with

    - `organization_uuid: optional string or null`

      Organization UUID where the activity occurred. Null when the activity is not tied to an organization (for example, login and logout events or calls to the Compliance API).

  - `TrustedDeviceRevoked object`

    A trusted device was removed from the user's account.

    - `type: optional "trusted_device_revoked"`

      default: trusted_device_revoked

    - `actor: APIActor or UserActor or UnauthenticatedUserActor or 9 more`

      - `APIActor object`

        - `type: optional "api_actor"`

          default: api_actor

        - `api_key_id: string`

        - `ip_address: string`

        - `user_agent: string`

      - `UserActor object`

        - `type: optional "user_actor"`

          default: user_actor

        - `email_address: string`

          format: email

        - `ip_address: string`

        - `user_agent: string`

        - `user_id: string`

      - `UnauthenticatedUserActor object`

        - `type: optional "unauthenticated_user_actor"`

          default: unauthenticated_user_actor

        - `ip_address: string`

        - `user_agent: string`

        - `unauthenticated_email_address: optional string or null`

          format: email

      - `AnthropicActor object`

        - `type: optional "anthropic_actor"`

          default: anthropic_actor

        - `email_address: optional string or null`

          format: email

      - `SystemActor object`

        Automated background processing performed by Anthropic systems, acting
        without a user or customer credential.

        - `type: optional "system_actor"`

          default: system_actor

        - `service: optional string or null`

          Name of the automated process that performed the action, when known.

      - `AgentActor object`

        An agent acting under its own identity rather than a user's.

        - `type: optional "agent_actor"`

          default: agent_actor

        - `agent_id: string`

          The agent's ID, such as "cagt_01HX...".

      - `AdminAPIKeyActor object`

        - `type: optional "admin_api_key_actor"`

          default: admin_api_key_actor

        - `admin_api_key_id: string`

        - `ip_address: string`

        - `user_agent: string`

      - `ServiceAccountActor object`

        - `type: optional "service_account_actor"`

          default: service_account_actor

        - `ip_address: string`

        - `service_account_id: string`

        - `user_agent: string`

      - `ScimDirectorySyncActor object`

        - `type: optional "scim_directory_sync_actor"`

          default: scim_directory_sync_actor

        - `directory_id: string`

        - `workos_event_id: string`

        - `idp_connection_type: optional string or null`

      - `FederatedIdentityActor object`

        A federated external workload authenticated via a verified OIDC token.

        Carries the verified issuer, subject, and audience claims from the
        presented JWT.

        - `type: optional "federated_identity_actor"`

          default: federated_identity_actor

        - `issuer: string`

        - `subject: string`

        - `audience: optional array of string`

        - `ip_address: optional string or null`

        - `user_agent: optional string or null`

      - `FederatedActor object`

        An external identity asserted by a trusted provider — a cloud-provider
        gateway or a customer-registered federation issuer — acting without an
        Anthropic-provisioned account or service account.

        - `type: optional "federated_actor"`

          default: federated_actor

        - `provider: Aws or Azure or Gcp or Oidc`

          - `Aws object`

            Asserting party: the AWS account the organization is bound to.

            - `type: optional "aws"`

              default: aws

            - `account_id: string`

            - `signed_principal: string`

              The AWS-signed ARN of the IAM principal that requested the token.

          - `Azure object`

            Asserting party: the Azure subscription the organization is bound to.

            - `type: optional "azure"`

              default: azure

            - `subscription_id: string`

          - `Gcp object`

            Asserting party: the GCP project the organization is bound to.

            - `type: optional "gcp"`

              default: gcp

            - `project_number: string`

          - `Oidc object`

            Asserting party: a customer-registered OIDC federation issuer.

            - `type: optional "oidc"`

              default: oidc

            - `issuer: optional string or null`

              The federation issuer's URL. Null when the presented credential failed verification.

        - `ip_address: optional string or null`

        - `subject: optional string or null`

          The provider's verified identifier for the caller; its form depends on the provider.

        - `user_agent: optional string or null`

      - `AttestedDeviceActor object`

        An attested mobile device authenticated via Apple App Attest.

        - `type: optional "attested_device_actor"`

          default: attested_device_actor

        - `external_client_id: string`

        - `kid_hash: string`

        - `ip_address: optional string or null`

        - `user_agent: optional string or null`

    - `reason: "org_member_removed" or "superseded" or "unspecified" or "user_revoked"`

      Why the device trust was removed.

      - `"org_member_removed"`

      - `"superseded"`

      - `"unspecified"`

      - `"user_revoked"`

    - `id: optional string`

      Unique identifier for the activity e.g. 'activity_abcd1234'

    - `created_at: optional string`

      When this activity occurred.

      format: date-time

    - `organization_id: optional string or null`

      Organization ID this activity is associated with

    - `organization_uuid: optional string or null`

      Organization UUID where the activity occurred. Null when the activity is not tied to an organization (for example, login and logout events or calls to the Compliance API).

    - `revoked_count: optional number or null`

      Number of devices removed. Set when a security action removed all of the user's trusted devices at once; absent when a single device was removed (see trusted_device_id).

    - `trusted_device_id: optional string or null`

      Identifier of the device that was removed, e.g. "tdev_...". Set when a single device was removed; absent when several devices were removed at once (see revoked_count).

  - `TunnelArchived object`

    An MCP tunnel was archived.

    - `type: optional "tunnel_archived"`

      default: tunnel_archived

    - `actor: APIActor or UserActor or UnauthenticatedUserActor or 9 more`

      - `APIActor object`

        - `type: optional "api_actor"`

          default: api_actor

        - `api_key_id: string`

        - `ip_address: string`

        - `user_agent: string`

      - `UserActor object`

        - `type: optional "user_actor"`

          default: user_actor

        - `email_address: string`

          format: email

        - `ip_address: string`

        - `user_agent: string`

        - `user_id: string`

      - `UnauthenticatedUserActor object`

        - `type: optional "unauthenticated_user_actor"`

          default: unauthenticated_user_actor

        - `ip_address: string`

        - `user_agent: string`

        - `unauthenticated_email_address: optional string or null`

          format: email

      - `AnthropicActor object`

        - `type: optional "anthropic_actor"`

          default: anthropic_actor

        - `email_address: optional string or null`

          format: email

      - `SystemActor object`

        Automated background processing performed by Anthropic systems, acting
        without a user or customer credential.

        - `type: optional "system_actor"`

          default: system_actor

        - `service: optional string or null`

          Name of the automated process that performed the action, when known.

      - `AgentActor object`

        An agent acting under its own identity rather than a user's.

        - `type: optional "agent_actor"`

          default: agent_actor

        - `agent_id: string`

          The agent's ID, such as "cagt_01HX...".

      - `AdminAPIKeyActor object`

        - `type: optional "admin_api_key_actor"`

          default: admin_api_key_actor

        - `admin_api_key_id: string`

        - `ip_address: string`

        - `user_agent: string`

      - `ServiceAccountActor object`

        - `type: optional "service_account_actor"`

          default: service_account_actor

        - `ip_address: string`

        - `service_account_id: string`

        - `user_agent: string`

      - `ScimDirectorySyncActor object`

        - `type: optional "scim_directory_sync_actor"`

          default: scim_directory_sync_actor

        - `directory_id: string`

        - `workos_event_id: string`

        - `idp_connection_type: optional string or null`

      - `FederatedIdentityActor object`

        A federated external workload authenticated via a verified OIDC token.

        Carries the verified issuer, subject, and audience claims from the
        presented JWT.

        - `type: optional "federated_identity_actor"`

          default: federated_identity_actor

        - `issuer: string`

        - `subject: string`

        - `audience: optional array of string`

        - `ip_address: optional string or null`

        - `user_agent: optional string or null`

      - `FederatedActor object`

        An external identity asserted by a trusted provider — a cloud-provider
        gateway or a customer-registered federation issuer — acting without an
        Anthropic-provisioned account or service account.

        - `type: optional "federated_actor"`

          default: federated_actor

        - `provider: Aws or Azure or Gcp or Oidc`

          - `Aws object`

            Asserting party: the AWS account the organization is bound to.

            - `type: optional "aws"`

              default: aws

            - `account_id: string`

            - `signed_principal: string`

              The AWS-signed ARN of the IAM principal that requested the token.

          - `Azure object`

            Asserting party: the Azure subscription the organization is bound to.

            - `type: optional "azure"`

              default: azure

            - `subscription_id: string`

          - `Gcp object`

            Asserting party: the GCP project the organization is bound to.

            - `type: optional "gcp"`

              default: gcp

            - `project_number: string`

          - `Oidc object`

            Asserting party: a customer-registered OIDC federation issuer.

            - `type: optional "oidc"`

              default: oidc

            - `issuer: optional string or null`

              The federation issuer's URL. Null when the presented credential failed verification.

        - `ip_address: optional string or null`

        - `subject: optional string or null`

          The provider's verified identifier for the caller; its form depends on the provider.

        - `user_agent: optional string or null`

      - `AttestedDeviceActor object`

        An attested mobile device authenticated via Apple App Attest.

        - `type: optional "attested_device_actor"`

          default: attested_device_actor

        - `external_client_id: string`

        - `kid_hash: string`

        - `ip_address: optional string or null`

        - `user_agent: optional string or null`

    - `tunnel_id: string`

    - `id: optional string`

      Unique identifier for the activity e.g. 'activity_abcd1234'

    - `created_at: optional string`

      When this activity occurred.

      format: date-time

    - `organization_id: optional string or null`

      Organization ID this activity is associated with

    - `organization_uuid: optional string or null`

      Organization UUID where the activity occurred. Null when the activity is not tied to an organization (for example, login and logout events or calls to the Compliance API).

  - `TunnelCertificateAdded object`

    An inner-TLS CA certificate was added to a tunnel.

    - `type: optional "tunnel_certificate_added"`

      default: tunnel_certificate_added

    - `actor: APIActor or UserActor or UnauthenticatedUserActor or 9 more`

      - `APIActor object`

        - `type: optional "api_actor"`

          default: api_actor

        - `api_key_id: string`

        - `ip_address: string`

        - `user_agent: string`

      - `UserActor object`

        - `type: optional "user_actor"`

          default: user_actor

        - `email_address: string`

          format: email

        - `ip_address: string`

        - `user_agent: string`

        - `user_id: string`

      - `UnauthenticatedUserActor object`

        - `type: optional "unauthenticated_user_actor"`

          default: unauthenticated_user_actor

        - `ip_address: string`

        - `user_agent: string`

        - `unauthenticated_email_address: optional string or null`

          format: email

      - `AnthropicActor object`

        - `type: optional "anthropic_actor"`

          default: anthropic_actor

        - `email_address: optional string or null`

          format: email

      - `SystemActor object`

        Automated background processing performed by Anthropic systems, acting
        without a user or customer credential.

        - `type: optional "system_actor"`

          default: system_actor

        - `service: optional string or null`

          Name of the automated process that performed the action, when known.

      - `AgentActor object`

        An agent acting under its own identity rather than a user's.

        - `type: optional "agent_actor"`

          default: agent_actor

        - `agent_id: string`

          The agent's ID, such as "cagt_01HX...".

      - `AdminAPIKeyActor object`

        - `type: optional "admin_api_key_actor"`

          default: admin_api_key_actor

        - `admin_api_key_id: string`

        - `ip_address: string`

        - `user_agent: string`

      - `ServiceAccountActor object`

        - `type: optional "service_account_actor"`

          default: service_account_actor

        - `ip_address: string`

        - `service_account_id: string`

        - `user_agent: string`

      - `ScimDirectorySyncActor object`

        - `type: optional "scim_directory_sync_actor"`

          default: scim_directory_sync_actor

        - `directory_id: string`

        - `workos_event_id: string`

        - `idp_connection_type: optional string or null`

      - `FederatedIdentityActor object`

        A federated external workload authenticated via a verified OIDC token.

        Carries the verified issuer, subject, and audience claims from the
        presented JWT.

        - `type: optional "federated_identity_actor"`

          default: federated_identity_actor

        - `issuer: string`

        - `subject: string`

        - `audience: optional array of string`

        - `ip_address: optional string or null`

        - `user_agent: optional string or null`

      - `FederatedActor object`

        An external identity asserted by a trusted provider — a cloud-provider
        gateway or a customer-registered federation issuer — acting without an
        Anthropic-provisioned account or service account.

        - `type: optional "federated_actor"`

          default: federated_actor

        - `provider: Aws or Azure or Gcp or Oidc`

          - `Aws object`

            Asserting party: the AWS account the organization is bound to.

            - `type: optional "aws"`

              default: aws

            - `account_id: string`

            - `signed_principal: string`

              The AWS-signed ARN of the IAM principal that requested the token.

          - `Azure object`

            Asserting party: the Azure subscription the organization is bound to.

            - `type: optional "azure"`

              default: azure

            - `subscription_id: string`

          - `Gcp object`

            Asserting party: the GCP project the organization is bound to.

            - `type: optional "gcp"`

              default: gcp

            - `project_number: string`

          - `Oidc object`

            Asserting party: a customer-registered OIDC federation issuer.

            - `type: optional "oidc"`

              default: oidc

            - `issuer: optional string or null`

              The federation issuer's URL. Null when the presented credential failed verification.

        - `ip_address: optional string or null`

        - `subject: optional string or null`

          The provider's verified identifier for the caller; its form depends on the provider.

        - `user_agent: optional string or null`

      - `AttestedDeviceActor object`

        An attested mobile device authenticated via Apple App Attest.

        - `type: optional "attested_device_actor"`

          default: attested_device_actor

        - `external_client_id: string`

        - `kid_hash: string`

        - `ip_address: optional string or null`

        - `user_agent: optional string or null`

    - `certificate_id: string`

    - `tunnel_id: string`

    - `id: optional string`

      Unique identifier for the activity e.g. 'activity_abcd1234'

    - `certificate_fingerprint: optional string or null`

    - `created_at: optional string`

      When this activity occurred.

      format: date-time

    - `organization_id: optional string or null`

      Organization ID this activity is associated with

    - `organization_uuid: optional string or null`

      Organization UUID where the activity occurred. Null when the activity is not tied to an organization (for example, login and logout events or calls to the Compliance API).

  - `TunnelCertificateRevoked object`

    An inner-TLS CA certificate was revoked from a tunnel.

    - `type: optional "tunnel_certificate_revoked"`

      default: tunnel_certificate_revoked

    - `actor: APIActor or UserActor or UnauthenticatedUserActor or 9 more`

      - `APIActor object`

        - `type: optional "api_actor"`

          default: api_actor

        - `api_key_id: string`

        - `ip_address: string`

        - `user_agent: string`

      - `UserActor object`

        - `type: optional "user_actor"`

          default: user_actor

        - `email_address: string`

          format: email

        - `ip_address: string`

        - `user_agent: string`

        - `user_id: string`

      - `UnauthenticatedUserActor object`

        - `type: optional "unauthenticated_user_actor"`

          default: unauthenticated_user_actor

        - `ip_address: string`

        - `user_agent: string`

        - `unauthenticated_email_address: optional string or null`

          format: email

      - `AnthropicActor object`

        - `type: optional "anthropic_actor"`

          default: anthropic_actor

        - `email_address: optional string or null`

          format: email

      - `SystemActor object`

        Automated background processing performed by Anthropic systems, acting
        without a user or customer credential.

        - `type: optional "system_actor"`

          default: system_actor

        - `service: optional string or null`

          Name of the automated process that performed the action, when known.

      - `AgentActor object`

        An agent acting under its own identity rather than a user's.

        - `type: optional "agent_actor"`

          default: agent_actor

        - `agent_id: string`

          The agent's ID, such as "cagt_01HX...".

      - `AdminAPIKeyActor object`

        - `type: optional "admin_api_key_actor"`

          default: admin_api_key_actor

        - `admin_api_key_id: string`

        - `ip_address: string`

        - `user_agent: string`

      - `ServiceAccountActor object`

        - `type: optional "service_account_actor"`

          default: service_account_actor

        - `ip_address: string`

        - `service_account_id: string`

        - `user_agent: string`

      - `ScimDirectorySyncActor object`

        - `type: optional "scim_directory_sync_actor"`

          default: scim_directory_sync_actor

        - `directory_id: string`

        - `workos_event_id: string`

        - `idp_connection_type: optional string or null`

      - `FederatedIdentityActor object`

        A federated external workload authenticated via a verified OIDC token.

        Carries the verified issuer, subject, and audience claims from the
        presented JWT.

        - `type: optional "federated_identity_actor"`

          default: federated_identity_actor

        - `issuer: string`

        - `subject: string`

        - `audience: optional array of string`

        - `ip_address: optional string or null`

        - `user_agent: optional string or null`

      - `FederatedActor object`

        An external identity asserted by a trusted provider — a cloud-provider
        gateway or a customer-registered federation issuer — acting without an
        Anthropic-provisioned account or service account.

        - `type: optional "federated_actor"`

          default: federated_actor

        - `provider: Aws or Azure or Gcp or Oidc`

          - `Aws object`

            Asserting party: the AWS account the organization is bound to.

            - `type: optional "aws"`

              default: aws

            - `account_id: string`

            - `signed_principal: string`

              The AWS-signed ARN of the IAM principal that requested the token.

          - `Azure object`

            Asserting party: the Azure subscription the organization is bound to.

            - `type: optional "azure"`

              default: azure

            - `subscription_id: string`

          - `Gcp object`

            Asserting party: the GCP project the organization is bound to.

            - `type: optional "gcp"`

              default: gcp

            - `project_number: string`

          - `Oidc object`

            Asserting party: a customer-registered OIDC federation issuer.

            - `type: optional "oidc"`

              default: oidc

            - `issuer: optional string or null`

              The federation issuer's URL. Null when the presented credential failed verification.

        - `ip_address: optional string or null`

        - `subject: optional string or null`

          The provider's verified identifier for the caller; its form depends on the provider.

        - `user_agent: optional string or null`

      - `AttestedDeviceActor object`

        An attested mobile device authenticated via Apple App Attest.

        - `type: optional "attested_device_actor"`

          default: attested_device_actor

        - `external_client_id: string`

        - `kid_hash: string`

        - `ip_address: optional string or null`

        - `user_agent: optional string or null`

    - `certificate_id: string`

    - `tunnel_id: string`

    - `id: optional string`

      Unique identifier for the activity e.g. 'activity_abcd1234'

    - `certificate_fingerprint: optional string or null`

    - `created_at: optional string`

      When this activity occurred.

      format: date-time

    - `organization_id: optional string or null`

      Organization ID this activity is associated with

    - `organization_uuid: optional string or null`

      Organization UUID where the activity occurred. Null when the activity is not tied to an organization (for example, login and logout events or calls to the Compliance API).

  - `TunnelCreated object`

    An MCP tunnel was created.

    - `type: optional "tunnel_created"`

      default: tunnel_created

    - `actor: APIActor or UserActor or UnauthenticatedUserActor or 9 more`

      - `APIActor object`

        - `type: optional "api_actor"`

          default: api_actor

        - `api_key_id: string`

        - `ip_address: string`

        - `user_agent: string`

      - `UserActor object`

        - `type: optional "user_actor"`

          default: user_actor

        - `email_address: string`

          format: email

        - `ip_address: string`

        - `user_agent: string`

        - `user_id: string`

      - `UnauthenticatedUserActor object`

        - `type: optional "unauthenticated_user_actor"`

          default: unauthenticated_user_actor

        - `ip_address: string`

        - `user_agent: string`

        - `unauthenticated_email_address: optional string or null`

          format: email

      - `AnthropicActor object`

        - `type: optional "anthropic_actor"`

          default: anthropic_actor

        - `email_address: optional string or null`

          format: email

      - `SystemActor object`

        Automated background processing performed by Anthropic systems, acting
        without a user or customer credential.

        - `type: optional "system_actor"`

          default: system_actor

        - `service: optional string or null`

          Name of the automated process that performed the action, when known.

      - `AgentActor object`

        An agent acting under its own identity rather than a user's.

        - `type: optional "agent_actor"`

          default: agent_actor

        - `agent_id: string`

          The agent's ID, such as "cagt_01HX...".

      - `AdminAPIKeyActor object`

        - `type: optional "admin_api_key_actor"`

          default: admin_api_key_actor

        - `admin_api_key_id: string`

        - `ip_address: string`

        - `user_agent: string`

      - `ServiceAccountActor object`

        - `type: optional "service_account_actor"`

          default: service_account_actor

        - `ip_address: string`

        - `service_account_id: string`

        - `user_agent: string`

      - `ScimDirectorySyncActor object`

        - `type: optional "scim_directory_sync_actor"`

          default: scim_directory_sync_actor

        - `directory_id: string`

        - `workos_event_id: string`

        - `idp_connection_type: optional string or null`

      - `FederatedIdentityActor object`

        A federated external workload authenticated via a verified OIDC token.

        Carries the verified issuer, subject, and audience claims from the
        presented JWT.

        - `type: optional "federated_identity_actor"`

          default: federated_identity_actor

        - `issuer: string`

        - `subject: string`

        - `audience: optional array of string`

        - `ip_address: optional string or null`

        - `user_agent: optional string or null`

      - `FederatedActor object`

        An external identity asserted by a trusted provider — a cloud-provider
        gateway or a customer-registered federation issuer — acting without an
        Anthropic-provisioned account or service account.

        - `type: optional "federated_actor"`

          default: federated_actor

        - `provider: Aws or Azure or Gcp or Oidc`

          - `Aws object`

            Asserting party: the AWS account the organization is bound to.

            - `type: optional "aws"`

              default: aws

            - `account_id: string`

            - `signed_principal: string`

              The AWS-signed ARN of the IAM principal that requested the token.

          - `Azure object`

            Asserting party: the Azure subscription the organization is bound to.

            - `type: optional "azure"`

              default: azure

            - `subscription_id: string`

          - `Gcp object`

            Asserting party: the GCP project the organization is bound to.

            - `type: optional "gcp"`

              default: gcp

            - `project_number: string`

          - `Oidc object`

            Asserting party: a customer-registered OIDC federation issuer.

            - `type: optional "oidc"`

              default: oidc

            - `issuer: optional string or null`

              The federation issuer's URL. Null when the presented credential failed verification.

        - `ip_address: optional string or null`

        - `subject: optional string or null`

          The provider's verified identifier for the caller; its form depends on the provider.

        - `user_agent: optional string or null`

      - `AttestedDeviceActor object`

        An attested mobile device authenticated via Apple App Attest.

        - `type: optional "attested_device_actor"`

          default: attested_device_actor

        - `external_client_id: string`

        - `kid_hash: string`

        - `ip_address: optional string or null`

        - `user_agent: optional string or null`

    - `tunnel_id: string`

    - `id: optional string`

      Unique identifier for the activity e.g. 'activity_abcd1234'

    - `created_at: optional string`

      When this activity occurred.

      format: date-time

    - `organization_id: optional string or null`

      Organization ID this activity is associated with

    - `organization_uuid: optional string or null`

      Organization UUID where the activity occurred. Null when the activity is not tied to an organization (for example, login and logout events or calls to the Compliance API).

    - `tunnel_token_id: optional string or null`

      Id of the tunnel token issued with the tunnel and returned once in the create response; set only when creating the tunnel also issued its token, and absent for a tunnel whose token is revealed separately

  - `TunnelTokenMinted object`

    An access token for MCP tunnels was created.

    - `type: optional "tunnel_token_minted"`

      default: tunnel_token_minted

    - `actor: APIActor or UserActor or UnauthenticatedUserActor or 9 more`

      - `APIActor object`

        - `type: optional "api_actor"`

          default: api_actor

        - `api_key_id: string`

        - `ip_address: string`

        - `user_agent: string`

      - `UserActor object`

        - `type: optional "user_actor"`

          default: user_actor

        - `email_address: string`

          format: email

        - `ip_address: string`

        - `user_agent: string`

        - `user_id: string`

      - `UnauthenticatedUserActor object`

        - `type: optional "unauthenticated_user_actor"`

          default: unauthenticated_user_actor

        - `ip_address: string`

        - `user_agent: string`

        - `unauthenticated_email_address: optional string or null`

          format: email

      - `AnthropicActor object`

        - `type: optional "anthropic_actor"`

          default: anthropic_actor

        - `email_address: optional string or null`

          format: email

      - `SystemActor object`

        Automated background processing performed by Anthropic systems, acting
        without a user or customer credential.

        - `type: optional "system_actor"`

          default: system_actor

        - `service: optional string or null`

          Name of the automated process that performed the action, when known.

      - `AgentActor object`

        An agent acting under its own identity rather than a user's.

        - `type: optional "agent_actor"`

          default: agent_actor

        - `agent_id: string`

          The agent's ID, such as "cagt_01HX...".

      - `AdminAPIKeyActor object`

        - `type: optional "admin_api_key_actor"`

          default: admin_api_key_actor

        - `admin_api_key_id: string`

        - `ip_address: string`

        - `user_agent: string`

      - `ServiceAccountActor object`

        - `type: optional "service_account_actor"`

          default: service_account_actor

        - `ip_address: string`

        - `service_account_id: string`

        - `user_agent: string`

      - `ScimDirectorySyncActor object`

        - `type: optional "scim_directory_sync_actor"`

          default: scim_directory_sync_actor

        - `directory_id: string`

        - `workos_event_id: string`

        - `idp_connection_type: optional string or null`

      - `FederatedIdentityActor object`

        A federated external workload authenticated via a verified OIDC token.

        Carries the verified issuer, subject, and audience claims from the
        presented JWT.

        - `type: optional "federated_identity_actor"`

          default: federated_identity_actor

        - `issuer: string`

        - `subject: string`

        - `audience: optional array of string`

        - `ip_address: optional string or null`

        - `user_agent: optional string or null`

      - `FederatedActor object`

        An external identity asserted by a trusted provider — a cloud-provider
        gateway or a customer-registered federation issuer — acting without an
        Anthropic-provisioned account or service account.

        - `type: optional "federated_actor"`

          default: federated_actor

        - `provider: Aws or Azure or Gcp or Oidc`

          - `Aws object`

            Asserting party: the AWS account the organization is bound to.

            - `type: optional "aws"`

              default: aws

            - `account_id: string`

            - `signed_principal: string`

              The AWS-signed ARN of the IAM principal that requested the token.

          - `Azure object`

            Asserting party: the Azure subscription the organization is bound to.

            - `type: optional "azure"`

              default: azure

            - `subscription_id: string`

          - `Gcp object`

            Asserting party: the GCP project the organization is bound to.

            - `type: optional "gcp"`

              default: gcp

            - `project_number: string`

          - `Oidc object`

            Asserting party: a customer-registered OIDC federation issuer.

            - `type: optional "oidc"`

              default: oidc

            - `issuer: optional string or null`

              The federation issuer's URL. Null when the presented credential failed verification.

        - `ip_address: optional string or null`

        - `subject: optional string or null`

          The provider's verified identifier for the caller; its form depends on the provider.

        - `user_agent: optional string or null`

      - `AttestedDeviceActor object`

        An attested mobile device authenticated via Apple App Attest.

        - `type: optional "attested_device_actor"`

          default: attested_device_actor

        - `external_client_id: string`

        - `kid_hash: string`

        - `ip_address: optional string or null`

        - `user_agent: optional string or null`

    - `token_id: string`

    - `id: optional string`

      Unique identifier for the activity e.g. 'activity_abcd1234'

    - `created_at: optional string`

      When this activity occurred.

      format: date-time

    - `organization_id: optional string or null`

      Organization ID this activity is associated with

    - `organization_uuid: optional string or null`

      Organization UUID where the activity occurred. Null when the activity is not tied to an organization (for example, login and logout events or calls to the Compliance API).

    - `token_name: optional string or null`

    - `tunnel_id: optional string or null`

      Id of the one tunnel that the token is limited to; absent for a token that is not limited to one tunnel

  - `TunnelTokenRevealed object`

    The Cloudflare connector secret for a tunnel was revealed to the caller.

    - `type: optional "tunnel_token_revealed"`

      default: tunnel_token_revealed

    - `actor: APIActor or UserActor or UnauthenticatedUserActor or 9 more`

      - `APIActor object`

        - `type: optional "api_actor"`

          default: api_actor

        - `api_key_id: string`

        - `ip_address: string`

        - `user_agent: string`

      - `UserActor object`

        - `type: optional "user_actor"`

          default: user_actor

        - `email_address: string`

          format: email

        - `ip_address: string`

        - `user_agent: string`

        - `user_id: string`

      - `UnauthenticatedUserActor object`

        - `type: optional "unauthenticated_user_actor"`

          default: unauthenticated_user_actor

        - `ip_address: string`

        - `user_agent: string`

        - `unauthenticated_email_address: optional string or null`

          format: email

      - `AnthropicActor object`

        - `type: optional "anthropic_actor"`

          default: anthropic_actor

        - `email_address: optional string or null`

          format: email

      - `SystemActor object`

        Automated background processing performed by Anthropic systems, acting
        without a user or customer credential.

        - `type: optional "system_actor"`

          default: system_actor

        - `service: optional string or null`

          Name of the automated process that performed the action, when known.

      - `AgentActor object`

        An agent acting under its own identity rather than a user's.

        - `type: optional "agent_actor"`

          default: agent_actor

        - `agent_id: string`

          The agent's ID, such as "cagt_01HX...".

      - `AdminAPIKeyActor object`

        - `type: optional "admin_api_key_actor"`

          default: admin_api_key_actor

        - `admin_api_key_id: string`

        - `ip_address: string`

        - `user_agent: string`

      - `ServiceAccountActor object`

        - `type: optional "service_account_actor"`

          default: service_account_actor

        - `ip_address: string`

        - `service_account_id: string`

        - `user_agent: string`

      - `ScimDirectorySyncActor object`

        - `type: optional "scim_directory_sync_actor"`

          default: scim_directory_sync_actor

        - `directory_id: string`

        - `workos_event_id: string`

        - `idp_connection_type: optional string or null`

      - `FederatedIdentityActor object`

        A federated external workload authenticated via a verified OIDC token.

        Carries the verified issuer, subject, and audience claims from the
        presented JWT.

        - `type: optional "federated_identity_actor"`

          default: federated_identity_actor

        - `issuer: string`

        - `subject: string`

        - `audience: optional array of string`

        - `ip_address: optional string or null`

        - `user_agent: optional string or null`

      - `FederatedActor object`

        An external identity asserted by a trusted provider — a cloud-provider
        gateway or a customer-registered federation issuer — acting without an
        Anthropic-provisioned account or service account.

        - `type: optional "federated_actor"`

          default: federated_actor

        - `provider: Aws or Azure or Gcp or Oidc`

          - `Aws object`

            Asserting party: the AWS account the organization is bound to.

            - `type: optional "aws"`

              default: aws

            - `account_id: string`

            - `signed_principal: string`

              The AWS-signed ARN of the IAM principal that requested the token.

          - `Azure object`

            Asserting party: the Azure subscription the organization is bound to.

            - `type: optional "azure"`

              default: azure

            - `subscription_id: string`

          - `Gcp object`

            Asserting party: the GCP project the organization is bound to.

            - `type: optional "gcp"`

              default: gcp

            - `project_number: string`

          - `Oidc object`

            Asserting party: a customer-registered OIDC federation issuer.

            - `type: optional "oidc"`

              default: oidc

            - `issuer: optional string or null`

              The federation issuer's URL. Null when the presented credential failed verification.

        - `ip_address: optional string or null`

        - `subject: optional string or null`

          The provider's verified identifier for the caller; its form depends on the provider.

        - `user_agent: optional string or null`

      - `AttestedDeviceActor object`

        An attested mobile device authenticated via Apple App Attest.

        - `type: optional "attested_device_actor"`

          default: attested_device_actor

        - `external_client_id: string`

        - `kid_hash: string`

        - `ip_address: optional string or null`

        - `user_agent: optional string or null`

    - `tunnel_id: string`

    - `tunnel_token_id: string`

    - `id: optional string`

      Unique identifier for the activity e.g. 'activity_abcd1234'

    - `created_at: optional string`

      When this activity occurred.

      format: date-time

    - `organization_id: optional string or null`

      Organization ID this activity is associated with

    - `organization_uuid: optional string or null`

      Organization UUID where the activity occurred. Null when the activity is not tied to an organization (for example, login and logout events or calls to the Compliance API).

  - `TunnelTokenRevoked object`

    An access token for MCP tunnels was revoked.

    - `type: optional "tunnel_token_revoked"`

      default: tunnel_token_revoked

    - `actor: APIActor or UserActor or UnauthenticatedUserActor or 9 more`

      - `APIActor object`

        - `type: optional "api_actor"`

          default: api_actor

        - `api_key_id: string`

        - `ip_address: string`

        - `user_agent: string`

      - `UserActor object`

        - `type: optional "user_actor"`

          default: user_actor

        - `email_address: string`

          format: email

        - `ip_address: string`

        - `user_agent: string`

        - `user_id: string`

      - `UnauthenticatedUserActor object`

        - `type: optional "unauthenticated_user_actor"`

          default: unauthenticated_user_actor

        - `ip_address: string`

        - `user_agent: string`

        - `unauthenticated_email_address: optional string or null`

          format: email

      - `AnthropicActor object`

        - `type: optional "anthropic_actor"`

          default: anthropic_actor

        - `email_address: optional string or null`

          format: email

      - `SystemActor object`

        Automated background processing performed by Anthropic systems, acting
        without a user or customer credential.

        - `type: optional "system_actor"`

          default: system_actor

        - `service: optional string or null`

          Name of the automated process that performed the action, when known.

      - `AgentActor object`

        An agent acting under its own identity rather than a user's.

        - `type: optional "agent_actor"`

          default: agent_actor

        - `agent_id: string`

          The agent's ID, such as "cagt_01HX...".

      - `AdminAPIKeyActor object`

        - `type: optional "admin_api_key_actor"`

          default: admin_api_key_actor

        - `admin_api_key_id: string`

        - `ip_address: string`

        - `user_agent: string`

      - `ServiceAccountActor object`

        - `type: optional "service_account_actor"`

          default: service_account_actor

        - `ip_address: string`

        - `service_account_id: string`

        - `user_agent: string`

      - `ScimDirectorySyncActor object`

        - `type: optional "scim_directory_sync_actor"`

          default: scim_directory_sync_actor

        - `directory_id: string`

        - `workos_event_id: string`

        - `idp_connection_type: optional string or null`

      - `FederatedIdentityActor object`

        A federated external workload authenticated via a verified OIDC token.

        Carries the verified issuer, subject, and audience claims from the
        presented JWT.

        - `type: optional "federated_identity_actor"`

          default: federated_identity_actor

        - `issuer: string`

        - `subject: string`

        - `audience: optional array of string`

        - `ip_address: optional string or null`

        - `user_agent: optional string or null`

      - `FederatedActor object`

        An external identity asserted by a trusted provider — a cloud-provider
        gateway or a customer-registered federation issuer — acting without an
        Anthropic-provisioned account or service account.

        - `type: optional "federated_actor"`

          default: federated_actor

        - `provider: Aws or Azure or Gcp or Oidc`

          - `Aws object`

            Asserting party: the AWS account the organization is bound to.

            - `type: optional "aws"`

              default: aws

            - `account_id: string`

            - `signed_principal: string`

              The AWS-signed ARN of the IAM principal that requested the token.

          - `Azure object`

            Asserting party: the Azure subscription the organization is bound to.

            - `type: optional "azure"`

              default: azure

            - `subscription_id: string`

          - `Gcp object`

            Asserting party: the GCP project the organization is bound to.

            - `type: optional "gcp"`

              default: gcp

            - `project_number: string`

          - `Oidc object`

            Asserting party: a customer-registered OIDC federation issuer.

            - `type: optional "oidc"`

              default: oidc

            - `issuer: optional string or null`

              The federation issuer's URL. Null when the presented credential failed verification.

        - `ip_address: optional string or null`

        - `subject: optional string or null`

          The provider's verified identifier for the caller; its form depends on the provider.

        - `user_agent: optional string or null`

      - `AttestedDeviceActor object`

        An attested mobile device authenticated via Apple App Attest.

        - `type: optional "attested_device_actor"`

          default: attested_device_actor

        - `external_client_id: string`

        - `kid_hash: string`

        - `ip_address: optional string or null`

        - `user_agent: optional string or null`

    - `token_id: string`

    - `id: optional string`

      Unique identifier for the activity e.g. 'activity_abcd1234'

    - `created_at: optional string`

      When this activity occurred.

      format: date-time

    - `organization_id: optional string or null`

      Organization ID this activity is associated with

    - `organization_uuid: optional string or null`

      Organization UUID where the activity occurred. Null when the activity is not tied to an organization (for example, login and logout events or calls to the Compliance API).

    - `token_name: optional string or null`

      Name the administrator gave the token when it was created, if any

  - `TunnelTokenRotated object`

    The Cloudflare connector secret for a tunnel was rotated.

    `tunnel_token_id` is the id of the *newly-issued* token. The previous
    token is invalidated by the rotation and its id is not recorded here.

    - `type: optional "tunnel_token_rotated"`

      default: tunnel_token_rotated

    - `actor: APIActor or UserActor or UnauthenticatedUserActor or 9 more`

      - `APIActor object`

        - `type: optional "api_actor"`

          default: api_actor

        - `api_key_id: string`

        - `ip_address: string`

        - `user_agent: string`

      - `UserActor object`

        - `type: optional "user_actor"`

          default: user_actor

        - `email_address: string`

          format: email

        - `ip_address: string`

        - `user_agent: string`

        - `user_id: string`

      - `UnauthenticatedUserActor object`

        - `type: optional "unauthenticated_user_actor"`

          default: unauthenticated_user_actor

        - `ip_address: string`

        - `user_agent: string`

        - `unauthenticated_email_address: optional string or null`

          format: email

      - `AnthropicActor object`

        - `type: optional "anthropic_actor"`

          default: anthropic_actor

        - `email_address: optional string or null`

          format: email

      - `SystemActor object`

        Automated background processing performed by Anthropic systems, acting
        without a user or customer credential.

        - `type: optional "system_actor"`

          default: system_actor

        - `service: optional string or null`

          Name of the automated process that performed the action, when known.

      - `AgentActor object`

        An agent acting under its own identity rather than a user's.

        - `type: optional "agent_actor"`

          default: agent_actor

        - `agent_id: string`

          The agent's ID, such as "cagt_01HX...".

      - `AdminAPIKeyActor object`

        - `type: optional "admin_api_key_actor"`

          default: admin_api_key_actor

        - `admin_api_key_id: string`

        - `ip_address: string`

        - `user_agent: string`

      - `ServiceAccountActor object`

        - `type: optional "service_account_actor"`

          default: service_account_actor

        - `ip_address: string`

        - `service_account_id: string`

        - `user_agent: string`

      - `ScimDirectorySyncActor object`

        - `type: optional "scim_directory_sync_actor"`

          default: scim_directory_sync_actor

        - `directory_id: string`

        - `workos_event_id: string`

        - `idp_connection_type: optional string or null`

      - `FederatedIdentityActor object`

        A federated external workload authenticated via a verified OIDC token.

        Carries the verified issuer, subject, and audience claims from the
        presented JWT.

        - `type: optional "federated_identity_actor"`

          default: federated_identity_actor

        - `issuer: string`

        - `subject: string`

        - `audience: optional array of string`

        - `ip_address: optional string or null`

        - `user_agent: optional string or null`

      - `FederatedActor object`

        An external identity asserted by a trusted provider — a cloud-provider
        gateway or a customer-registered federation issuer — acting without an
        Anthropic-provisioned account or service account.

        - `type: optional "federated_actor"`

          default: federated_actor

        - `provider: Aws or Azure or Gcp or Oidc`

          - `Aws object`

            Asserting party: the AWS account the organization is bound to.

            - `type: optional "aws"`

              default: aws

            - `account_id: string`

            - `signed_principal: string`

              The AWS-signed ARN of the IAM principal that requested the token.

          - `Azure object`

            Asserting party: the Azure subscription the organization is bound to.

            - `type: optional "azure"`

              default: azure

            - `subscription_id: string`

          - `Gcp object`

            Asserting party: the GCP project the organization is bound to.

            - `type: optional "gcp"`

              default: gcp

            - `project_number: string`

          - `Oidc object`

            Asserting party: a customer-registered OIDC federation issuer.

            - `type: optional "oidc"`

              default: oidc

            - `issuer: optional string or null`

              The federation issuer's URL. Null when the presented credential failed verification.

        - `ip_address: optional string or null`

        - `subject: optional string or null`

          The provider's verified identifier for the caller; its form depends on the provider.

        - `user_agent: optional string or null`

      - `AttestedDeviceActor object`

        An attested mobile device authenticated via Apple App Attest.

        - `type: optional "attested_device_actor"`

          default: attested_device_actor

        - `external_client_id: string`

        - `kid_hash: string`

        - `ip_address: optional string or null`

        - `user_agent: optional string or null`

    - `tunnel_id: string`

    - `tunnel_token_id: string`

    - `id: optional string`

      Unique identifier for the activity e.g. 'activity_abcd1234'

    - `created_at: optional string`

      When this activity occurred.

      format: date-time

    - `organization_id: optional string or null`

      Organization ID this activity is associated with

    - `organization_uuid: optional string or null`

      Organization UUID where the activity occurred. Null when the activity is not tied to an organization (for example, login and logout events or calls to the Compliance API).

    - `reason: optional string or null`

  - `TwoStepVerificationMethodAdded object`

    A two-step verification method was added to a user's account.

    - `type: optional "two_step_verification_method_added"`

      default: two_step_verification_method_added

    - `actor: APIActor or UserActor or UnauthenticatedUserActor or 9 more`

      - `APIActor object`

        - `type: optional "api_actor"`

          default: api_actor

        - `api_key_id: string`

        - `ip_address: string`

        - `user_agent: string`

      - `UserActor object`

        - `type: optional "user_actor"`

          default: user_actor

        - `email_address: string`

          format: email

        - `ip_address: string`

        - `user_agent: string`

        - `user_id: string`

      - `UnauthenticatedUserActor object`

        - `type: optional "unauthenticated_user_actor"`

          default: unauthenticated_user_actor

        - `ip_address: string`

        - `user_agent: string`

        - `unauthenticated_email_address: optional string or null`

          format: email

      - `AnthropicActor object`

        - `type: optional "anthropic_actor"`

          default: anthropic_actor

        - `email_address: optional string or null`

          format: email

      - `SystemActor object`

        Automated background processing performed by Anthropic systems, acting
        without a user or customer credential.

        - `type: optional "system_actor"`

          default: system_actor

        - `service: optional string or null`

          Name of the automated process that performed the action, when known.

      - `AgentActor object`

        An agent acting under its own identity rather than a user's.

        - `type: optional "agent_actor"`

          default: agent_actor

        - `agent_id: string`

          The agent's ID, such as "cagt_01HX...".

      - `AdminAPIKeyActor object`

        - `type: optional "admin_api_key_actor"`

          default: admin_api_key_actor

        - `admin_api_key_id: string`

        - `ip_address: string`

        - `user_agent: string`

      - `ServiceAccountActor object`

        - `type: optional "service_account_actor"`

          default: service_account_actor

        - `ip_address: string`

        - `service_account_id: string`

        - `user_agent: string`

      - `ScimDirectorySyncActor object`

        - `type: optional "scim_directory_sync_actor"`

          default: scim_directory_sync_actor

        - `directory_id: string`

        - `workos_event_id: string`

        - `idp_connection_type: optional string or null`

      - `FederatedIdentityActor object`

        A federated external workload authenticated via a verified OIDC token.

        Carries the verified issuer, subject, and audience claims from the
        presented JWT.

        - `type: optional "federated_identity_actor"`

          default: federated_identity_actor

        - `issuer: string`

        - `subject: string`

        - `audience: optional array of string`

        - `ip_address: optional string or null`

        - `user_agent: optional string or null`

      - `FederatedActor object`

        An external identity asserted by a trusted provider — a cloud-provider
        gateway or a customer-registered federation issuer — acting without an
        Anthropic-provisioned account or service account.

        - `type: optional "federated_actor"`

          default: federated_actor

        - `provider: Aws or Azure or Gcp or Oidc`

          - `Aws object`

            Asserting party: the AWS account the organization is bound to.

            - `type: optional "aws"`

              default: aws

            - `account_id: string`

            - `signed_principal: string`

              The AWS-signed ARN of the IAM principal that requested the token.

          - `Azure object`

            Asserting party: the Azure subscription the organization is bound to.

            - `type: optional "azure"`

              default: azure

            - `subscription_id: string`

          - `Gcp object`

            Asserting party: the GCP project the organization is bound to.

            - `type: optional "gcp"`

              default: gcp

            - `project_number: string`

          - `Oidc object`

            Asserting party: a customer-registered OIDC federation issuer.

            - `type: optional "oidc"`

              default: oidc

            - `issuer: optional string or null`

              The federation issuer's URL. Null when the presented credential failed verification.

        - `ip_address: optional string or null`

        - `subject: optional string or null`

          The provider's verified identifier for the caller; its form depends on the provider.

        - `user_agent: optional string or null`

      - `AttestedDeviceActor object`

        An attested mobile device authenticated via Apple App Attest.

        - `type: optional "attested_device_actor"`

          default: attested_device_actor

        - `external_client_id: string`

        - `kid_hash: string`

        - `ip_address: optional string or null`

        - `user_agent: optional string or null`

    - `method_id: string`

      Tagged ID of the two-step verification method that was added, e.g. "tsvm_...".

    - `method_type: "sms" or "unspecified"`

      The kind of two-step verification method that was added, where `sms` means codes sent by text message (values may be added over time).

      - `"sms"`

      - `"unspecified"`

    - `user_id: string`

      Tagged ID of the user whose two-step verification method was added, e.g. "user_01HX...".

    - `id: optional string`

      Unique identifier for the activity e.g. 'activity_abcd1234'

    - `created_at: optional string`

      When this activity occurred.

      format: date-time

    - `organization_id: optional string or null`

      Organization ID this activity is associated with

    - `organization_uuid: optional string or null`

      Organization UUID where the activity occurred. Null when the activity is not tied to an organization (for example, login and logout events or calls to the Compliance API).

  - `TwoStepVerificationMethodRemoved object`

    A two-step verification method was removed from a user's account.

    - `type: optional "two_step_verification_method_removed"`

      default: two_step_verification_method_removed

    - `actor: APIActor or UserActor or UnauthenticatedUserActor or 9 more`

      - `APIActor object`

        - `type: optional "api_actor"`

          default: api_actor

        - `api_key_id: string`

        - `ip_address: string`

        - `user_agent: string`

      - `UserActor object`

        - `type: optional "user_actor"`

          default: user_actor

        - `email_address: string`

          format: email

        - `ip_address: string`

        - `user_agent: string`

        - `user_id: string`

      - `UnauthenticatedUserActor object`

        - `type: optional "unauthenticated_user_actor"`

          default: unauthenticated_user_actor

        - `ip_address: string`

        - `user_agent: string`

        - `unauthenticated_email_address: optional string or null`

          format: email

      - `AnthropicActor object`

        - `type: optional "anthropic_actor"`

          default: anthropic_actor

        - `email_address: optional string or null`

          format: email

      - `SystemActor object`

        Automated background processing performed by Anthropic systems, acting
        without a user or customer credential.

        - `type: optional "system_actor"`

          default: system_actor

        - `service: optional string or null`

          Name of the automated process that performed the action, when known.

      - `AgentActor object`

        An agent acting under its own identity rather than a user's.

        - `type: optional "agent_actor"`

          default: agent_actor

        - `agent_id: string`

          The agent's ID, such as "cagt_01HX...".

      - `AdminAPIKeyActor object`

        - `type: optional "admin_api_key_actor"`

          default: admin_api_key_actor

        - `admin_api_key_id: string`

        - `ip_address: string`

        - `user_agent: string`

      - `ServiceAccountActor object`

        - `type: optional "service_account_actor"`

          default: service_account_actor

        - `ip_address: string`

        - `service_account_id: string`

        - `user_agent: string`

      - `ScimDirectorySyncActor object`

        - `type: optional "scim_directory_sync_actor"`

          default: scim_directory_sync_actor

        - `directory_id: string`

        - `workos_event_id: string`

        - `idp_connection_type: optional string or null`

      - `FederatedIdentityActor object`

        A federated external workload authenticated via a verified OIDC token.

        Carries the verified issuer, subject, and audience claims from the
        presented JWT.

        - `type: optional "federated_identity_actor"`

          default: federated_identity_actor

        - `issuer: string`

        - `subject: string`

        - `audience: optional array of string`

        - `ip_address: optional string or null`

        - `user_agent: optional string or null`

      - `FederatedActor object`

        An external identity asserted by a trusted provider — a cloud-provider
        gateway or a customer-registered federation issuer — acting without an
        Anthropic-provisioned account or service account.

        - `type: optional "federated_actor"`

          default: federated_actor

        - `provider: Aws or Azure or Gcp or Oidc`

          - `Aws object`

            Asserting party: the AWS account the organization is bound to.

            - `type: optional "aws"`

              default: aws

            - `account_id: string`

            - `signed_principal: string`

              The AWS-signed ARN of the IAM principal that requested the token.

          - `Azure object`

            Asserting party: the Azure subscription the organization is bound to.

            - `type: optional "azure"`

              default: azure

            - `subscription_id: string`

          - `Gcp object`

            Asserting party: the GCP project the organization is bound to.

            - `type: optional "gcp"`

              default: gcp

            - `project_number: string`

          - `Oidc object`

            Asserting party: a customer-registered OIDC federation issuer.

            - `type: optional "oidc"`

              default: oidc

            - `issuer: optional string or null`

              The federation issuer's URL. Null when the presented credential failed verification.

        - `ip_address: optional string or null`

        - `subject: optional string or null`

          The provider's verified identifier for the caller; its form depends on the provider.

        - `user_agent: optional string or null`

      - `AttestedDeviceActor object`

        An attested mobile device authenticated via Apple App Attest.

        - `type: optional "attested_device_actor"`

          default: attested_device_actor

        - `external_client_id: string`

        - `kid_hash: string`

        - `ip_address: optional string or null`

        - `user_agent: optional string or null`

    - `method_id: string`

      Tagged ID of the two-step verification method that was removed, e.g. "tsvm_...".

    - `method_type: "sms" or "unspecified"`

      The kind of two-step verification method that was removed, where `sms` means codes sent by text message (values may be added over time).

      - `"sms"`

      - `"unspecified"`

    - `user_id: string`

      Tagged ID of the user whose two-step verification method was removed, e.g. "user_01HX...".

    - `id: optional string`

      Unique identifier for the activity e.g. 'activity_abcd1234'

    - `created_at: optional string`

      When this activity occurred.

      format: date-time

    - `organization_id: optional string or null`

      Organization ID this activity is associated with

    - `organization_uuid: optional string or null`

      Organization UUID where the activity occurred. Null when the activity is not tied to an organization (for example, login and logout events or calls to the Compliance API).

  - `UserConsentRecorded object`

    User granted a consent for a specific entity (e.g. consumer health consent for an MCP server).

    - `type: optional "user_consent_recorded"`

      default: user_consent_recorded

    - `actor: APIActor or UserActor or UnauthenticatedUserActor or 9 more`

      - `APIActor object`

        - `type: optional "api_actor"`

          default: api_actor

        - `api_key_id: string`

        - `ip_address: string`

        - `user_agent: string`

      - `UserActor object`

        - `type: optional "user_actor"`

          default: user_actor

        - `email_address: string`

          format: email

        - `ip_address: string`

        - `user_agent: string`

        - `user_id: string`

      - `UnauthenticatedUserActor object`

        - `type: optional "unauthenticated_user_actor"`

          default: unauthenticated_user_actor

        - `ip_address: string`

        - `user_agent: string`

        - `unauthenticated_email_address: optional string or null`

          format: email

      - `AnthropicActor object`

        - `type: optional "anthropic_actor"`

          default: anthropic_actor

        - `email_address: optional string or null`

          format: email

      - `SystemActor object`

        Automated background processing performed by Anthropic systems, acting
        without a user or customer credential.

        - `type: optional "system_actor"`

          default: system_actor

        - `service: optional string or null`

          Name of the automated process that performed the action, when known.

      - `AgentActor object`

        An agent acting under its own identity rather than a user's.

        - `type: optional "agent_actor"`

          default: agent_actor

        - `agent_id: string`

          The agent's ID, such as "cagt_01HX...".

      - `AdminAPIKeyActor object`

        - `type: optional "admin_api_key_actor"`

          default: admin_api_key_actor

        - `admin_api_key_id: string`

        - `ip_address: string`

        - `user_agent: string`

      - `ServiceAccountActor object`

        - `type: optional "service_account_actor"`

          default: service_account_actor

        - `ip_address: string`

        - `service_account_id: string`

        - `user_agent: string`

      - `ScimDirectorySyncActor object`

        - `type: optional "scim_directory_sync_actor"`

          default: scim_directory_sync_actor

        - `directory_id: string`

        - `workos_event_id: string`

        - `idp_connection_type: optional string or null`

      - `FederatedIdentityActor object`

        A federated external workload authenticated via a verified OIDC token.

        Carries the verified issuer, subject, and audience claims from the
        presented JWT.

        - `type: optional "federated_identity_actor"`

          default: federated_identity_actor

        - `issuer: string`

        - `subject: string`

        - `audience: optional array of string`

        - `ip_address: optional string or null`

        - `user_agent: optional string or null`

      - `FederatedActor object`

        An external identity asserted by a trusted provider — a cloud-provider
        gateway or a customer-registered federation issuer — acting without an
        Anthropic-provisioned account or service account.

        - `type: optional "federated_actor"`

          default: federated_actor

        - `provider: Aws or Azure or Gcp or Oidc`

          - `Aws object`

            Asserting party: the AWS account the organization is bound to.

            - `type: optional "aws"`

              default: aws

            - `account_id: string`

            - `signed_principal: string`

              The AWS-signed ARN of the IAM principal that requested the token.

          - `Azure object`

            Asserting party: the Azure subscription the organization is bound to.

            - `type: optional "azure"`

              default: azure

            - `subscription_id: string`

          - `Gcp object`

            Asserting party: the GCP project the organization is bound to.

            - `type: optional "gcp"`

              default: gcp

            - `project_number: string`

          - `Oidc object`

            Asserting party: a customer-registered OIDC federation issuer.

            - `type: optional "oidc"`

              default: oidc

            - `issuer: optional string or null`

              The federation issuer's URL. Null when the presented credential failed verification.

        - `ip_address: optional string or null`

        - `subject: optional string or null`

          The provider's verified identifier for the caller; its form depends on the provider.

        - `user_agent: optional string or null`

      - `AttestedDeviceActor object`

        An attested mobile device authenticated via Apple App Attest.

        - `type: optional "attested_device_actor"`

          default: attested_device_actor

        - `external_client_id: string`

        - `kid_hash: string`

        - `ip_address: optional string or null`

        - `user_agent: optional string or null`

    - `consent_type: string`

      What was consented to, e.g. `commercial_terms` when the organization's primary owner accepted the Commercial Terms

    - `entity_id: string`

    - `entity_type: string`

    - `id: optional string`

      Unique identifier for the activity e.g. 'activity_abcd1234'

    - `created_at: optional string`

      When this activity occurred.

      format: date-time

    - `organization_id: optional string or null`

      Organization ID this activity is associated with

    - `organization_uuid: optional string or null`

      Organization UUID where the activity occurred. Null when the activity is not tied to an organization (for example, login and logout events or calls to the Compliance API).

  - `UserConsentRevoked object`

    User revoked a previously granted consent for a specific entity.

    - `type: optional "user_consent_revoked"`

      default: user_consent_revoked

    - `actor: APIActor or UserActor or UnauthenticatedUserActor or 9 more`

      - `APIActor object`

        - `type: optional "api_actor"`

          default: api_actor

        - `api_key_id: string`

        - `ip_address: string`

        - `user_agent: string`

      - `UserActor object`

        - `type: optional "user_actor"`

          default: user_actor

        - `email_address: string`

          format: email

        - `ip_address: string`

        - `user_agent: string`

        - `user_id: string`

      - `UnauthenticatedUserActor object`

        - `type: optional "unauthenticated_user_actor"`

          default: unauthenticated_user_actor

        - `ip_address: string`

        - `user_agent: string`

        - `unauthenticated_email_address: optional string or null`

          format: email

      - `AnthropicActor object`

        - `type: optional "anthropic_actor"`

          default: anthropic_actor

        - `email_address: optional string or null`

          format: email

      - `SystemActor object`

        Automated background processing performed by Anthropic systems, acting
        without a user or customer credential.

        - `type: optional "system_actor"`

          default: system_actor

        - `service: optional string or null`

          Name of the automated process that performed the action, when known.

      - `AgentActor object`

        An agent acting under its own identity rather than a user's.

        - `type: optional "agent_actor"`

          default: agent_actor

        - `agent_id: string`

          The agent's ID, such as "cagt_01HX...".

      - `AdminAPIKeyActor object`

        - `type: optional "admin_api_key_actor"`

          default: admin_api_key_actor

        - `admin_api_key_id: string`

        - `ip_address: string`

        - `user_agent: string`

      - `ServiceAccountActor object`

        - `type: optional "service_account_actor"`

          default: service_account_actor

        - `ip_address: string`

        - `service_account_id: string`

        - `user_agent: string`

      - `ScimDirectorySyncActor object`

        - `type: optional "scim_directory_sync_actor"`

          default: scim_directory_sync_actor

        - `directory_id: string`

        - `workos_event_id: string`

        - `idp_connection_type: optional string or null`

      - `FederatedIdentityActor object`

        A federated external workload authenticated via a verified OIDC token.

        Carries the verified issuer, subject, and audience claims from the
        presented JWT.

        - `type: optional "federated_identity_actor"`

          default: federated_identity_actor

        - `issuer: string`

        - `subject: string`

        - `audience: optional array of string`

        - `ip_address: optional string or null`

        - `user_agent: optional string or null`

      - `FederatedActor object`

        An external identity asserted by a trusted provider — a cloud-provider
        gateway or a customer-registered federation issuer — acting without an
        Anthropic-provisioned account or service account.

        - `type: optional "federated_actor"`

          default: federated_actor

        - `provider: Aws or Azure or Gcp or Oidc`

          - `Aws object`

            Asserting party: the AWS account the organization is bound to.

            - `type: optional "aws"`

              default: aws

            - `account_id: string`

            - `signed_principal: string`

              The AWS-signed ARN of the IAM principal that requested the token.

          - `Azure object`

            Asserting party: the Azure subscription the organization is bound to.

            - `type: optional "azure"`

              default: azure

            - `subscription_id: string`

          - `Gcp object`

            Asserting party: the GCP project the organization is bound to.

            - `type: optional "gcp"`

              default: gcp

            - `project_number: string`

          - `Oidc object`

            Asserting party: a customer-registered OIDC federation issuer.

            - `type: optional "oidc"`

              default: oidc

            - `issuer: optional string or null`

              The federation issuer's URL. Null when the presented credential failed verification.

        - `ip_address: optional string or null`

        - `subject: optional string or null`

          The provider's verified identifier for the caller; its form depends on the provider.

        - `user_agent: optional string or null`

      - `AttestedDeviceActor object`

        An attested mobile device authenticated via Apple App Attest.

        - `type: optional "attested_device_actor"`

          default: attested_device_actor

        - `external_client_id: string`

        - `kid_hash: string`

        - `ip_address: optional string or null`

        - `user_agent: optional string or null`

    - `id: optional string`

      Unique identifier for the activity e.g. 'activity_abcd1234'

    - `consent_id: optional string or null`

    - `consent_type: optional string or null`

    - `created_at: optional string`

      When this activity occurred.

      format: date-time

    - `entity_id: optional string or null`

    - `entity_type: optional string or null`

    - `organization_id: optional string or null`

      Organization ID this activity is associated with

    - `organization_uuid: optional string or null`

      Organization UUID where the activity occurred. Null when the activity is not tied to an organization (for example, login and logout events or calls to the Compliance API).

  - `ClaudeUserRoleUpdated object`

    A user's role within the organization was changed, or the user was added to or removed from the organization.

    - `type: optional "claude_user_role_updated"`

      default: claude_user_role_updated

    - `actor: APIActor or UserActor or UnauthenticatedUserActor or 9 more`

      - `APIActor object`

        - `type: optional "api_actor"`

          default: api_actor

        - `api_key_id: string`

        - `ip_address: string`

        - `user_agent: string`

      - `UserActor object`

        - `type: optional "user_actor"`

          default: user_actor

        - `email_address: string`

          format: email

        - `ip_address: string`

        - `user_agent: string`

        - `user_id: string`

      - `UnauthenticatedUserActor object`

        - `type: optional "unauthenticated_user_actor"`

          default: unauthenticated_user_actor

        - `ip_address: string`

        - `user_agent: string`

        - `unauthenticated_email_address: optional string or null`

          format: email

      - `AnthropicActor object`

        - `type: optional "anthropic_actor"`

          default: anthropic_actor

        - `email_address: optional string or null`

          format: email

      - `SystemActor object`

        Automated background processing performed by Anthropic systems, acting
        without a user or customer credential.

        - `type: optional "system_actor"`

          default: system_actor

        - `service: optional string or null`

          Name of the automated process that performed the action, when known.

      - `AgentActor object`

        An agent acting under its own identity rather than a user's.

        - `type: optional "agent_actor"`

          default: agent_actor

        - `agent_id: string`

          The agent's ID, such as "cagt_01HX...".

      - `AdminAPIKeyActor object`

        - `type: optional "admin_api_key_actor"`

          default: admin_api_key_actor

        - `admin_api_key_id: string`

        - `ip_address: string`

        - `user_agent: string`

      - `ServiceAccountActor object`

        - `type: optional "service_account_actor"`

          default: service_account_actor

        - `ip_address: string`

        - `service_account_id: string`

        - `user_agent: string`

      - `ScimDirectorySyncActor object`

        - `type: optional "scim_directory_sync_actor"`

          default: scim_directory_sync_actor

        - `directory_id: string`

        - `workos_event_id: string`

        - `idp_connection_type: optional string or null`

      - `FederatedIdentityActor object`

        A federated external workload authenticated via a verified OIDC token.

        Carries the verified issuer, subject, and audience claims from the
        presented JWT.

        - `type: optional "federated_identity_actor"`

          default: federated_identity_actor

        - `issuer: string`

        - `subject: string`

        - `audience: optional array of string`

        - `ip_address: optional string or null`

        - `user_agent: optional string or null`

      - `FederatedActor object`

        An external identity asserted by a trusted provider — a cloud-provider
        gateway or a customer-registered federation issuer — acting without an
        Anthropic-provisioned account or service account.

        - `type: optional "federated_actor"`

          default: federated_actor

        - `provider: Aws or Azure or Gcp or Oidc`

          - `Aws object`

            Asserting party: the AWS account the organization is bound to.

            - `type: optional "aws"`

              default: aws

            - `account_id: string`

            - `signed_principal: string`

              The AWS-signed ARN of the IAM principal that requested the token.

          - `Azure object`

            Asserting party: the Azure subscription the organization is bound to.

            - `type: optional "azure"`

              default: azure

            - `subscription_id: string`

          - `Gcp object`

            Asserting party: the GCP project the organization is bound to.

            - `type: optional "gcp"`

              default: gcp

            - `project_number: string`

          - `Oidc object`

            Asserting party: a customer-registered OIDC federation issuer.

            - `type: optional "oidc"`

              default: oidc

            - `issuer: optional string or null`

              The federation issuer's URL. Null when the presented credential failed verification.

        - `ip_address: optional string or null`

        - `subject: optional string or null`

          The provider's verified identifier for the caller; its form depends on the provider.

        - `user_agent: optional string or null`

      - `AttestedDeviceActor object`

        An attested mobile device authenticated via Apple App Attest.

        - `type: optional "attested_device_actor"`

          default: attested_device_actor

        - `external_client_id: string`

        - `kid_hash: string`

        - `ip_address: optional string or null`

        - `user_agent: optional string or null`

    - `user_email: string`

      Email of the user whose role was changed

    - `user_id: string`

      ID of the user whose role was changed

    - `id: optional string`

      Unique identifier for the activity e.g. 'activity_abcd1234'

    - `created_at: optional string`

      When this activity occurred.

      format: date-time

    - `current_role: optional string or null`

      If null, then user was removed from the Organization

    - `organization_id: optional string or null`

      Organization ID this activity is associated with

    - `organization_uuid: optional string or null`

      Organization UUID where the activity occurred. Null when the activity is not tied to an organization (for example, login and logout events or calls to the Compliance API).

    - `previous_role: optional string or null`

      If null, then user was added to the Organization

  - `ClaudeUserSettingsUpdated object`

    User updated their personal settings. Only changes to `account_advisor_memory_enabled`, `analysis_tool_enabled`, `artifacts_enabled`, `claude_code_pr_steward_enabled`, `claude_code_pr_steward_instructions`, `claude_code_workflows_enabled`, `cli_op_permissions_enabled`, `conversation_preferences`, `cowork_global_instructions`, `enabled_saffron` (memory, when saved for one organization), `google_calendar_integration_enabled`, `mcp_tools_enabled`, `past_chat_search_enabled` (when saved for one organization) and `web_search_enabled` are recorded; older events may also list other settings. The `previous_value` and `current_value` of `mcp_tools_enabled` can be null or absent, and are always null when `organization_id` is null.

    - `type: optional "claude_user_settings_updated"`

      default: claude_user_settings_updated

    - `actor: APIActor or UserActor or UnauthenticatedUserActor or 9 more`

      - `APIActor object`

        - `type: optional "api_actor"`

          default: api_actor

        - `api_key_id: string`

        - `ip_address: string`

        - `user_agent: string`

      - `UserActor object`

        - `type: optional "user_actor"`

          default: user_actor

        - `email_address: string`

          format: email

        - `ip_address: string`

        - `user_agent: string`

        - `user_id: string`

      - `UnauthenticatedUserActor object`

        - `type: optional "unauthenticated_user_actor"`

          default: unauthenticated_user_actor

        - `ip_address: string`

        - `user_agent: string`

        - `unauthenticated_email_address: optional string or null`

          format: email

      - `AnthropicActor object`

        - `type: optional "anthropic_actor"`

          default: anthropic_actor

        - `email_address: optional string or null`

          format: email

      - `SystemActor object`

        Automated background processing performed by Anthropic systems, acting
        without a user or customer credential.

        - `type: optional "system_actor"`

          default: system_actor

        - `service: optional string or null`

          Name of the automated process that performed the action, when known.

      - `AgentActor object`

        An agent acting under its own identity rather than a user's.

        - `type: optional "agent_actor"`

          default: agent_actor

        - `agent_id: string`

          The agent's ID, such as "cagt_01HX...".

      - `AdminAPIKeyActor object`

        - `type: optional "admin_api_key_actor"`

          default: admin_api_key_actor

        - `admin_api_key_id: string`

        - `ip_address: string`

        - `user_agent: string`

      - `ServiceAccountActor object`

        - `type: optional "service_account_actor"`

          default: service_account_actor

        - `ip_address: string`

        - `service_account_id: string`

        - `user_agent: string`

      - `ScimDirectorySyncActor object`

        - `type: optional "scim_directory_sync_actor"`

          default: scim_directory_sync_actor

        - `directory_id: string`

        - `workos_event_id: string`

        - `idp_connection_type: optional string or null`

      - `FederatedIdentityActor object`

        A federated external workload authenticated via a verified OIDC token.

        Carries the verified issuer, subject, and audience claims from the
        presented JWT.

        - `type: optional "federated_identity_actor"`

          default: federated_identity_actor

        - `issuer: string`

        - `subject: string`

        - `audience: optional array of string`

        - `ip_address: optional string or null`

        - `user_agent: optional string or null`

      - `FederatedActor object`

        An external identity asserted by a trusted provider — a cloud-provider
        gateway or a customer-registered federation issuer — acting without an
        Anthropic-provisioned account or service account.

        - `type: optional "federated_actor"`

          default: federated_actor

        - `provider: Aws or Azure or Gcp or Oidc`

          - `Aws object`

            Asserting party: the AWS account the organization is bound to.

            - `type: optional "aws"`

              default: aws

            - `account_id: string`

            - `signed_principal: string`

              The AWS-signed ARN of the IAM principal that requested the token.

          - `Azure object`

            Asserting party: the Azure subscription the organization is bound to.

            - `type: optional "azure"`

              default: azure

            - `subscription_id: string`

          - `Gcp object`

            Asserting party: the GCP project the organization is bound to.

            - `type: optional "gcp"`

              default: gcp

            - `project_number: string`

          - `Oidc object`

            Asserting party: a customer-registered OIDC federation issuer.

            - `type: optional "oidc"`

              default: oidc

            - `issuer: optional string or null`

              The federation issuer's URL. Null when the presented credential failed verification.

        - `ip_address: optional string or null`

        - `subject: optional string or null`

          The provider's verified identifier for the caller; its form depends on the provider.

        - `user_agent: optional string or null`

      - `AttestedDeviceActor object`

        An attested mobile device authenticated via Apple App Attest.

        - `type: optional "attested_device_actor"`

          default: attested_device_actor

        - `external_client_id: string`

        - `kid_hash: string`

        - `ip_address: optional string or null`

        - `user_agent: optional string or null`

    - `updates: array of FullName or DisplayName or ArtifactsEnabled or 24 more`

      - `FullName object`

        The full name setting was changed.

        - `type: optional "full_name"`

          default: full_name

        - `current_value: optional string or null`

          Setting value immediately after this change

        - `previous_value: optional string or null`

          Setting value immediately before this change

      - `DisplayName object`

        The display name setting was changed.

        - `type: optional "display_name"`

          default: display_name

        - `current_value: optional string or null`

          Setting value immediately after this change

        - `previous_value: optional string or null`

          Setting value immediately before this change

      - `ArtifactsEnabled object`

        The artifacts setting was changed.

        - `type: optional "artifacts_enabled"`

          default: artifacts_enabled

        - `current_value: optional boolean or null`

          Setting value immediately after this change

        - `previous_value: optional boolean or null`

          Setting value immediately before this change

      - `LatexEnabled object`

        The LaTeX setting was changed.

        - `type: optional "latex_enabled"`

          default: latex_enabled

        - `current_value: optional boolean or null`

          Setting value immediately after this change

        - `previous_value: optional boolean or null`

          Setting value immediately before this change

      - `AnalysisToolEnabled object`

        The analysis tool setting was changed.

        - `type: optional "analysis_tool_enabled"`

          default: analysis_tool_enabled

        - `current_value: optional boolean or null`

          Setting value immediately after this change

        - `previous_value: optional boolean or null`

          Setting value immediately before this change

      - `ChatSuggestionsEnabled object`

        The chat suggestions setting was changed.

        - `type: optional "chat_suggestions_enabled"`

          default: chat_suggestions_enabled

        - `current_value: optional boolean or null`

          Setting value immediately after this change

        - `previous_value: optional boolean or null`

          Setting value immediately before this change

      - `MultimodalPdfsEnabled object`

        The multimodal PDFs setting was changed.

        - `type: optional "multimodal_pdfs_enabled"`

          default: multimodal_pdfs_enabled

        - `current_value: optional boolean or null`

          Setting value immediately after this change

        - `previous_value: optional boolean or null`

          Setting value immediately before this change

      - `GdriveEnabled object`

        The Google Drive setting was changed.

        - `type: optional "gdrive_enabled"`

          default: gdrive_enabled

        - `current_value: optional boolean or null`

          Setting value immediately after this change

        - `previous_value: optional boolean or null`

          Setting value immediately before this change

      - `WebSearchEnabled object`

        The web search setting was changed.

        - `type: optional "web_search_enabled"`

          default: web_search_enabled

        - `current_value: optional boolean or null`

          Setting value immediately after this change

        - `previous_value: optional boolean or null`

          Setting value immediately before this change

      - `GeolocationEnabled object`

        The geolocation setting was changed.

        - `type: optional "geolocation_enabled"`

          default: geolocation_enabled

        - `current_value: optional boolean or null`

          Setting value immediately after this change

        - `previous_value: optional boolean or null`

          Setting value immediately before this change

      - `EnabledSaffron object`

        The user's own memory setting changed in the organization that the event names; a missing or null value means that the user's stored settings don't decide it, so the default applies, and the organization's settings can keep memory off regardless.

        - `type: optional "enabled_saffron"`

          default: enabled_saffron

        - `current_value: optional boolean or null`

          Setting value immediately after this change

        - `previous_value: optional boolean or null`

          Setting value immediately before this change

      - `AccountAdvisorMemoryEnabled object`

        The user changed their own setting that turns the account advisor's memory on or off, in the organization named in the event.

        - `type: optional "account_advisor_memory_enabled"`

          default: account_advisor_memory_enabled

        - `current_value: optional boolean or null`

          Setting value immediately after this change

        - `previous_value: optional boolean or null`

          Setting value immediately before this change

      - `McpToolsEnabled object`

        The MCP tools setting was changed.

        When the activity's `organization_id` is null, `previous_value` and
        `current_value` are always null: the change is recorded, but its values are
        not returned. When `organization_id` is set, they may list only the tools
        that changed, or be null or absent: this setting covers all of the user's
        organizations, so some changes are recorded without their values.

        - `type: optional "mcp_tools_enabled"`

          default: mcp_tools_enabled

        - `current_value: optional map[boolean] or null`

          Setting value immediately after this change

        - `previous_value: optional map[boolean] or null`

          Setting value immediately before this change

      - `CliOpPermissionsEnabled object`

        The CLI operation permissions setting was changed.

        - `type: optional "cli_op_permissions_enabled"`

          default: cli_op_permissions_enabled

        - `current_value: optional map[string] or null`

          Setting value immediately after this change

        - `previous_value: optional map[string] or null`

          Setting value immediately before this change

      - `GoogleDriveSearchEnabled object`

        The Google Drive search setting was changed.

        - `type: optional "google_drive_search_enabled"`

          default: google_drive_search_enabled

        - `current_value: optional boolean or null`

          Setting value immediately after this change

        - `previous_value: optional boolean or null`

          Setting value immediately before this change

      - `GmailIntegrationEnabled object`

        The Gmail integration setting was changed.

        - `type: optional "gmail_integration_enabled"`

          default: gmail_integration_enabled

        - `current_value: optional boolean or null`

          Setting value immediately after this change

        - `previous_value: optional boolean or null`

          Setting value immediately before this change

      - `GoogleCalendarIntegrationEnabled object`

        The Google Calendar integration setting was changed.

        - `type: optional "google_calendar_integration_enabled"`

          default: google_calendar_integration_enabled

        - `current_value: optional boolean or null`

          Setting value immediately after this change

        - `previous_value: optional boolean or null`

          Setting value immediately before this change

      - `ThinkingModeEnabled object`

        The thinking mode setting was changed.

        - `type: optional "thinking_mode_enabled"`

          default: thinking_mode_enabled

        - `current_value: optional "adaptive" or "extended" or "off" or "unspecified" or null`

          Setting value immediately after this change

          - `"adaptive"`

          - `"extended"`

          - `"off"`

          - `"unspecified"`

        - `previous_value: optional "adaptive" or "extended" or "off" or "unspecified" or null`

          Setting value immediately before this change

          - `"adaptive"`

          - `"extended"`

          - `"off"`

          - `"unspecified"`

      - `ResearchModeEnabled object`

        The research mode setting was changed.

        - `type: optional "research_mode_enabled"`

          default: research_mode_enabled

        - `current_value: optional boolean or null`

          Setting value immediately after this change

        - `previous_value: optional boolean or null`

          Setting value immediately before this change

      - `ComputerUseEnabled object`

        The computer use setting was changed.

        - `type: optional "computer_use_enabled"`

          default: computer_use_enabled

        - `current_value: optional boolean or null`

          Setting value immediately after this change

        - `previous_value: optional boolean or null`

          Setting value immediately before this change

      - `ClaudeAPIInArtifactsEnabled object`

        The Claude API in Artifacts setting was changed.

        - `type: optional "claude_api_in_artifacts_enabled"`

          default: claude_api_in_artifacts_enabled

        - `current_value: optional boolean or null`

          Setting value immediately after this change

        - `previous_value: optional boolean or null`

          Setting value immediately before this change

      - `ConversationPreferences object`

        The 'conversation_preferences' for the user were updated. Values omitted.

        - `type: optional "conversation_preferences"`

          default: conversation_preferences

      - `CoworkGlobalInstructions object`

        The Cowork global instructions were updated. Values omitted.

        - `type: optional "cowork_global_instructions"`

          default: cowork_global_instructions

      - `PastChatSearchEnabled object`

        The user's own past-chat search setting, which lets Claude search and reference their past chats, changed in the organization that the event names; a missing or null value means that the user has no on or off stored for that organization, so a default applies, and the feature can stay unavailable there regardless.

        - `type: optional "past_chat_search_enabled"`

          default: past_chat_search_enabled

        - `current_value: optional boolean or null`

          Setting value immediately after this change

        - `previous_value: optional boolean or null`

          Setting value immediately before this change

      - `ClaudeCodeWorkflowsEnabled object`

        The Claude Code Workflows setting for cloud sessions was changed for the user.

        - `type: optional "claude_code_workflows_enabled"`

          default: claude_code_workflows_enabled

        - `current_value: optional boolean or null`

          Setting value immediately after this change

        - `previous_value: optional boolean or null`

          Setting value immediately before this change

      - `ClaudeCodePrStewardEnabled object`

        The user's own PR Steward setting, which lets Claude look after their pull requests, was changed.

        - `type: optional "claude_code_pr_steward_enabled"`

          default: claude_code_pr_steward_enabled

        - `current_value: optional boolean or null`

          Setting value immediately after this change

        - `previous_value: optional boolean or null`

          Setting value immediately before this change; missing or null means that the user had saved no setting, so the organization's applied.

      - `ClaudeCodePrStewardInstructions object`

        The user's own instructions for PR Steward were updated. Values omitted.

        - `type: optional "claude_code_pr_steward_instructions"`

          default: claude_code_pr_steward_instructions

    - `id: optional string`

      Unique identifier for the activity e.g. 'activity_abcd1234'

    - `created_at: optional string`

      When this activity occurred.

      format: date-time

    - `organization_id: optional string or null`

      Organization ID this activity is associated with

    - `organization_uuid: optional string or null`

      Organization UUID where the activity occurred. Null when the activity is not tied to an organization (for example, login and logout events or calls to the Compliance API).

  - `VerificationEvidenceSubmitted object`

    Verification evidence was submitted for an organization's verification.

    - `type: optional "verification_evidence_submitted"`

      default: verification_evidence_submitted

    - `actor: APIActor or UserActor or UnauthenticatedUserActor or 9 more`

      - `APIActor object`

        - `type: optional "api_actor"`

          default: api_actor

        - `api_key_id: string`

        - `ip_address: string`

        - `user_agent: string`

      - `UserActor object`

        - `type: optional "user_actor"`

          default: user_actor

        - `email_address: string`

          format: email

        - `ip_address: string`

        - `user_agent: string`

        - `user_id: string`

      - `UnauthenticatedUserActor object`

        - `type: optional "unauthenticated_user_actor"`

          default: unauthenticated_user_actor

        - `ip_address: string`

        - `user_agent: string`

        - `unauthenticated_email_address: optional string or null`

          format: email

      - `AnthropicActor object`

        - `type: optional "anthropic_actor"`

          default: anthropic_actor

        - `email_address: optional string or null`

          format: email

      - `SystemActor object`

        Automated background processing performed by Anthropic systems, acting
        without a user or customer credential.

        - `type: optional "system_actor"`

          default: system_actor

        - `service: optional string or null`

          Name of the automated process that performed the action, when known.

      - `AgentActor object`

        An agent acting under its own identity rather than a user's.

        - `type: optional "agent_actor"`

          default: agent_actor

        - `agent_id: string`

          The agent's ID, such as "cagt_01HX...".

      - `AdminAPIKeyActor object`

        - `type: optional "admin_api_key_actor"`

          default: admin_api_key_actor

        - `admin_api_key_id: string`

        - `ip_address: string`

        - `user_agent: string`

      - `ServiceAccountActor object`

        - `type: optional "service_account_actor"`

          default: service_account_actor

        - `ip_address: string`

        - `service_account_id: string`

        - `user_agent: string`

      - `ScimDirectorySyncActor object`

        - `type: optional "scim_directory_sync_actor"`

          default: scim_directory_sync_actor

        - `directory_id: string`

        - `workos_event_id: string`

        - `idp_connection_type: optional string or null`

      - `FederatedIdentityActor object`

        A federated external workload authenticated via a verified OIDC token.

        Carries the verified issuer, subject, and audience claims from the
        presented JWT.

        - `type: optional "federated_identity_actor"`

          default: federated_identity_actor

        - `issuer: string`

        - `subject: string`

        - `audience: optional array of string`

        - `ip_address: optional string or null`

        - `user_agent: optional string or null`

      - `FederatedActor object`

        An external identity asserted by a trusted provider — a cloud-provider
        gateway or a customer-registered federation issuer — acting without an
        Anthropic-provisioned account or service account.

        - `type: optional "federated_actor"`

          default: federated_actor

        - `provider: Aws or Azure or Gcp or Oidc`

          - `Aws object`

            Asserting party: the AWS account the organization is bound to.

            - `type: optional "aws"`

              default: aws

            - `account_id: string`

            - `signed_principal: string`

              The AWS-signed ARN of the IAM principal that requested the token.

          - `Azure object`

            Asserting party: the Azure subscription the organization is bound to.

            - `type: optional "azure"`

              default: azure

            - `subscription_id: string`

          - `Gcp object`

            Asserting party: the GCP project the organization is bound to.

            - `type: optional "gcp"`

              default: gcp

            - `project_number: string`

          - `Oidc object`

            Asserting party: a customer-registered OIDC federation issuer.

            - `type: optional "oidc"`

              default: oidc

            - `issuer: optional string or null`

              The federation issuer's URL. Null when the presented credential failed verification.

        - `ip_address: optional string or null`

        - `subject: optional string or null`

          The provider's verified identifier for the caller; its form depends on the provider.

        - `user_agent: optional string or null`

      - `AttestedDeviceActor object`

        An attested mobile device authenticated via Apple App Attest.

        - `type: optional "attested_device_actor"`

          default: attested_device_actor

        - `external_client_id: string`

        - `kid_hash: string`

        - `ip_address: optional string or null`

        - `user_agent: optional string or null`

    - `verification_id: string`

      Tagged ID of the verification the evidence was submitted for.

    - `verification_type: string`

      The type of verification the evidence was submitted for.

    - `id: optional string`

      Unique identifier for the activity e.g. 'activity_abcd1234'

    - `created_at: optional string`

      When this activity occurred.

      format: date-time

    - `organization_id: optional string or null`

      Organization ID this activity is associated with

    - `organization_uuid: optional string or null`

      Organization UUID where the activity occurred. Null when the activity is not tied to an organization (for example, login and logout events or calls to the Compliance API).

  - `VerificationPortalAccountLinked object`

    An account was linked to the organization in the Verification Portal.

    - `type: optional "verification_portal_account_linked"`

      default: verification_portal_account_linked

    - `account_id: string`

      The account that was linked: an AWS account ID, a Google Cloud project number, or a user profile ID, e.g. "uprof_01HX...".

    - `account_type: "aws_account" or "google_cloud_project" or "unspecified" or "user_profile"`

      The kind of account that was linked (values may be added over time).

      - `"aws_account"`

      - `"google_cloud_project"`

      - `"unspecified"`

      - `"user_profile"`

    - `actor: APIActor or UserActor or UnauthenticatedUserActor or 9 more`

      - `APIActor object`

        - `type: optional "api_actor"`

          default: api_actor

        - `api_key_id: string`

        - `ip_address: string`

        - `user_agent: string`

      - `UserActor object`

        - `type: optional "user_actor"`

          default: user_actor

        - `email_address: string`

          format: email

        - `ip_address: string`

        - `user_agent: string`

        - `user_id: string`

      - `UnauthenticatedUserActor object`

        - `type: optional "unauthenticated_user_actor"`

          default: unauthenticated_user_actor

        - `ip_address: string`

        - `user_agent: string`

        - `unauthenticated_email_address: optional string or null`

          format: email

      - `AnthropicActor object`

        - `type: optional "anthropic_actor"`

          default: anthropic_actor

        - `email_address: optional string or null`

          format: email

      - `SystemActor object`

        Automated background processing performed by Anthropic systems, acting
        without a user or customer credential.

        - `type: optional "system_actor"`

          default: system_actor

        - `service: optional string or null`

          Name of the automated process that performed the action, when known.

      - `AgentActor object`

        An agent acting under its own identity rather than a user's.

        - `type: optional "agent_actor"`

          default: agent_actor

        - `agent_id: string`

          The agent's ID, such as "cagt_01HX...".

      - `AdminAPIKeyActor object`

        - `type: optional "admin_api_key_actor"`

          default: admin_api_key_actor

        - `admin_api_key_id: string`

        - `ip_address: string`

        - `user_agent: string`

      - `ServiceAccountActor object`

        - `type: optional "service_account_actor"`

          default: service_account_actor

        - `ip_address: string`

        - `service_account_id: string`

        - `user_agent: string`

      - `ScimDirectorySyncActor object`

        - `type: optional "scim_directory_sync_actor"`

          default: scim_directory_sync_actor

        - `directory_id: string`

        - `workos_event_id: string`

        - `idp_connection_type: optional string or null`

      - `FederatedIdentityActor object`

        A federated external workload authenticated via a verified OIDC token.

        Carries the verified issuer, subject, and audience claims from the
        presented JWT.

        - `type: optional "federated_identity_actor"`

          default: federated_identity_actor

        - `issuer: string`

        - `subject: string`

        - `audience: optional array of string`

        - `ip_address: optional string or null`

        - `user_agent: optional string or null`

      - `FederatedActor object`

        An external identity asserted by a trusted provider — a cloud-provider
        gateway or a customer-registered federation issuer — acting without an
        Anthropic-provisioned account or service account.

        - `type: optional "federated_actor"`

          default: federated_actor

        - `provider: Aws or Azure or Gcp or Oidc`

          - `Aws object`

            Asserting party: the AWS account the organization is bound to.

            - `type: optional "aws"`

              default: aws

            - `account_id: string`

            - `signed_principal: string`

              The AWS-signed ARN of the IAM principal that requested the token.

          - `Azure object`

            Asserting party: the Azure subscription the organization is bound to.

            - `type: optional "azure"`

              default: azure

            - `subscription_id: string`

          - `Gcp object`

            Asserting party: the GCP project the organization is bound to.

            - `type: optional "gcp"`

              default: gcp

            - `project_number: string`

          - `Oidc object`

            Asserting party: a customer-registered OIDC federation issuer.

            - `type: optional "oidc"`

              default: oidc

            - `issuer: optional string or null`

              The federation issuer's URL. Null when the presented credential failed verification.

        - `ip_address: optional string or null`

        - `subject: optional string or null`

          The provider's verified identifier for the caller; its form depends on the provider.

        - `user_agent: optional string or null`

      - `AttestedDeviceActor object`

        An attested mobile device authenticated via Apple App Attest.

        - `type: optional "attested_device_actor"`

          default: attested_device_actor

        - `external_client_id: string`

        - `kid_hash: string`

        - `ip_address: optional string or null`

        - `user_agent: optional string or null`

    - `id: optional string`

      Unique identifier for the activity e.g. 'activity_abcd1234'

    - `created_at: optional string`

      When this activity occurred.

      format: date-time

    - `organization_id: optional string or null`

      Organization ID this activity is associated with

    - `organization_uuid: optional string or null`

      Organization UUID where the activity occurred. Null when the activity is not tied to an organization (for example, login and logout events or calls to the Compliance API).

  - `VerificationPortalAccountUnlinked object`

    An account that had been linked in the Verification Portal was unlinked from the organization.

    - `type: optional "verification_portal_account_unlinked"`

      default: verification_portal_account_unlinked

    - `account_id: string`

      The account that was unlinked: an AWS account ID, a Google Cloud project number, or a user profile ID, e.g. "uprof_01HX...".

    - `account_type: "aws_account" or "google_cloud_project" or "unspecified" or "user_profile"`

      The kind of account that was unlinked (values may be added over time).

      - `"aws_account"`

      - `"google_cloud_project"`

      - `"unspecified"`

      - `"user_profile"`

    - `actor: APIActor or UserActor or UnauthenticatedUserActor or 9 more`

      - `APIActor object`

        - `type: optional "api_actor"`

          default: api_actor

        - `api_key_id: string`

        - `ip_address: string`

        - `user_agent: string`

      - `UserActor object`

        - `type: optional "user_actor"`

          default: user_actor

        - `email_address: string`

          format: email

        - `ip_address: string`

        - `user_agent: string`

        - `user_id: string`

      - `UnauthenticatedUserActor object`

        - `type: optional "unauthenticated_user_actor"`

          default: unauthenticated_user_actor

        - `ip_address: string`

        - `user_agent: string`

        - `unauthenticated_email_address: optional string or null`

          format: email

      - `AnthropicActor object`

        - `type: optional "anthropic_actor"`

          default: anthropic_actor

        - `email_address: optional string or null`

          format: email

      - `SystemActor object`

        Automated background processing performed by Anthropic systems, acting
        without a user or customer credential.

        - `type: optional "system_actor"`

          default: system_actor

        - `service: optional string or null`

          Name of the automated process that performed the action, when known.

      - `AgentActor object`

        An agent acting under its own identity rather than a user's.

        - `type: optional "agent_actor"`

          default: agent_actor

        - `agent_id: string`

          The agent's ID, such as "cagt_01HX...".

      - `AdminAPIKeyActor object`

        - `type: optional "admin_api_key_actor"`

          default: admin_api_key_actor

        - `admin_api_key_id: string`

        - `ip_address: string`

        - `user_agent: string`

      - `ServiceAccountActor object`

        - `type: optional "service_account_actor"`

          default: service_account_actor

        - `ip_address: string`

        - `service_account_id: string`

        - `user_agent: string`

      - `ScimDirectorySyncActor object`

        - `type: optional "scim_directory_sync_actor"`

          default: scim_directory_sync_actor

        - `directory_id: string`

        - `workos_event_id: string`

        - `idp_connection_type: optional string or null`

      - `FederatedIdentityActor object`

        A federated external workload authenticated via a verified OIDC token.

        Carries the verified issuer, subject, and audience claims from the
        presented JWT.

        - `type: optional "federated_identity_actor"`

          default: federated_identity_actor

        - `issuer: string`

        - `subject: string`

        - `audience: optional array of string`

        - `ip_address: optional string or null`

        - `user_agent: optional string or null`

      - `FederatedActor object`

        An external identity asserted by a trusted provider — a cloud-provider
        gateway or a customer-registered federation issuer — acting without an
        Anthropic-provisioned account or service account.

        - `type: optional "federated_actor"`

          default: federated_actor

        - `provider: Aws or Azure or Gcp or Oidc`

          - `Aws object`

            Asserting party: the AWS account the organization is bound to.

            - `type: optional "aws"`

              default: aws

            - `account_id: string`

            - `signed_principal: string`

              The AWS-signed ARN of the IAM principal that requested the token.

          - `Azure object`

            Asserting party: the Azure subscription the organization is bound to.

            - `type: optional "azure"`

              default: azure

            - `subscription_id: string`

          - `Gcp object`

            Asserting party: the GCP project the organization is bound to.

            - `type: optional "gcp"`

              default: gcp

            - `project_number: string`

          - `Oidc object`

            Asserting party: a customer-registered OIDC federation issuer.

            - `type: optional "oidc"`

              default: oidc

            - `issuer: optional string or null`

              The federation issuer's URL. Null when the presented credential failed verification.

        - `ip_address: optional string or null`

        - `subject: optional string or null`

          The provider's verified identifier for the caller; its form depends on the provider.

        - `user_agent: optional string or null`

      - `AttestedDeviceActor object`

        An attested mobile device authenticated via Apple App Attest.

        - `type: optional "attested_device_actor"`

          default: attested_device_actor

        - `external_client_id: string`

        - `kid_hash: string`

        - `ip_address: optional string or null`

        - `user_agent: optional string or null`

    - `id: optional string`

      Unique identifier for the activity e.g. 'activity_abcd1234'

    - `created_at: optional string`

      When this activity occurred.

      format: date-time

    - `organization_id: optional string or null`

      Organization ID this activity is associated with

    - `organization_uuid: optional string or null`

      Organization UUID where the activity occurred. Null when the activity is not tied to an organization (for example, login and logout events or calls to the Compliance API).

  - `VerificationProgramApplicationCreated object`

    An organization applied to a verification program.

    - `type: optional "verification_program_application_created"`

      default: verification_program_application_created

    - `actor: APIActor or UserActor or UnauthenticatedUserActor or 9 more`

      - `APIActor object`

        - `type: optional "api_actor"`

          default: api_actor

        - `api_key_id: string`

        - `ip_address: string`

        - `user_agent: string`

      - `UserActor object`

        - `type: optional "user_actor"`

          default: user_actor

        - `email_address: string`

          format: email

        - `ip_address: string`

        - `user_agent: string`

        - `user_id: string`

      - `UnauthenticatedUserActor object`

        - `type: optional "unauthenticated_user_actor"`

          default: unauthenticated_user_actor

        - `ip_address: string`

        - `user_agent: string`

        - `unauthenticated_email_address: optional string or null`

          format: email

      - `AnthropicActor object`

        - `type: optional "anthropic_actor"`

          default: anthropic_actor

        - `email_address: optional string or null`

          format: email

      - `SystemActor object`

        Automated background processing performed by Anthropic systems, acting
        without a user or customer credential.

        - `type: optional "system_actor"`

          default: system_actor

        - `service: optional string or null`

          Name of the automated process that performed the action, when known.

      - `AgentActor object`

        An agent acting under its own identity rather than a user's.

        - `type: optional "agent_actor"`

          default: agent_actor

        - `agent_id: string`

          The agent's ID, such as "cagt_01HX...".

      - `AdminAPIKeyActor object`

        - `type: optional "admin_api_key_actor"`

          default: admin_api_key_actor

        - `admin_api_key_id: string`

        - `ip_address: string`

        - `user_agent: string`

      - `ServiceAccountActor object`

        - `type: optional "service_account_actor"`

          default: service_account_actor

        - `ip_address: string`

        - `service_account_id: string`

        - `user_agent: string`

      - `ScimDirectorySyncActor object`

        - `type: optional "scim_directory_sync_actor"`

          default: scim_directory_sync_actor

        - `directory_id: string`

        - `workos_event_id: string`

        - `idp_connection_type: optional string or null`

      - `FederatedIdentityActor object`

        A federated external workload authenticated via a verified OIDC token.

        Carries the verified issuer, subject, and audience claims from the
        presented JWT.

        - `type: optional "federated_identity_actor"`

          default: federated_identity_actor

        - `issuer: string`

        - `subject: string`

        - `audience: optional array of string`

        - `ip_address: optional string or null`

        - `user_agent: optional string or null`

      - `FederatedActor object`

        An external identity asserted by a trusted provider — a cloud-provider
        gateway or a customer-registered federation issuer — acting without an
        Anthropic-provisioned account or service account.

        - `type: optional "federated_actor"`

          default: federated_actor

        - `provider: Aws or Azure or Gcp or Oidc`

          - `Aws object`

            Asserting party: the AWS account the organization is bound to.

            - `type: optional "aws"`

              default: aws

            - `account_id: string`

            - `signed_principal: string`

              The AWS-signed ARN of the IAM principal that requested the token.

          - `Azure object`

            Asserting party: the Azure subscription the organization is bound to.

            - `type: optional "azure"`

              default: azure

            - `subscription_id: string`

          - `Gcp object`

            Asserting party: the GCP project the organization is bound to.

            - `type: optional "gcp"`

              default: gcp

            - `project_number: string`

          - `Oidc object`

            Asserting party: a customer-registered OIDC federation issuer.

            - `type: optional "oidc"`

              default: oidc

            - `issuer: optional string or null`

              The federation issuer's URL. Null when the presented credential failed verification.

        - `ip_address: optional string or null`

        - `subject: optional string or null`

          The provider's verified identifier for the caller; its form depends on the provider.

        - `user_agent: optional string or null`

      - `AttestedDeviceActor object`

        An attested mobile device authenticated via Apple App Attest.

        - `type: optional "attested_device_actor"`

          default: attested_device_actor

        - `external_client_id: string`

        - `kid_hash: string`

        - `ip_address: optional string or null`

        - `user_agent: optional string or null`

    - `program_slug: string`

      The verification program the organization applied to.

    - `id: optional string`

      Unique identifier for the activity e.g. 'activity_abcd1234'

    - `created_at: optional string`

      When this activity occurred.

      format: date-time

    - `organization_id: optional string or null`

      Organization ID this activity is associated with

    - `organization_uuid: optional string or null`

      Organization UUID where the activity occurred. Null when the activity is not tied to an organization (for example, login and logout events or calls to the Compliance API).

  - `VerificationProgramRoleInviteSent object`

    A person was invited by email to hold a role in the organization's verification program.

    - `type: optional "verification_program_role_invite_sent"`

      default: verification_program_role_invite_sent

    - `actor: APIActor or UserActor or UnauthenticatedUserActor or 9 more`

      - `APIActor object`

        - `type: optional "api_actor"`

          default: api_actor

        - `api_key_id: string`

        - `ip_address: string`

        - `user_agent: string`

      - `UserActor object`

        - `type: optional "user_actor"`

          default: user_actor

        - `email_address: string`

          format: email

        - `ip_address: string`

        - `user_agent: string`

        - `user_id: string`

      - `UnauthenticatedUserActor object`

        - `type: optional "unauthenticated_user_actor"`

          default: unauthenticated_user_actor

        - `ip_address: string`

        - `user_agent: string`

        - `unauthenticated_email_address: optional string or null`

          format: email

      - `AnthropicActor object`

        - `type: optional "anthropic_actor"`

          default: anthropic_actor

        - `email_address: optional string or null`

          format: email

      - `SystemActor object`

        Automated background processing performed by Anthropic systems, acting
        without a user or customer credential.

        - `type: optional "system_actor"`

          default: system_actor

        - `service: optional string or null`

          Name of the automated process that performed the action, when known.

      - `AgentActor object`

        An agent acting under its own identity rather than a user's.

        - `type: optional "agent_actor"`

          default: agent_actor

        - `agent_id: string`

          The agent's ID, such as "cagt_01HX...".

      - `AdminAPIKeyActor object`

        - `type: optional "admin_api_key_actor"`

          default: admin_api_key_actor

        - `admin_api_key_id: string`

        - `ip_address: string`

        - `user_agent: string`

      - `ServiceAccountActor object`

        - `type: optional "service_account_actor"`

          default: service_account_actor

        - `ip_address: string`

        - `service_account_id: string`

        - `user_agent: string`

      - `ScimDirectorySyncActor object`

        - `type: optional "scim_directory_sync_actor"`

          default: scim_directory_sync_actor

        - `directory_id: string`

        - `workos_event_id: string`

        - `idp_connection_type: optional string or null`

      - `FederatedIdentityActor object`

        A federated external workload authenticated via a verified OIDC token.

        Carries the verified issuer, subject, and audience claims from the
        presented JWT.

        - `type: optional "federated_identity_actor"`

          default: federated_identity_actor

        - `issuer: string`

        - `subject: string`

        - `audience: optional array of string`

        - `ip_address: optional string or null`

        - `user_agent: optional string or null`

      - `FederatedActor object`

        An external identity asserted by a trusted provider — a cloud-provider
        gateway or a customer-registered federation issuer — acting without an
        Anthropic-provisioned account or service account.

        - `type: optional "federated_actor"`

          default: federated_actor

        - `provider: Aws or Azure or Gcp or Oidc`

          - `Aws object`

            Asserting party: the AWS account the organization is bound to.

            - `type: optional "aws"`

              default: aws

            - `account_id: string`

            - `signed_principal: string`

              The AWS-signed ARN of the IAM principal that requested the token.

          - `Azure object`

            Asserting party: the Azure subscription the organization is bound to.

            - `type: optional "azure"`

              default: azure

            - `subscription_id: string`

          - `Gcp object`

            Asserting party: the GCP project the organization is bound to.

            - `type: optional "gcp"`

              default: gcp

            - `project_number: string`

          - `Oidc object`

            Asserting party: a customer-registered OIDC federation issuer.

            - `type: optional "oidc"`

              default: oidc

            - `issuer: optional string or null`

              The federation issuer's URL. Null when the presented credential failed verification.

        - `ip_address: optional string or null`

        - `subject: optional string or null`

          The provider's verified identifier for the caller; its form depends on the provider.

        - `user_agent: optional string or null`

      - `AttestedDeviceActor object`

        An attested mobile device authenticated via Apple App Attest.

        - `type: optional "attested_device_actor"`

          default: attested_device_actor

        - `external_client_id: string`

        - `kid_hash: string`

        - `ip_address: optional string or null`

        - `user_agent: optional string or null`

    - `program_slug: string`

      The verification program the role belongs to.

    - `role: "accountable_officer" or "unspecified"`

      The role the person was invited to hold (values may be added over time): `accountable_officer`.

      - `"accountable_officer"`

      - `"unspecified"`

    - `id: optional string`

      Unique identifier for the activity e.g. 'activity_abcd1234'

    - `created_at: optional string`

      When this activity occurred.

      format: date-time

    - `organization_id: optional string or null`

      Organization ID this activity is associated with

    - `organization_uuid: optional string or null`

      Organization UUID where the activity occurred. Null when the activity is not tied to an organization (for example, login and logout events or calls to the Compliance API).

  - `WorkspaceMemberSpendLimitCreated object`

    A per-member or workspace-default Claude Code spend limit was created.

    - `type: optional "workspace_member_spend_limit_created"`

      default: workspace_member_spend_limit_created

    - `actor: APIActor or UserActor or UnauthenticatedUserActor or 9 more`

      - `APIActor object`

        - `type: optional "api_actor"`

          default: api_actor

        - `api_key_id: string`

        - `ip_address: string`

        - `user_agent: string`

      - `UserActor object`

        - `type: optional "user_actor"`

          default: user_actor

        - `email_address: string`

          format: email

        - `ip_address: string`

        - `user_agent: string`

        - `user_id: string`

      - `UnauthenticatedUserActor object`

        - `type: optional "unauthenticated_user_actor"`

          default: unauthenticated_user_actor

        - `ip_address: string`

        - `user_agent: string`

        - `unauthenticated_email_address: optional string or null`

          format: email

      - `AnthropicActor object`

        - `type: optional "anthropic_actor"`

          default: anthropic_actor

        - `email_address: optional string or null`

          format: email

      - `SystemActor object`

        Automated background processing performed by Anthropic systems, acting
        without a user or customer credential.

        - `type: optional "system_actor"`

          default: system_actor

        - `service: optional string or null`

          Name of the automated process that performed the action, when known.

      - `AgentActor object`

        An agent acting under its own identity rather than a user's.

        - `type: optional "agent_actor"`

          default: agent_actor

        - `agent_id: string`

          The agent's ID, such as "cagt_01HX...".

      - `AdminAPIKeyActor object`

        - `type: optional "admin_api_key_actor"`

          default: admin_api_key_actor

        - `admin_api_key_id: string`

        - `ip_address: string`

        - `user_agent: string`

      - `ServiceAccountActor object`

        - `type: optional "service_account_actor"`

          default: service_account_actor

        - `ip_address: string`

        - `service_account_id: string`

        - `user_agent: string`

      - `ScimDirectorySyncActor object`

        - `type: optional "scim_directory_sync_actor"`

          default: scim_directory_sync_actor

        - `directory_id: string`

        - `workos_event_id: string`

        - `idp_connection_type: optional string or null`

      - `FederatedIdentityActor object`

        A federated external workload authenticated via a verified OIDC token.

        Carries the verified issuer, subject, and audience claims from the
        presented JWT.

        - `type: optional "federated_identity_actor"`

          default: federated_identity_actor

        - `issuer: string`

        - `subject: string`

        - `audience: optional array of string`

        - `ip_address: optional string or null`

        - `user_agent: optional string or null`

      - `FederatedActor object`

        An external identity asserted by a trusted provider — a cloud-provider
        gateway or a customer-registered federation issuer — acting without an
        Anthropic-provisioned account or service account.

        - `type: optional "federated_actor"`

          default: federated_actor

        - `provider: Aws or Azure or Gcp or Oidc`

          - `Aws object`

            Asserting party: the AWS account the organization is bound to.

            - `type: optional "aws"`

              default: aws

            - `account_id: string`

            - `signed_principal: string`

              The AWS-signed ARN of the IAM principal that requested the token.

          - `Azure object`

            Asserting party: the Azure subscription the organization is bound to.

            - `type: optional "azure"`

              default: azure

            - `subscription_id: string`

          - `Gcp object`

            Asserting party: the GCP project the organization is bound to.

            - `type: optional "gcp"`

              default: gcp

            - `project_number: string`

          - `Oidc object`

            Asserting party: a customer-registered OIDC federation issuer.

            - `type: optional "oidc"`

              default: oidc

            - `issuer: optional string or null`

              The federation issuer's URL. Null when the presented credential failed verification.

        - `ip_address: optional string or null`

        - `subject: optional string or null`

          The provider's verified identifier for the caller; its form depends on the provider.

        - `user_agent: optional string or null`

      - `AttestedDeviceActor object`

        An attested mobile device authenticated via Apple App Attest.

        - `type: optional "attested_device_actor"`

          default: attested_device_actor

        - `external_client_id: string`

        - `kid_hash: string`

        - `ip_address: optional string or null`

        - `user_agent: optional string or null`

    - `id: optional string`

      Unique identifier for the activity e.g. 'activity_abcd1234'

    - `account_id: optional string or null`

      Tagged ID of the user (null for workspace-wide default).

    - `created_at: optional string`

      When this activity occurred.

      format: date-time

    - `limit_action: optional string or null`

      The action taken when the limit is reached.

    - `limit_usd: optional number or null`

      The spend limit threshold in USD cents.

    - `organization_id: optional string or null`

      Organization ID this activity is associated with

    - `organization_uuid: optional string or null`

      Organization UUID where the activity occurred. Null when the activity is not tied to an organization (for example, login and logout events or calls to the Compliance API).

    - `workspace_id: optional string or null`

      Tagged ID of the workspace.

  - `WorkspaceMemberSpendLimitDeleted object`

    A per-member or workspace-default Claude Code spend limit was deleted.

    - `type: optional "workspace_member_spend_limit_deleted"`

      default: workspace_member_spend_limit_deleted

    - `actor: APIActor or UserActor or UnauthenticatedUserActor or 9 more`

      - `APIActor object`

        - `type: optional "api_actor"`

          default: api_actor

        - `api_key_id: string`

        - `ip_address: string`

        - `user_agent: string`

      - `UserActor object`

        - `type: optional "user_actor"`

          default: user_actor

        - `email_address: string`

          format: email

        - `ip_address: string`

        - `user_agent: string`

        - `user_id: string`

      - `UnauthenticatedUserActor object`

        - `type: optional "unauthenticated_user_actor"`

          default: unauthenticated_user_actor

        - `ip_address: string`

        - `user_agent: string`

        - `unauthenticated_email_address: optional string or null`

          format: email

      - `AnthropicActor object`

        - `type: optional "anthropic_actor"`

          default: anthropic_actor

        - `email_address: optional string or null`

          format: email

      - `SystemActor object`

        Automated background processing performed by Anthropic systems, acting
        without a user or customer credential.

        - `type: optional "system_actor"`

          default: system_actor

        - `service: optional string or null`

          Name of the automated process that performed the action, when known.

      - `AgentActor object`

        An agent acting under its own identity rather than a user's.

        - `type: optional "agent_actor"`

          default: agent_actor

        - `agent_id: string`

          The agent's ID, such as "cagt_01HX...".

      - `AdminAPIKeyActor object`

        - `type: optional "admin_api_key_actor"`

          default: admin_api_key_actor

        - `admin_api_key_id: string`

        - `ip_address: string`

        - `user_agent: string`

      - `ServiceAccountActor object`

        - `type: optional "service_account_actor"`

          default: service_account_actor

        - `ip_address: string`

        - `service_account_id: string`

        - `user_agent: string`

      - `ScimDirectorySyncActor object`

        - `type: optional "scim_directory_sync_actor"`

          default: scim_directory_sync_actor

        - `directory_id: string`

        - `workos_event_id: string`

        - `idp_connection_type: optional string or null`

      - `FederatedIdentityActor object`

        A federated external workload authenticated via a verified OIDC token.

        Carries the verified issuer, subject, and audience claims from the
        presented JWT.

        - `type: optional "federated_identity_actor"`

          default: federated_identity_actor

        - `issuer: string`

        - `subject: string`

        - `audience: optional array of string`

        - `ip_address: optional string or null`

        - `user_agent: optional string or null`

      - `FederatedActor object`

        An external identity asserted by a trusted provider — a cloud-provider
        gateway or a customer-registered federation issuer — acting without an
        Anthropic-provisioned account or service account.

        - `type: optional "federated_actor"`

          default: federated_actor

        - `provider: Aws or Azure or Gcp or Oidc`

          - `Aws object`

            Asserting party: the AWS account the organization is bound to.

            - `type: optional "aws"`

              default: aws

            - `account_id: string`

            - `signed_principal: string`

              The AWS-signed ARN of the IAM principal that requested the token.

          - `Azure object`

            Asserting party: the Azure subscription the organization is bound to.

            - `type: optional "azure"`

              default: azure

            - `subscription_id: string`

          - `Gcp object`

            Asserting party: the GCP project the organization is bound to.

            - `type: optional "gcp"`

              default: gcp

            - `project_number: string`

          - `Oidc object`

            Asserting party: a customer-registered OIDC federation issuer.

            - `type: optional "oidc"`

              default: oidc

            - `issuer: optional string or null`

              The federation issuer's URL. Null when the presented credential failed verification.

        - `ip_address: optional string or null`

        - `subject: optional string or null`

          The provider's verified identifier for the caller; its form depends on the provider.

        - `user_agent: optional string or null`

      - `AttestedDeviceActor object`

        An attested mobile device authenticated via Apple App Attest.

        - `type: optional "attested_device_actor"`

          default: attested_device_actor

        - `external_client_id: string`

        - `kid_hash: string`

        - `ip_address: optional string or null`

        - `user_agent: optional string or null`

    - `id: optional string`

      Unique identifier for the activity e.g. 'activity_abcd1234'

    - `account_id: optional string or null`

      Tagged ID of the user (null for workspace-wide default).

    - `created_at: optional string`

      When this activity occurred.

      format: date-time

    - `organization_id: optional string or null`

      Organization ID this activity is associated with

    - `organization_uuid: optional string or null`

      Organization UUID where the activity occurred. Null when the activity is not tied to an organization (for example, login and logout events or calls to the Compliance API).

    - `spend_limit_id: optional string or null`

      UUID of the deleted spend limit.

    - `workspace_id: optional string or null`

      Tagged ID of the workspace.

  - `WorkspaceMemberSpendLimitUpdated object`

    A per-member Claude Code spend limit amount was updated.

    - `type: optional "workspace_member_spend_limit_updated"`

      default: workspace_member_spend_limit_updated

    - `actor: APIActor or UserActor or UnauthenticatedUserActor or 9 more`

      - `APIActor object`

        - `type: optional "api_actor"`

          default: api_actor

        - `api_key_id: string`

        - `ip_address: string`

        - `user_agent: string`

      - `UserActor object`

        - `type: optional "user_actor"`

          default: user_actor

        - `email_address: string`

          format: email

        - `ip_address: string`

        - `user_agent: string`

        - `user_id: string`

      - `UnauthenticatedUserActor object`

        - `type: optional "unauthenticated_user_actor"`

          default: unauthenticated_user_actor

        - `ip_address: string`

        - `user_agent: string`

        - `unauthenticated_email_address: optional string or null`

          format: email

      - `AnthropicActor object`

        - `type: optional "anthropic_actor"`

          default: anthropic_actor

        - `email_address: optional string or null`

          format: email

      - `SystemActor object`

        Automated background processing performed by Anthropic systems, acting
        without a user or customer credential.

        - `type: optional "system_actor"`

          default: system_actor

        - `service: optional string or null`

          Name of the automated process that performed the action, when known.

      - `AgentActor object`

        An agent acting under its own identity rather than a user's.

        - `type: optional "agent_actor"`

          default: agent_actor

        - `agent_id: string`

          The agent's ID, such as "cagt_01HX...".

      - `AdminAPIKeyActor object`

        - `type: optional "admin_api_key_actor"`

          default: admin_api_key_actor

        - `admin_api_key_id: string`

        - `ip_address: string`

        - `user_agent: string`

      - `ServiceAccountActor object`

        - `type: optional "service_account_actor"`

          default: service_account_actor

        - `ip_address: string`

        - `service_account_id: string`

        - `user_agent: string`

      - `ScimDirectorySyncActor object`

        - `type: optional "scim_directory_sync_actor"`

          default: scim_directory_sync_actor

        - `directory_id: string`

        - `workos_event_id: string`

        - `idp_connection_type: optional string or null`

      - `FederatedIdentityActor object`

        A federated external workload authenticated via a verified OIDC token.

        Carries the verified issuer, subject, and audience claims from the
        presented JWT.

        - `type: optional "federated_identity_actor"`

          default: federated_identity_actor

        - `issuer: string`

        - `subject: string`

        - `audience: optional array of string`

        - `ip_address: optional string or null`

        - `user_agent: optional string or null`

      - `FederatedActor object`

        An external identity asserted by a trusted provider — a cloud-provider
        gateway or a customer-registered federation issuer — acting without an
        Anthropic-provisioned account or service account.

        - `type: optional "federated_actor"`

          default: federated_actor

        - `provider: Aws or Azure or Gcp or Oidc`

          - `Aws object`

            Asserting party: the AWS account the organization is bound to.

            - `type: optional "aws"`

              default: aws

            - `account_id: string`

            - `signed_principal: string`

              The AWS-signed ARN of the IAM principal that requested the token.

          - `Azure object`

            Asserting party: the Azure subscription the organization is bound to.

            - `type: optional "azure"`

              default: azure

            - `subscription_id: string`

          - `Gcp object`

            Asserting party: the GCP project the organization is bound to.

            - `type: optional "gcp"`

              default: gcp

            - `project_number: string`

          - `Oidc object`

            Asserting party: a customer-registered OIDC federation issuer.

            - `type: optional "oidc"`

              default: oidc

            - `issuer: optional string or null`

              The federation issuer's URL. Null when the presented credential failed verification.

        - `ip_address: optional string or null`

        - `subject: optional string or null`

          The provider's verified identifier for the caller; its form depends on the provider.

        - `user_agent: optional string or null`

      - `AttestedDeviceActor object`

        An attested mobile device authenticated via Apple App Attest.

        - `type: optional "attested_device_actor"`

          default: attested_device_actor

        - `external_client_id: string`

        - `kid_hash: string`

        - `ip_address: optional string or null`

        - `user_agent: optional string or null`

    - `id: optional string`

      Unique identifier for the activity e.g. 'activity_abcd1234'

    - `account_id: optional string or null`

      Tagged ID of the user (null for workspace-wide default).

    - `created_at: optional string`

      When this activity occurred.

      format: date-time

    - `new_limit_usd: optional number or null`

      The new spend limit threshold in USD cents.

    - `organization_id: optional string or null`

      Organization ID this activity is associated with

    - `organization_uuid: optional string or null`

      Organization UUID where the activity occurred. Null when the activity is not tied to an organization (for example, login and logout events or calls to the Compliance API).

    - `spend_limit_id: optional string or null`

      UUID of the spend limit.

    - `workspace_id: optional string or null`

      Tagged ID of the workspace.

  - `WorkspaceSpendLimitAlertEmailsUpdated object`

    Spend limit alert email recipients were updated for a workspace.

    - `type: optional "workspace_spend_limit_alert_emails_updated"`

      default: workspace_spend_limit_alert_emails_updated

    - `actor: APIActor or UserActor or UnauthenticatedUserActor or 9 more`

      - `APIActor object`

        - `type: optional "api_actor"`

          default: api_actor

        - `api_key_id: string`

        - `ip_address: string`

        - `user_agent: string`

      - `UserActor object`

        - `type: optional "user_actor"`

          default: user_actor

        - `email_address: string`

          format: email

        - `ip_address: string`

        - `user_agent: string`

        - `user_id: string`

      - `UnauthenticatedUserActor object`

        - `type: optional "unauthenticated_user_actor"`

          default: unauthenticated_user_actor

        - `ip_address: string`

        - `user_agent: string`

        - `unauthenticated_email_address: optional string or null`

          format: email

      - `AnthropicActor object`

        - `type: optional "anthropic_actor"`

          default: anthropic_actor

        - `email_address: optional string or null`

          format: email

      - `SystemActor object`

        Automated background processing performed by Anthropic systems, acting
        without a user or customer credential.

        - `type: optional "system_actor"`

          default: system_actor

        - `service: optional string or null`

          Name of the automated process that performed the action, when known.

      - `AgentActor object`

        An agent acting under its own identity rather than a user's.

        - `type: optional "agent_actor"`

          default: agent_actor

        - `agent_id: string`

          The agent's ID, such as "cagt_01HX...".

      - `AdminAPIKeyActor object`

        - `type: optional "admin_api_key_actor"`

          default: admin_api_key_actor

        - `admin_api_key_id: string`

        - `ip_address: string`

        - `user_agent: string`

      - `ServiceAccountActor object`

        - `type: optional "service_account_actor"`

          default: service_account_actor

        - `ip_address: string`

        - `service_account_id: string`

        - `user_agent: string`

      - `ScimDirectorySyncActor object`

        - `type: optional "scim_directory_sync_actor"`

          default: scim_directory_sync_actor

        - `directory_id: string`

        - `workos_event_id: string`

        - `idp_connection_type: optional string or null`

      - `FederatedIdentityActor object`

        A federated external workload authenticated via a verified OIDC token.

        Carries the verified issuer, subject, and audience claims from the
        presented JWT.

        - `type: optional "federated_identity_actor"`

          default: federated_identity_actor

        - `issuer: string`

        - `subject: string`

        - `audience: optional array of string`

        - `ip_address: optional string or null`

        - `user_agent: optional string or null`

      - `FederatedActor object`

        An external identity asserted by a trusted provider — a cloud-provider
        gateway or a customer-registered federation issuer — acting without an
        Anthropic-provisioned account or service account.

        - `type: optional "federated_actor"`

          default: federated_actor

        - `provider: Aws or Azure or Gcp or Oidc`

          - `Aws object`

            Asserting party: the AWS account the organization is bound to.

            - `type: optional "aws"`

              default: aws

            - `account_id: string`

            - `signed_principal: string`

              The AWS-signed ARN of the IAM principal that requested the token.

          - `Azure object`

            Asserting party: the Azure subscription the organization is bound to.

            - `type: optional "azure"`

              default: azure

            - `subscription_id: string`

          - `Gcp object`

            Asserting party: the GCP project the organization is bound to.

            - `type: optional "gcp"`

              default: gcp

            - `project_number: string`

          - `Oidc object`

            Asserting party: a customer-registered OIDC federation issuer.

            - `type: optional "oidc"`

              default: oidc

            - `issuer: optional string or null`

              The federation issuer's URL. Null when the presented credential failed verification.

        - `ip_address: optional string or null`

        - `subject: optional string or null`

          The provider's verified identifier for the caller; its form depends on the provider.

        - `user_agent: optional string or null`

      - `AttestedDeviceActor object`

        An attested mobile device authenticated via Apple App Attest.

        - `type: optional "attested_device_actor"`

          default: attested_device_actor

        - `external_client_id: string`

        - `kid_hash: string`

        - `ip_address: optional string or null`

        - `user_agent: optional string or null`

    - `id: optional string`

      Unique identifier for the activity e.g. 'activity_abcd1234'

    - `alert_emails: optional array of string or null`

      Updated list of alert email addresses.

    - `created_at: optional string`

      When this activity occurred.

      format: date-time

    - `organization_id: optional string or null`

      Organization ID this activity is associated with

    - `organization_uuid: optional string or null`

      Organization UUID where the activity occurred. Null when the activity is not tied to an organization (for example, login and logout events or calls to the Compliance API).

    - `workspace_id: optional string or null`

      Tagged ID of the workspace.

  - `WorkspaceSpendLimitCreated object`

    A workspace-level API spend limit was created.

    - `type: optional "workspace_spend_limit_created"`

      default: workspace_spend_limit_created

    - `actor: APIActor or UserActor or UnauthenticatedUserActor or 9 more`

      - `APIActor object`

        - `type: optional "api_actor"`

          default: api_actor

        - `api_key_id: string`

        - `ip_address: string`

        - `user_agent: string`

      - `UserActor object`

        - `type: optional "user_actor"`

          default: user_actor

        - `email_address: string`

          format: email

        - `ip_address: string`

        - `user_agent: string`

        - `user_id: string`

      - `UnauthenticatedUserActor object`

        - `type: optional "unauthenticated_user_actor"`

          default: unauthenticated_user_actor

        - `ip_address: string`

        - `user_agent: string`

        - `unauthenticated_email_address: optional string or null`

          format: email

      - `AnthropicActor object`

        - `type: optional "anthropic_actor"`

          default: anthropic_actor

        - `email_address: optional string or null`

          format: email

      - `SystemActor object`

        Automated background processing performed by Anthropic systems, acting
        without a user or customer credential.

        - `type: optional "system_actor"`

          default: system_actor

        - `service: optional string or null`

          Name of the automated process that performed the action, when known.

      - `AgentActor object`

        An agent acting under its own identity rather than a user's.

        - `type: optional "agent_actor"`

          default: agent_actor

        - `agent_id: string`

          The agent's ID, such as "cagt_01HX...".

      - `AdminAPIKeyActor object`

        - `type: optional "admin_api_key_actor"`

          default: admin_api_key_actor

        - `admin_api_key_id: string`

        - `ip_address: string`

        - `user_agent: string`

      - `ServiceAccountActor object`

        - `type: optional "service_account_actor"`

          default: service_account_actor

        - `ip_address: string`

        - `service_account_id: string`

        - `user_agent: string`

      - `ScimDirectorySyncActor object`

        - `type: optional "scim_directory_sync_actor"`

          default: scim_directory_sync_actor

        - `directory_id: string`

        - `workos_event_id: string`

        - `idp_connection_type: optional string or null`

      - `FederatedIdentityActor object`

        A federated external workload authenticated via a verified OIDC token.

        Carries the verified issuer, subject, and audience claims from the
        presented JWT.

        - `type: optional "federated_identity_actor"`

          default: federated_identity_actor

        - `issuer: string`

        - `subject: string`

        - `audience: optional array of string`

        - `ip_address: optional string or null`

        - `user_agent: optional string or null`

      - `FederatedActor object`

        An external identity asserted by a trusted provider — a cloud-provider
        gateway or a customer-registered federation issuer — acting without an
        Anthropic-provisioned account or service account.

        - `type: optional "federated_actor"`

          default: federated_actor

        - `provider: Aws or Azure or Gcp or Oidc`

          - `Aws object`

            Asserting party: the AWS account the organization is bound to.

            - `type: optional "aws"`

              default: aws

            - `account_id: string`

            - `signed_principal: string`

              The AWS-signed ARN of the IAM principal that requested the token.

          - `Azure object`

            Asserting party: the Azure subscription the organization is bound to.

            - `type: optional "azure"`

              default: azure

            - `subscription_id: string`

          - `Gcp object`

            Asserting party: the GCP project the organization is bound to.

            - `type: optional "gcp"`

              default: gcp

            - `project_number: string`

          - `Oidc object`

            Asserting party: a customer-registered OIDC federation issuer.

            - `type: optional "oidc"`

              default: oidc

            - `issuer: optional string or null`

              The federation issuer's URL. Null when the presented credential failed verification.

        - `ip_address: optional string or null`

        - `subject: optional string or null`

          The provider's verified identifier for the caller; its form depends on the provider.

        - `user_agent: optional string or null`

      - `AttestedDeviceActor object`

        An attested mobile device authenticated via Apple App Attest.

        - `type: optional "attested_device_actor"`

          default: attested_device_actor

        - `external_client_id: string`

        - `kid_hash: string`

        - `ip_address: optional string or null`

        - `user_agent: optional string or null`

    - `id: optional string`

      Unique identifier for the activity e.g. 'activity_abcd1234'

    - `created_at: optional string`

      When this activity occurred.

      format: date-time

    - `limit_action: optional string or null`

      The action taken when the limit is reached (notify_only or notify_and_pause).

    - `limit_usd: optional number or null`

      The spend limit threshold in USD cents.

    - `organization_id: optional string or null`

      Organization ID this activity is associated with

    - `organization_uuid: optional string or null`

      Organization UUID where the activity occurred. Null when the activity is not tied to an organization (for example, login and logout events or calls to the Compliance API).

    - `request_source: optional "admin_api" or "console" or "unspecified" or null`

      Where the change was made: "console" (in the Claude Console) or "admin_api" (through the Admin API).

      - `"admin_api"`

      - `"console"`

      - `"unspecified"`

    - `tagged_spend_limit_id: optional string or null`

      Tagged ID of the spend limit (for example "spl_01..."), as the Admin API returns it.

    - `workspace_id: optional string or null`

      Tagged ID of the workspace.

  - `WorkspaceSpendLimitDeleted object`

    A workspace-level API spend limit was deleted.

    - `type: optional "workspace_spend_limit_deleted"`

      default: workspace_spend_limit_deleted

    - `actor: APIActor or UserActor or UnauthenticatedUserActor or 9 more`

      - `APIActor object`

        - `type: optional "api_actor"`

          default: api_actor

        - `api_key_id: string`

        - `ip_address: string`

        - `user_agent: string`

      - `UserActor object`

        - `type: optional "user_actor"`

          default: user_actor

        - `email_address: string`

          format: email

        - `ip_address: string`

        - `user_agent: string`

        - `user_id: string`

      - `UnauthenticatedUserActor object`

        - `type: optional "unauthenticated_user_actor"`

          default: unauthenticated_user_actor

        - `ip_address: string`

        - `user_agent: string`

        - `unauthenticated_email_address: optional string or null`

          format: email

      - `AnthropicActor object`

        - `type: optional "anthropic_actor"`

          default: anthropic_actor

        - `email_address: optional string or null`

          format: email

      - `SystemActor object`

        Automated background processing performed by Anthropic systems, acting
        without a user or customer credential.

        - `type: optional "system_actor"`

          default: system_actor

        - `service: optional string or null`

          Name of the automated process that performed the action, when known.

      - `AgentActor object`

        An agent acting under its own identity rather than a user's.

        - `type: optional "agent_actor"`

          default: agent_actor

        - `agent_id: string`

          The agent's ID, such as "cagt_01HX...".

      - `AdminAPIKeyActor object`

        - `type: optional "admin_api_key_actor"`

          default: admin_api_key_actor

        - `admin_api_key_id: string`

        - `ip_address: string`

        - `user_agent: string`

      - `ServiceAccountActor object`

        - `type: optional "service_account_actor"`

          default: service_account_actor

        - `ip_address: string`

        - `service_account_id: string`

        - `user_agent: string`

      - `ScimDirectorySyncActor object`

        - `type: optional "scim_directory_sync_actor"`

          default: scim_directory_sync_actor

        - `directory_id: string`

        - `workos_event_id: string`

        - `idp_connection_type: optional string or null`

      - `FederatedIdentityActor object`

        A federated external workload authenticated via a verified OIDC token.

        Carries the verified issuer, subject, and audience claims from the
        presented JWT.

        - `type: optional "federated_identity_actor"`

          default: federated_identity_actor

        - `issuer: string`

        - `subject: string`

        - `audience: optional array of string`

        - `ip_address: optional string or null`

        - `user_agent: optional string or null`

      - `FederatedActor object`

        An external identity asserted by a trusted provider — a cloud-provider
        gateway or a customer-registered federation issuer — acting without an
        Anthropic-provisioned account or service account.

        - `type: optional "federated_actor"`

          default: federated_actor

        - `provider: Aws or Azure or Gcp or Oidc`

          - `Aws object`

            Asserting party: the AWS account the organization is bound to.

            - `type: optional "aws"`

              default: aws

            - `account_id: string`

            - `signed_principal: string`

              The AWS-signed ARN of the IAM principal that requested the token.

          - `Azure object`

            Asserting party: the Azure subscription the organization is bound to.

            - `type: optional "azure"`

              default: azure

            - `subscription_id: string`

          - `Gcp object`

            Asserting party: the GCP project the organization is bound to.

            - `type: optional "gcp"`

              default: gcp

            - `project_number: string`

          - `Oidc object`

            Asserting party: a customer-registered OIDC federation issuer.

            - `type: optional "oidc"`

              default: oidc

            - `issuer: optional string or null`

              The federation issuer's URL. Null when the presented credential failed verification.

        - `ip_address: optional string or null`

        - `subject: optional string or null`

          The provider's verified identifier for the caller; its form depends on the provider.

        - `user_agent: optional string or null`

      - `AttestedDeviceActor object`

        An attested mobile device authenticated via Apple App Attest.

        - `type: optional "attested_device_actor"`

          default: attested_device_actor

        - `external_client_id: string`

        - `kid_hash: string`

        - `ip_address: optional string or null`

        - `user_agent: optional string or null`

    - `id: optional string`

      Unique identifier for the activity e.g. 'activity_abcd1234'

    - `created_at: optional string`

      When this activity occurred.

      format: date-time

    - `organization_id: optional string or null`

      Organization ID this activity is associated with

    - `organization_uuid: optional string or null`

      Organization UUID where the activity occurred. Null when the activity is not tied to an organization (for example, login and logout events or calls to the Compliance API).

    - `request_source: optional "admin_api" or "console" or "unspecified" or null`

      Where the change was made: "console" (in the Claude Console) or "admin_api" (through the Admin API).

      - `"admin_api"`

      - `"console"`

      - `"unspecified"`

    - `spend_limit_id: optional string or null`

      UUID of the deleted spend limit.

    - `tagged_spend_limit_id: optional string or null`

      Tagged ID of the spend limit (for example "spl_01..."), as the Admin API returns it.

    - `workspace_id: optional string or null`

      Tagged ID of the workspace.

  - `WorkspaceSpendLimitUpdated object`

    The amount of a workspace-level API spend limit was changed.

    - `type: optional "workspace_spend_limit_updated"`

      default: workspace_spend_limit_updated

    - `actor: APIActor or UserActor or UnauthenticatedUserActor or 9 more`

      - `APIActor object`

        - `type: optional "api_actor"`

          default: api_actor

        - `api_key_id: string`

        - `ip_address: string`

        - `user_agent: string`

      - `UserActor object`

        - `type: optional "user_actor"`

          default: user_actor

        - `email_address: string`

          format: email

        - `ip_address: string`

        - `user_agent: string`

        - `user_id: string`

      - `UnauthenticatedUserActor object`

        - `type: optional "unauthenticated_user_actor"`

          default: unauthenticated_user_actor

        - `ip_address: string`

        - `user_agent: string`

        - `unauthenticated_email_address: optional string or null`

          format: email

      - `AnthropicActor object`

        - `type: optional "anthropic_actor"`

          default: anthropic_actor

        - `email_address: optional string or null`

          format: email

      - `SystemActor object`

        Automated background processing performed by Anthropic systems, acting
        without a user or customer credential.

        - `type: optional "system_actor"`

          default: system_actor

        - `service: optional string or null`

          Name of the automated process that performed the action, when known.

      - `AgentActor object`

        An agent acting under its own identity rather than a user's.

        - `type: optional "agent_actor"`

          default: agent_actor

        - `agent_id: string`

          The agent's ID, such as "cagt_01HX...".

      - `AdminAPIKeyActor object`

        - `type: optional "admin_api_key_actor"`

          default: admin_api_key_actor

        - `admin_api_key_id: string`

        - `ip_address: string`

        - `user_agent: string`

      - `ServiceAccountActor object`

        - `type: optional "service_account_actor"`

          default: service_account_actor

        - `ip_address: string`

        - `service_account_id: string`

        - `user_agent: string`

      - `ScimDirectorySyncActor object`

        - `type: optional "scim_directory_sync_actor"`

          default: scim_directory_sync_actor

        - `directory_id: string`

        - `workos_event_id: string`

        - `idp_connection_type: optional string or null`

      - `FederatedIdentityActor object`

        A federated external workload authenticated via a verified OIDC token.

        Carries the verified issuer, subject, and audience claims from the
        presented JWT.

        - `type: optional "federated_identity_actor"`

          default: federated_identity_actor

        - `issuer: string`

        - `subject: string`

        - `audience: optional array of string`

        - `ip_address: optional string or null`

        - `user_agent: optional string or null`

      - `FederatedActor object`

        An external identity asserted by a trusted provider — a cloud-provider
        gateway or a customer-registered federation issuer — acting without an
        Anthropic-provisioned account or service account.

        - `type: optional "federated_actor"`

          default: federated_actor

        - `provider: Aws or Azure or Gcp or Oidc`

          - `Aws object`

            Asserting party: the AWS account the organization is bound to.

            - `type: optional "aws"`

              default: aws

            - `account_id: string`

            - `signed_principal: string`

              The AWS-signed ARN of the IAM principal that requested the token.

          - `Azure object`

            Asserting party: the Azure subscription the organization is bound to.

            - `type: optional "azure"`

              default: azure

            - `subscription_id: string`

          - `Gcp object`

            Asserting party: the GCP project the organization is bound to.

            - `type: optional "gcp"`

              default: gcp

            - `project_number: string`

          - `Oidc object`

            Asserting party: a customer-registered OIDC federation issuer.

            - `type: optional "oidc"`

              default: oidc

            - `issuer: optional string or null`

              The federation issuer's URL. Null when the presented credential failed verification.

        - `ip_address: optional string or null`

        - `subject: optional string or null`

          The provider's verified identifier for the caller; its form depends on the provider.

        - `user_agent: optional string or null`

      - `AttestedDeviceActor object`

        An attested mobile device authenticated via Apple App Attest.

        - `type: optional "attested_device_actor"`

          default: attested_device_actor

        - `external_client_id: string`

        - `kid_hash: string`

        - `ip_address: optional string or null`

        - `user_agent: optional string or null`

    - `id: optional string`

      Unique identifier for the activity e.g. 'activity_abcd1234'

    - `created_at: optional string`

      When this activity occurred.

      format: date-time

    - `limit_action: optional string or null`

      The action taken when the limit is reached (notify_only or notify_and_pause).

    - `limit_usd: optional number or null`

      The spend limit threshold in USD cents after the change.

    - `organization_id: optional string or null`

      Organization ID this activity is associated with

    - `organization_uuid: optional string or null`

      Organization UUID where the activity occurred. Null when the activity is not tied to an organization (for example, login and logout events or calls to the Compliance API).

    - `previous_limit_usd: optional number or null`

      The spend limit threshold in USD cents before the change.

    - `request_source: optional "admin_api" or "console" or "unspecified" or null`

      Where the change was made: "console" (in the Claude Console) or "admin_api" (through the Admin API).

      - `"admin_api"`

      - `"console"`

      - `"unspecified"`

    - `tagged_spend_limit_id: optional string or null`

      Tagged ID of the spend limit (for example "spl_01..."), as the Admin API returns it.

    - `workspace_id: optional string or null`

      Tagged ID of the workspace.

- `first_id: optional string or null`

- `has_more: optional boolean`

  default: false

- `last_id: optional string or null`

## Example

```bash
curl https://api.anthropic.com/v1/compliance/activities \
    -H 'anthropic-version: 2026-10-21' \
    -H "Authorization: Bearer $ANTHROPIC_COMPLIANCE_API_KEY"
```

### Response (200)

```json
{
  "data": [
    {
      "actor": {
        "api_key_id": "api_key_id",
        "ip_address": "ip_address",
        "user_agent": "user_agent",
        "type": "api_actor"
      },
      "decision": "blocked",
      "id": "id",
      "abuse_session_id": "abuse_session_id",
      "created_at": "2019-12-27T18:11:19.117Z",
      "organization_id": "organization_id",
      "organization_uuid": "organization_uuid",
      "type": "abuse_decision_received"
    }
  ],
  "first_id": "first_id",
  "has_more": true,
  "last_id": "last_id"
}
```