---
title: Remote
url: https://platform.claude.com/docs/en/api/compliance/apps/sessions/remote
---

# Remote

## List remote sessions

**GET** `/v1/compliance/apps/sessions/remote`

List remote sessions (Cowork sessions that run in Anthropic-managed
cloud environments) across the organizations the key may read.

Each entry carries session metadata only; retrieve a session's
transcript from the messages endpoint. By default the list spans every
such organization; pass up to 500 `organization_ids[]` values to
narrow it. Pass 1 to 10 `user_ids[]` values to scope the
list to specific users: that filter matches the session's owning user,
so agent-owned sessions are excluded whenever it is set. Bound results
in time with the `created_at` range parameters (`created_at.gte`,
`created_at.gt`, `created_at.lt`, `created_at.lte`; RFC 3339). To list
the sessions with transcript activity since a time, use
`order_by=updated_at` with `updated_at.gte` or `updated_at.gt`.

Results are sorted newest first by `created_at`, or, with
`order_by=updated_at`, least recently active first, with at most `limit`
sessions per page (default 100, maximum 500). Pagination is
forward-only: pass the response's `next_page` value back as `page` to
retrieve the next page, and stop when `next_page` is null.

Returns 403 with the `error_code` `organization_compliance_restricted` in
`error.details` when an organization the request covers, or the key's own
organization, has compliance settings that do not allow its remote
sessions to be listed through the Compliance API. No sessions are
returned, and the error does not say which organization it is.

### Query parameters

- `created_at: optional object`

  - `gt: optional string`

    Filter remote sessions created after this time (RFC 3339 format). See `created_at.gte` for polling advice.

    format: date-time

  - `gte: optional string`

    Filter remote sessions created at or after this time (RFC 3339 format). A session can join the list some time after its `created_at`, behind sessions already returned, so when polling, start each window well before the previous poll began and deduplicate by `id`. An overlap does not cover every such session; omit the time filters to list those too.

    format: date-time

  - `lt: optional string`

    Filter remote sessions created before this time (RFC 3339 format)

    format: date-time

  - `lte: optional string`

    Filter remote sessions created at or before this time (RFC 3339 format)

    format: date-time

- `limit: optional number`

  Maximum results (default: 100, max: 500)

  default: 100, minimum: 1, maximum: 500

- `order_by: optional "created_at" or "updated_at"`

  Sort key. `created_at` (default) lists the newest sessions first. `updated_at` lists the least recently active first. It requires `updated_at.gte` or `updated_at.gt` on every page, within the last 30 days on the first, and allows no other filter except `organization_ids[]`.

  default: created_at

  - `"created_at"`

  - `"updated_at"`

- `"organization_ids[]": optional array of string`

  Filter to specific child organization identifiers. Omit to enumerate every child organization the key may read.

  maxItems: 500

- `page: optional string`

  Opaque pagination token from a previous response's `next_page` field. Pass this to retrieve the next page of results. Clients should treat this value as an opaque string and not attempt to parse or interpret its contents, as the format may change without notice.

- `"project_ids[]": optional array of string`

  Filter to the sessions of up to 10 projects. Takes only the ID of a project whose `is_coordinated` is true; any other project's ID is a 400. Also a 400 when the projects hold more than 5,000 sessions between them. Requires exactly one organization; cannot be combined with `user_ids[]`.

  maxItems: 10

- `updated_at: optional object`

  - `gt: optional string`

    Filter to sessions with transcript activity after this time, or shortly before it (RFC 3339 format). Requires `order_by=updated_at`.

    format: date-time

  - `gte: optional string`

    Filter to sessions with transcript activity at or after this time, or shortly before it (RFC 3339 format). Requires `order_by=updated_at`.

    format: date-time

- `"user_ids[]": optional array of string`

  Filter to sessions owned by specific users (max 10 per request). Agent-owned sessions are excluded when this filter is set.

  maxItems: 10

### Headers

- `"anthropic-version": string`

  The version of the Claude API to use. Send an available version on every request. A request that sends any other value, including an empty one, returns a 400 error. This endpoint treats a request that omits this header as version `2023-06-01`; some other Compliance API endpoints return a 400 error instead.

  See [API versions](https://platform.claude.com/docs/en/api/versioning?sdk=http) for the available versions.

- `"x-api-key": optional string`

### Returns

- `data: array of object`

  - `id: string`

    Remote session identifier

  - `agent_id: string or null`

    Identifier of the automated agent that owns the session. Null for user-owned sessions. At most one of `user` and `agent_id` is set.

  - `claude_project_id: string or null`

    ID of the project the session is bound to, as the projects endpoints return it. Null when the session has no project binding.

  - `created_at: string`

    When the session was created (RFC 3339, UTC)

    format: date-time

  - `organization_uuid: string`

    UUID of the organization the session belongs to

  - `product_surface: string or null`

    The Claude product the session was created from. Currently `cowork_remote`, for Cowork sessions started on claude.ai web or mobile, `claude_tag`, for Claude Tag sessions started in Slack, `claude_in_slack_legacy`, for sessions of the earlier Claude in Slack app, and `claude_projects`, for the sessions of a project whose `is_coordinated` is true. More values will appear as other surfaces launch, so treat any unrecognized value as an unclassified surface rather than an error. Null for sessions created before this field was recorded, for surfaces that do not stamp it, and for unrecognized tag values.

  - `scheduled_task_id: string or null`

    ID of the scheduled task whose run started the session, prefixed `trig_`. The task may no longer exist. Null when no task is recorded, even if a task started or ran in the session.

  - `scheduled_task_trigger: "api" or "github_event" or "on_demand" or "scheduled" or null`

    What started the scheduled task's run that created the session: its schedule (`scheduled`), a GitHub event (`github_event`), a call to the task's endpoint (`api`) or a request to run it now (`on_demand`). More values may be added. Set only on sessions returned as the user's chat. Null when not known, and always on the list endpoint.

    - `"api"`

    - `"github_event"`

    - `"on_demand"`

    - `"scheduled"`

  - `slack: object or null`

    A Claude Tag session's Slack conversation: the thread, channel or direct message that the session serves now, or null while that is a thread with no first message yet; otherwise the most recent thread that it served; otherwise the whole channel that it was created for. A whole direct message is not named once its session stops serving it. Null for a session whose `product_surface` is not `claude_tag`, for every session while the list is not narrowed to the products that it serves, and where no conversation is recorded, so null does not show that the session served none. It can change, or become null, while the session exists, and that alone does not move `updated_at`. Always null on the messages endpoint.

    - `channel_id: string`

      Slack's identifier of the channel, e.g. `C0456EFGH`, or of the direct message, e.g. `D0789JKLM`.

    - `thread_id: string or null`

      Slack's identifier of the thread: the `ts` of its first message, e.g. `1700000000.000100`, which Slack and the Activity Feed name `thread_ts`. It is unique only within `channel_id`. Null when the conversation is a whole channel or direct message.

    - `workspace_id: string or null`

      Slack's identifier of the workspace, e.g. `T0123ABCD`, or of the Slack Enterprise Grid, e.g. `E0123ABCD`, where the conversation is recorded under the Grid and not one of its workspaces. Some older workspace identifiers also begin with `E`. Null when neither is recorded.

  - `started_by_user: object or null`

    The user who initiated an agent-owned session (for example, by mentioning Claude in Slack or via a scheduled trigger). Null for user-owned sessions — where the session's `user` started it — and for agent sessions with no human initiator. For initiators no longer a member of an organization the key may read, the object is populated with `email_address` null.

    - `id: string`

      User identifier

    - `email_address: string or null`

      User's email address. Null when the user is no longer a member of an organization the key may read — `id` remains set so attribution is preserved. The messages endpoint does not resolve email addresses; this field is always null there.

  - `status: string`

    Session lifecycle state. One of `active`, `paused`, `archived`, or `failed` — the lifecycle states the owning product surface exposes — plus `pending`, a brief transient state that resolves before any transcript content exists. The list endpoint includes `pending`; the messages endpoint returns 404 for it. Deleted sessions are not returned on either endpoint. Treat unrecognized values as an unknown state rather than an error.

  - `tags: map[string]`

    The tags set on the session itself, as each tag key's text mapped to its value's text. Empty when the session has no tags, while it is in a project, or when its tags aren't served. It can also be empty for a session stored under a customer-managed key, or if the organization's data is kept for a limited time, so empty doesn't always mean that the session has no tags.

  - `updated_at: string`

    When the session was last modified (RFC 3339, UTC)

    format: date-time

  - `user: object or null`

    The user who owns the session. Null for sessions owned by an automated agent rather than a user. At most one of `user` and `agent_id` is set. For users no longer a member of an organization the key may read, the object is populated with `email_address` null.

    - `id: string`

      User identifier

    - `email_address: string or null`

      User's email address. Null when the user is no longer a member of an organization the key may read — `id` remains set so attribution is preserved. The messages endpoint does not resolve email addresses; this field is always null there.

- `next_page: string or null`

  Opaque page token; pass as `page` to retrieve the next page. Null when no rows exist after this page. Treat this value as opaque; do not parse or store it long-term, as the format may change without notice.

### Example

```bash
curl https://api.anthropic.com/v1/compliance/apps/sessions/remote \
    -H 'anthropic-version: 2026-10-21' \
    -H "Authorization: Bearer $ANTHROPIC_COMPLIANCE_API_KEY"
```

#### Response (200)

```json
{
  "data": [
    {
      "id": "cse_01A0000000000000000000000",
      "organization_uuid": "00000000-0000-0000-0000-000000000000",
      "user": {
        "id": "user_01A0000000000000000000000",
        "email_address": "user@example.com"
      },
      "status": "active",
      "created_at": "2026-01-02T03:04:05.000000Z",
      "updated_at": "2026-01-02T03:04:05.000000Z",
      "product_surface": "cowork_remote",
      "claude_project_id": "claude_proj_01Nm7PqRsTuVwXyZaBcDeFgH",
      "scheduled_task_id": "trig_01A0000000000000000000000"
    }
  ],
  "next_page": "page_AAE..."
}
```

## Domain types

### Remote List Response

- `RemoteListResponse object`

  Metadata for one remote session, as returned in the list response
  and in the messages response's `session` field.

  Carries session attributes only, not transcript content. Use the
  messages endpoint to retrieve a session's transcript.

  - `id: string`

    Remote session identifier

  - `agent_id: string or null`

    Identifier of the automated agent that owns the session. Null for user-owned sessions. At most one of `user` and `agent_id` is set.

  - `claude_project_id: string or null`

    ID of the project the session is bound to, as the projects endpoints return it. Null when the session has no project binding.

  - `created_at: string`

    When the session was created (RFC 3339, UTC)

    format: date-time

  - `organization_uuid: string`

    UUID of the organization the session belongs to

  - `product_surface: string or null`

    The Claude product the session was created from. Currently `cowork_remote`, for Cowork sessions started on claude.ai web or mobile, `claude_tag`, for Claude Tag sessions started in Slack, `claude_in_slack_legacy`, for sessions of the earlier Claude in Slack app, and `claude_projects`, for the sessions of a project whose `is_coordinated` is true. More values will appear as other surfaces launch, so treat any unrecognized value as an unclassified surface rather than an error. Null for sessions created before this field was recorded, for surfaces that do not stamp it, and for unrecognized tag values.

  - `scheduled_task_id: string or null`

    ID of the scheduled task whose run started the session, prefixed `trig_`. The task may no longer exist. Null when no task is recorded, even if a task started or ran in the session.

  - `scheduled_task_trigger: "api" or "github_event" or "on_demand" or "scheduled" or null`

    What started the scheduled task's run that created the session: its schedule (`scheduled`), a GitHub event (`github_event`), a call to the task's endpoint (`api`) or a request to run it now (`on_demand`). More values may be added. Set only on sessions returned as the user's chat. Null when not known, and always on the list endpoint.

    - `"api"`

    - `"github_event"`

    - `"on_demand"`

    - `"scheduled"`

  - `slack: object or null`

    A Claude Tag session's Slack conversation: the thread, channel or direct message that the session serves now, or null while that is a thread with no first message yet; otherwise the most recent thread that it served; otherwise the whole channel that it was created for. A whole direct message is not named once its session stops serving it. Null for a session whose `product_surface` is not `claude_tag`, for every session while the list is not narrowed to the products that it serves, and where no conversation is recorded, so null does not show that the session served none. It can change, or become null, while the session exists, and that alone does not move `updated_at`. Always null on the messages endpoint.

    - `channel_id: string`

      Slack's identifier of the channel, e.g. `C0456EFGH`, or of the direct message, e.g. `D0789JKLM`.

    - `thread_id: string or null`

      Slack's identifier of the thread: the `ts` of its first message, e.g. `1700000000.000100`, which Slack and the Activity Feed name `thread_ts`. It is unique only within `channel_id`. Null when the conversation is a whole channel or direct message.

    - `workspace_id: string or null`

      Slack's identifier of the workspace, e.g. `T0123ABCD`, or of the Slack Enterprise Grid, e.g. `E0123ABCD`, where the conversation is recorded under the Grid and not one of its workspaces. Some older workspace identifiers also begin with `E`. Null when neither is recorded.

  - `started_by_user: object or null`

    The user who initiated an agent-owned session (for example, by mentioning Claude in Slack or via a scheduled trigger). Null for user-owned sessions — where the session's `user` started it — and for agent sessions with no human initiator. For initiators no longer a member of an organization the key may read, the object is populated with `email_address` null.

    - `id: string`

      User identifier

    - `email_address: string or null`

      User's email address. Null when the user is no longer a member of an organization the key may read — `id` remains set so attribution is preserved. The messages endpoint does not resolve email addresses; this field is always null there.

  - `status: string`

    Session lifecycle state. One of `active`, `paused`, `archived`, or `failed` — the lifecycle states the owning product surface exposes — plus `pending`, a brief transient state that resolves before any transcript content exists. The list endpoint includes `pending`; the messages endpoint returns 404 for it. Deleted sessions are not returned on either endpoint. Treat unrecognized values as an unknown state rather than an error.

  - `tags: map[string]`

    The tags set on the session itself, as each tag key's text mapped to its value's text. Empty when the session has no tags, while it is in a project, or when its tags aren't served. It can also be empty for a session stored under a customer-managed key, or if the organization's data is kept for a limited time, so empty doesn't always mean that the session has no tags.

  - `updated_at: string`

    When the session was last modified (RFC 3339, UTC)

    format: date-time

  - `user: object or null`

    The user who owns the session. Null for sessions owned by an automated agent rather than a user. At most one of `user` and `agent_id` is set. For users no longer a member of an organization the key may read, the object is populated with `email_address` null.

    - `id: string`

      User identifier

    - `email_address: string or null`

      User's email address. Null when the user is no longer a member of an organization the key may read — `id` remains set so attribution is preserved. The messages endpoint does not resolve email addresses; this field is always null there.

## Remote › Messages

### Retrieve remote session messages

**GET** `/v1/compliance/apps/sessions/remote/{claude_remote_session_id}/messages`

Retrieve one remote session's transcript: user prompts, assistant
responses, and tool calls and results. Thinking blocks and images are
not included. Some notes for the assistant that Claude's apps add to a user's
message, without showing them to the user, are withheld: such a `text` block
is returned empty with `added_as_context: true`. Other added text is returned
in full.

For some products, a session is returned as the messages of the user's chat
instead. Message text that the product did not show the user is left out. See
`truncated` and `content_unavailable`. An entry can also stand for input
outside the chat, such as a task or a reaction. Of a voice call, only what was
saved to the chat is returned. Such a session can gain messages without its
`updated_at` changing, so read it again periodically.

Such a session can also hold the assistant's tool calls, whether or not the
user saw them. A call is an `assistant` entry with `tool_use` blocks, and has
the arguments that the assistant asked for, before any change by the user. Its
result is a `user` entry with `tool_result` blocks and `sent_by_user_id` null,
and can include sensitive data and other people's messages. A block whose
arguments or result are withheld has `truncated` true, and an `assistant`
entry with `content_unavailable` true can stand for withheld calls. Entries
with `role` `control` hold permission requests and answers. Calls and
approvals can be incomplete, and neither an `allow` nor a result proves that a
call ran.

Messages are returned oldest first by default; pass `order=desc` to
reverse. Pagination uses the same `page`/`next_page` scheme as the
list endpoint, with at most `limit` messages per page (default 100,
maximum 1000); keep paginating until `next_page` is null.
`tool_use_input_max_bytes` and `tool_result_max_bytes` cap how many
bytes of each tool-use input and each tool-result text item are
returned; a block shortened by either cap carries `truncated: true`.

The response embeds the session's metadata under `session` alongside
the paginated `data` array. On this endpoint `session.user.email_address`
and `session.started_by_user` are always null; read them from the list
endpoint instead.

Returns 404 while the session is still `pending`, for deleted sessions,
and for sessions outside the organizations the key may read. A
malformed session identifier returns 400.

Returns 403 with the `error_code` `organization_compliance_restricted` in
`error.details` when the session's organization, or the key's own
organization, has compliance settings that do not allow its remote
sessions to be read through the Compliance API. A retry does not help
until those settings change.

#### Path parameters

- `claude_remote_session_id: string`

  The remote session identifier (`cse_...`) to retrieve

#### Query parameters

- `limit: optional number`

  Maximum results (default: 100, max: 1000)

  default: 100, minimum: 1, maximum: 1000

- `order: optional "asc" or "desc"`

  Sort direction. `asc` (oldest-first) or `desc`.

  default: asc

  - `"asc"`

  - `"desc"`

- `page: optional string`

  Opaque pagination token from a previous response's `next_page` field. Pass this to retrieve the next page of results. Clients should treat this value as an opaque string and not attempt to parse or interpret its contents, as the format may change without notice.

- `tool_result_max_bytes: optional number`

  Truncate each text item inside a tool result to at most this many bytes (cut on a code-point boundary). Pass `-1` to request the server maximum. `0` is not a valid value.

  default: 10000, minimum: -1, maximum: 2147483647

- `tool_use_input_max_bytes: optional number`

  Truncate each tool-use input to at most this many bytes (cut on a code-point boundary so the result is valid UTF-8). Pass `-1` to request the server maximum. `0` is not a valid value.

  default: 10000, minimum: -1, maximum: 2147483647

#### Headers

- `"anthropic-version": string`

  The version of the Claude API to use. Send an available version on every request. A request that sends any other value, including an empty one, returns a 400 error. This endpoint treats a request that omits this header as version `2023-06-01`; some other Compliance API endpoints return a 400 error instead.

  See [API versions](https://platform.claude.com/docs/en/api/versioning?sdk=http) for the available versions.

- `"x-api-key": optional string`

#### Returns

- `data: array of object`

  Transcript turns for this page, ordered by transcript position. `created_at` is a commit timestamp and may tie or invert under concurrent writes; do not re-sort by it.

  - `id: string`

    Unique identifier for the message, e.g. `csev_abc123`

  - `content: array of Text or ToolUse or ToolResult or Control`

    Content blocks within the message

    - `Text object`

      Text content block.

      - `type: "text"`

        default: text

      - `added_as_context: boolean`

        True when the server recognized this text block, by its exact wording, as a note that a Claude app adds to a user's message for the assistant, and withheld it: `text` is then empty. The match is on the text alone, so it does not prove that an app wrote the block. False does not mean that the user typed the text: other added text, including some of the apps' notes, is exported in full. Always false on assistant messages.

        default: false

      - `text: string`

        Text content from the user or the assistant. Empty when the text is withheld: see `added_as_context`.

      - `truncated: boolean`

        True when `text` exceeded the server-defined maximum (approximately 1 MiB) and was shortened, or is Claude Code's placeholder for content too large to store. On a session that is returned as the messages of the user's chat, also true when part of the message is left out: for example its files, the words before an edit, or wording that an app added for the assistant. In such a `user` message, a paragraph that is exactly `[…]` can stand for words left out. Not every omission has one, and a user can type one, so read this field, not the mark. False does not show that the text is all that the assistant received.

        default: false

    - `ToolUse object`

      Tool invocation requested by the assistant.

      - `type: "tool_use"`

        default: tool_use

      - `id: string or null`

        Tool-use ID, e.g. 'toolu_01AbC...'

      - `input: string`

        Arguments passed to the tool, as a JSON-encoded string. May be shortened — see the `truncated` field

      - `name: string`

        Name of the tool invoked

      - `truncated: boolean`

        True when `input` was shortened. Pass `tool_use_input_max_bytes=-1` to request full content, subject to the server-side maximum. Also true when the arguments are withheld, whatever limit the request sets.

        default: false

    - `ToolResult object`

      Result returned by a tool invocation.

      - `type: "tool_result"`

        default: tool_result

      - `content: array of object`

        Text content returned by the tool. Non-text item types are omitted.

        - `type: "text"`

          default: text

        - `text: string`

          Text returned by the tool

      - `is_error: boolean`

        True when the tool reported an error

      - `name: string`

        Name of the tool that produced this result

      - `tool_use_id: string or null`

        ID of the tool_use block this result responds to

      - `truncated: boolean`

        True when one or more text items in `content` were shortened, or `content` is Claude Code's placeholder for content too large to store. Pass `tool_result_max_bytes=-1` to request the full content of shortened items, subject to the server-side maximum. Also true when the result is withheld, whatever limit the request sets.

        default: false

    - `Control object`

      A control event in a remote session, such as a permission request for a tool
      call, an answer to one, or a request about a tool call on the user's own computer.
      Carries identifiers and decisions only, not the tool's input or output. More
      values may be added to `subtype`, `decided_by`, `scope`, `reason`,
      `approval_basis`, `caller_permission_mode` and `code`.

      - `type: "control"`

        default: control

      - `approval_basis: string or null`

        For `remote_tool_call`: how the request was allowed. `attested` (the server matched the call to an approval from the user's Claude app), `carried` (it was sent as allowed on another basis, which does not show whether a person approved the call) or `ask` (it was not sent as allowed, which includes a request to decline a call or to say what became of it). Null when the server sent the request as the session wrote it; `decision` and `caller_permission_mode` are then null too.

      - `caller_permission_mode: string or null`

        For `remote_tool_call`: the permission mode that the server sent with the request, e.g. `default`, `plan` or `acceptEdits`. It can differ from the session's own. A session that bypasses permissions shows `auto` or a stricter mode.

      - `code: string or null`

        For `remote_tool_result`: why the server refused the request. `no_approval` (it found no approval that matches), `policy_refused` (a policy, setting or limit does not allow it), `trusted_device_required` (it did not confirm that the session is on a trusted device), `unbound` (it did not confirm that the session has a linked computer), `tool_host_no_live_grant`, `bind_surface` or `not_served` (it could not send the request by this route, and the session can have another), `serving_disabled` (it was not sending requests at the time, or the request was canceled), or `invalid_request` or `unsupported_protocol` (it could not read the request).

      - `decided_by: "none" or "service" or "user" or null`

        For `permission_response`: who answered. `user` (sent from the session owner's signed-in Claude app, which does not show that a person was present), `service` (Anthropic decided) or `none` (nobody answered). Null when not known.

        - `"none"`

        - `"service"`

        - `"user"`

      - `decision: "allow" or "deny" or null`

        For `permission_response`: `allow` or `deny`, or null when the server cannot tell what the answer decided. For `remote_tool_call`: `allow` when the request was sent as allowed, `deny` when the session reported that the call was declined, and otherwise null. Null on other events.

        - `"allow"`

        - `"deny"`

      - `host: string or null`

        For `remote_tool_call` and `remote_tool_result`: the name of the computer that the call was for, as the session reported it, or `unknown` on a `remote_tool_result` whose request named none.

      - `input_sha256: string or null`

        For `remote_tool_call`: a SHA-256 hash of the arguments sent with the request, in hexadecimal. Equal arguments have equal hashes. A request to say what became of a call may not have that call's arguments.

      - `reason: "error" or "expired" or "no_user_present" or 3 more or null`

        For `permission_response`: why the call was denied. `expired` (nobody answered in time), `no_user_present` (nobody was there to ask), `error` (the request could not be shown or answered), `policy` (a rule or setting refused the call), `stopped` (the turn was stopped) or `other`. Null on an allow, and when not known.

        - `"error"`

        - `"expired"`

        - `"no_user_present"`

        - `"other"`

        - `"policy"`

        - `"stopped"`

      - `replay: boolean or null`

        True on a copy of an earlier event. Null otherwise, or when not known.

      - `request_id: string or null`

        Identifier shared by a request and its answers. Null when not known or withheld.

      - `scope: "always" or "once" or "other" or 2 more or null`

        For `permission_response`: how far an allow reaches. `once` (this call), `session` (later calls of the tool in this session), `site` (later calls for one website), `always` (the user's other sessions too) or `other` (more than this call, in another way). Null on a deny, and when not known.

        - `"always"`

        - `"once"`

        - `"other"`

        - `"session"`

        - `"site"`

      - `subtype: string`

        `permission_request` (a request for permission to call a tool), `permission_response` (an answer to one), `remote_tool_call` (the server sent the user's computer a request to make a tool call, to decline it, or to say what became of it) or `remote_tool_result` (the server refused such a request). A call can have several of the last two, and none shows whether the computer ran it. A block with another value can have further fields. Keep it rather than treating it as an error.

      - `tool_name: string or null`

        Name of the tool the event concerns. On a `remote_tool_call`, it is the name on the computer, which can differ from the `tool_use` block's `name`. Null when not known or withheld.

      - `tool_use_id: string or null`

        ID of the `tool_use` block this event concerns, e.g. 'toolu_01AbC...'. That block may not be returned. Null when not known or withheld.

      - `truncated: boolean`

        Always false. Every content block has this field.

        default: false

  - `content_unavailable: boolean`

    True when the stored content could not be returned — it could not be decrypted, or it exceeded the server's per-event size bound. `content` is empty in that case; this distinguishes 'no content' from 'content withheld'. Also true on an entry that is not a message and stands in for stored records this endpoint does not return, and, on a session that is returned as the messages of the user's chat, on a message whose text is withheld and on an entry that stands for withheld tool calls.

    default: false

  - `created_at: string`

    When the message was recorded (RFC 3339, UTC)

    format: date-time

  - `delivery: PollEvent or SessionNotice or QueuedNotification or Unknown or null`

    Set on a message the session received outside its own turns, except as noted below; null on every other entry. This is the attribution for a delivered message: key on these fields, not on the message's first text line, which is written for people reading the transcript. An entry that holds several events has one text block per event; `delivery` describes the first event that names a sender. A delivered message whose content is withheld for size keeps its `delivery`. If its content could not be read, a `poll_event` has `delivery` null; other types carry only `type`, with every other field null, or, if stored before 2026-08-17 UTC, may have `delivery` null. Every value was recorded by the server when it delivered the message, never taken from the message text. More types may be added; treat a `type` you do not recognize as `unknown`.

    - `PollEvent object`

      An event delivered to the session, with or without a Poll tool call: another
      person's Slack message, another bot's post, a wake-up, or an event from a
      source the session subscribed to.

      - `type: "poll_event"`

        default: poll_event

      - `authority: "human_other" or "human_principal" or "peer_agent" or "world_event" or null`

        How the session treats the event, as the server classed it. It does not say who sent the event: a Claude session's Slack post is `world_event`. The values are `human_principal` (a person the server trusts to direct the session on its user's behalf), `human_other` (a person not treated as directing the session for this event), `peer_agent` (treated as another agent) and `world_event` (treated as something the session observed rather than was sent). Null when the server recorded none, or a class this version of the API does not list.

        - `"human_other"`

        - `"human_principal"`

        - `"peer_agent"`

        - `"world_event"`

      - `event_kind: string or null`

        What kind of event was delivered, for example `slack_message`.

      - `sender: SlackUser or SlackBot or SubscribedSource or 2 more or null`

        Who sent the event. Null when the server recorded no single sender: for example a wake-up, reactions from several people, or some bot posts.

        - `SlackUser object`

          A Slack user account: usually a person, though an app's bot user has one too.
          On an edit or deletion, it is the message's author.

          - `type: "slack_user"`

            default: slack_user

          - `user_id: string`

            The account's Slack user ID.

        - `SlackBot object`

          A bot on Slack.

          - `type: "slack_bot"`

            default: slack_bot

          - `bot_id: string`

            Its Slack ID.

        - `SubscribedSource object`

          A source the session subscribed to.

          - `type: "subscribed_source"`

            default: subscribed_source

          - `name: string`

            The source's name.

        - `Server object`

          The server itself sent the event.

          - `type: "server"`

            default: server

        - `Unknown object`

          A sender this version of the API does not describe yet.

          - `type: "unknown"`

            default: unknown

      - `sent_at: string or null`

        When the event was sent (RFC 3339, as the server recorded it): when the Slack message was posted, or when an event from a subscribed source was delivered. Null when the server recorded no time.

    - `SessionNotice object`

      A notice from another remote session or from the server.

      - `type: "session_notice"`

        default: session_notice

      - `notice_class: string or null`

        What kind of notice it is, for example `session_message`.

      - `sender_session_id: string or null`

        The sending remote session's identifier, prefixed `cse_`. Null when the server recorded no sender or the recorded sender is not a session identifier.

    - `QueuedNotification object`

      A notification placed in the session's notification queue, such as a
      pull-request comment, whether or not the session has read it.

      - `type: "queued_notification"`

        default: queued_notification

      - `origin: string or null`

        Where the notification came from, for example `github_webhook`.

      - `queued_at: string or null`

        When the notification was queued (RFC 3339, as the server recorded it). Null when the server recorded no time.

    - `Unknown object`

      A message delivered in a way this version of the API does not describe yet.

      - `type: "unknown"`

        default: unknown

  - `role: "assistant" or "control" or "user"`

    Entry role: `user`, `assistant`, or `control` for a control event, such as a permission request, an answer to one, or a request about a tool call on the user's own computer. A `control` entry can hold other blocks too.

    - `"assistant"`

    - `"control"`

    - `"user"`

  - `sent_by_user_id: string or null`

    Identifier of the human account that sent this turn on an agent-owned session. Often null on user-owned sessions, and null there does not mean that the session's `user` sent the turn. Can also be null on an agent-owned session, where several people may take part, when the turn cannot be attributed to one human account (for example, no sender was recorded). On an entry for a permission request or answer, set only where `decided_by` is `user`.

- `next_page: string or null`

  Opaque page token; pass as `page` to retrieve the next page. Null when no rows exist after this page. Treat this value as opaque; do not parse or store it long-term, as the format may change without notice.

- `session: object`

  Session metadata. `started_by_user`, `user.email_address`, `claude_project_id`, and `slack` are always null on this endpoint.

  - `id: string`

    Remote session identifier

  - `agent_id: string or null`

    Identifier of the automated agent that owns the session. Null for user-owned sessions. At most one of `user` and `agent_id` is set.

  - `claude_project_id: string or null`

    ID of the project the session is bound to, as the projects endpoints return it. Null when the session has no project binding.

  - `created_at: string`

    When the session was created (RFC 3339, UTC)

    format: date-time

  - `organization_uuid: string`

    UUID of the organization the session belongs to

  - `product_surface: string or null`

    The Claude product the session was created from. Currently `cowork_remote`, for Cowork sessions started on claude.ai web or mobile, `claude_tag`, for Claude Tag sessions started in Slack, `claude_in_slack_legacy`, for sessions of the earlier Claude in Slack app, and `claude_projects`, for the sessions of a project whose `is_coordinated` is true. More values will appear as other surfaces launch, so treat any unrecognized value as an unclassified surface rather than an error. Null for sessions created before this field was recorded, for surfaces that do not stamp it, and for unrecognized tag values.

  - `scheduled_task_id: string or null`

    ID of the scheduled task whose run started the session, prefixed `trig_`. The task may no longer exist. Null when no task is recorded, even if a task started or ran in the session.

  - `scheduled_task_trigger: "api" or "github_event" or "on_demand" or "scheduled" or null`

    What started the scheduled task's run that created the session: its schedule (`scheduled`), a GitHub event (`github_event`), a call to the task's endpoint (`api`) or a request to run it now (`on_demand`). More values may be added. Set only on sessions returned as the user's chat. Null when not known, and always on the list endpoint.

    - `"api"`

    - `"github_event"`

    - `"on_demand"`

    - `"scheduled"`

  - `slack: object or null`

    A Claude Tag session's Slack conversation: the thread, channel or direct message that the session serves now, or null while that is a thread with no first message yet; otherwise the most recent thread that it served; otherwise the whole channel that it was created for. A whole direct message is not named once its session stops serving it. Null for a session whose `product_surface` is not `claude_tag`, for every session while the list is not narrowed to the products that it serves, and where no conversation is recorded, so null does not show that the session served none. It can change, or become null, while the session exists, and that alone does not move `updated_at`. Always null on the messages endpoint.

    - `channel_id: string`

      Slack's identifier of the channel, e.g. `C0456EFGH`, or of the direct message, e.g. `D0789JKLM`.

    - `thread_id: string or null`

      Slack's identifier of the thread: the `ts` of its first message, e.g. `1700000000.000100`, which Slack and the Activity Feed name `thread_ts`. It is unique only within `channel_id`. Null when the conversation is a whole channel or direct message.

    - `workspace_id: string or null`

      Slack's identifier of the workspace, e.g. `T0123ABCD`, or of the Slack Enterprise Grid, e.g. `E0123ABCD`, where the conversation is recorded under the Grid and not one of its workspaces. Some older workspace identifiers also begin with `E`. Null when neither is recorded.

  - `started_by_user: object or null`

    The user who initiated an agent-owned session (for example, by mentioning Claude in Slack or via a scheduled trigger). Null for user-owned sessions — where the session's `user` started it — and for agent sessions with no human initiator. For initiators no longer a member of an organization the key may read, the object is populated with `email_address` null.

    - `id: string`

      User identifier

    - `email_address: string or null`

      User's email address. Null when the user is no longer a member of an organization the key may read — `id` remains set so attribution is preserved. The messages endpoint does not resolve email addresses; this field is always null there.

  - `status: string`

    Session lifecycle state. One of `active`, `paused`, `archived`, or `failed` — the lifecycle states the owning product surface exposes — plus `pending`, a brief transient state that resolves before any transcript content exists. The list endpoint includes `pending`; the messages endpoint returns 404 for it. Deleted sessions are not returned on either endpoint. Treat unrecognized values as an unknown state rather than an error.

  - `tags: map[string]`

    The tags set on the session itself, as each tag key's text mapped to its value's text. Empty when the session has no tags, while it is in a project, or when its tags aren't served. It can also be empty for a session stored under a customer-managed key, or if the organization's data is kept for a limited time, so empty doesn't always mean that the session has no tags.

  - `updated_at: string`

    When the session was last modified (RFC 3339, UTC)

    format: date-time

  - `user: object or null`

    The user who owns the session. Null for sessions owned by an automated agent rather than a user. At most one of `user` and `agent_id` is set. For users no longer a member of an organization the key may read, the object is populated with `email_address` null.

    - `id: string`

      User identifier

    - `email_address: string or null`

      User's email address. Null when the user is no longer a member of an organization the key may read — `id` remains set so attribution is preserved. The messages endpoint does not resolve email addresses; this field is always null there.

#### Example

```bash
curl https://api.anthropic.com/v1/compliance/apps/sessions/remote/$CLAUDE_REMOTE_SESSION_ID/messages \
    -H 'anthropic-version: 2026-10-21' \
    -H "Authorization: Bearer $ANTHROPIC_COMPLIANCE_API_KEY"
```

##### Response (200)

```json
{
  "data": [
    {
      "id": "id",
      "content": [
        {
          "added_as_context": true,
          "text": "text",
          "truncated": true,
          "type": "text"
        }
      ],
      "content_unavailable": true,
      "created_at": "2019-12-27T18:11:19.117Z",
      "delivery": {
        "authority": "human_other",
        "event_kind": "event_kind",
        "sender": {
          "type": "slack_user",
          "user_id": "user_id"
        },
        "sent_at": "sent_at",
        "type": "poll_event"
      },
      "role": "assistant",
      "sent_by_user_id": "sent_by_user_id"
    }
  ],
  "next_page": "next_page",
  "session": {
    "id": "id",
    "agent_id": "agent_id",
    "claude_project_id": "claude_project_id",
    "created_at": "2019-12-27T18:11:19.117Z",
    "organization_uuid": "organization_uuid",
    "product_surface": "product_surface",
    "scheduled_task_id": "scheduled_task_id",
    "scheduled_task_trigger": "api",
    "slack": {
      "channel_id": "channel_id",
      "thread_id": "thread_id",
      "workspace_id": "workspace_id"
    },
    "started_by_user": {
      "id": "id",
      "email_address": "email_address"
    },
    "status": "status",
    "tags": {
      "foo": "string"
    },
    "updated_at": "2019-12-27T18:11:19.117Z",
    "user": {
      "id": "id",
      "email_address": "email_address"
    }
  }
}
```