---
title: Retrieve a local session
url: https://platform.claude.com/docs/en/api/compliance/apps/sessions/local/retrieve
---

# Retrieve a local session

**GET** `/v1/compliance/apps/sessions/local/{local_session_id}`

Retrieve one local session.

The response is the same session object the list endpoint returns,
with `user.email_address` resolved the same way. Retention is
enforced when the response is served: a session whose every
inference call has aged out returns 404.

## Path parameters

- `local_session_id: string`

## Headers

- `"anthropic-version": string`

  The version of the Claude API to use. Send an available version on every request. A request that sends any other value, including an empty one, returns a 400 error. This endpoint treats a request that omits this header as version `2023-06-01`; some other Compliance API endpoints return a 400 error instead.

  See [API versions](https://platform.claude.com/docs/en/api/versioning?sdk=http) for the available versions.

- `"x-api-key": optional string`

## Returns

- `type: "compliance_local_session"`

  default: compliance_local_session

- `id: string`

  Local session identifier, prefixed `clls_`. Unique within the parent organization. Treat as an opaque string; the format may change without notice.

- `created_at: string`

  Timestamp of the session's first retained inference call (RFC 3339, UTC). When a session's activity spans the child organization's retention boundary, calls older than the boundary are no longer reflected, so this value is the timestamp of the earliest retained call: always strictly after the boundary, never the boundary itself.

  format: date-time

- `organization_uuid: string`

  UUID of the child organization the session belongs to

- `product_surface: string or null`

  The product the session ran in: `cowork` (Cowork in Claude Desktop on the user's machine); `claude_code` (Claude Code); `claude_science` (Claude Science); `claude_in_chrome` (the Claude in Chrome browser extension's built-in chat); `office_agents/excel`, `office_agents/powerpoint`, `office_agents/word` or `office_agents/outlook` (Claude for Microsoft 365, by app); `office_agents/google_docs`, `office_agents/google_sheets` or `office_agents/google_slides` (the Claude add-ins for Google Docs, Google Sheets, and Google Slides, by app); or `office_agents` alone (Claude for Microsoft 365 or one of the Google add-ins, app not identified). New values appear as coverage expands; treat unrecognized values as opaque. `null` when the surface was not recorded.

- `tags: map[string]`

  The tags that the session's latest retained inference call was sent with, as each tag key's text mapped to its value's text. A tag change shows after the session's next call. Empty when that call had no tags, such as one made in a project, or when the organization's tags aren't served.

- `truncated: boolean`

  True when the session has more inference calls than the service can return for one session (100,000). The messages endpoint then returns only the session's earliest calls, up to that many, and ends before the session does; `updated_at` is a lower bound on the latest call and can differ between the list and retrieve endpoints. False for every session within that bound.

  default: false

- `updated_at: string`

  Timestamp of the session's last retained inference call (RFC 3339, UTC). Always at or after `created_at`. When a session's activity spans the child organization's retention boundary, calls older than the boundary are no longer reflected — but because retention removes only the oldest calls, this value (unlike `created_at`) is unaffected until the entire session has aged out. On the list endpoint this value is a lower bound: for a session still active at a page boundary or the upper end of a `created_at` window it can momentarily lag the session's true last activity. Retrieving the session, or its messages, always reflects the exact latest retained call.

  format: date-time

- `user: object`

  The authenticated user at the time of the session. Always set; `user.id` is always populated. `user.email_address` is null when the user's account has been deleted or the user is no longer a member of an organization the key may read.

  - `id: string`

    User identifier (tagged ID, prefixed `user_`). Always set, so attribution survives after the user's account is deleted or the user leaves the organizations the key may read.

  - `email_address: string or null`

    User's email address. Null when the user's account has been deleted or the user is no longer a member of an organization the key may read. The messages endpoint does not resolve email addresses; this field is always null there.

- `workspace_id: string or null`

  Workspace identifier (tagged ID, prefixed `wrkspc_`). Null for sessions not attributed to a workspace.

## Example

```bash
curl https://api.anthropic.com/v1/compliance/apps/sessions/local/$LOCAL_SESSION_ID \
    -H 'anthropic-version: 2026-10-21' \
    -H "Authorization: Bearer $ANTHROPIC_COMPLIANCE_API_KEY"
```

### Response (200)

```json
{
  "type": "compliance_local_session",
  "id": "clls_eyJ2IjoxLCJvIjoiOWEx…",
  "organization_uuid": "9a1e0000-0000-0000-0000-000000000000",
  "workspace_id": "wrkspc_01SvYKoWVRVHoEbwESNvzYdR",
  "user": {
    "id": "user_01GpKpLmNoPqRsTuVwXyZaBc",
    "email_address": "engineer@example.com"
  },
  "product_surface": "cowork",
  "created_at": "2026-07-09T14:02:11Z",
  "updated_at": "2026-07-09T15:47:33Z"
}
```