---
title: Retrieve local session messages
url: https://platform.claude.com/docs/en/api/compliance/apps/sessions/local/messages/list
---

# Retrieve local session messages

**GET** `/v1/compliance/apps/sessions/local/{local_session_id}/messages`

Read one local session's transcript, oldest-first by default.

Retention is enforced read-side: turns at or before the child
organization's retention boundary are never returned; a session
that straddles the boundary carries one leading
`content_unavailable` placeholder (`reason: "retention_elapsed"`)
in their place. The boundary is pinned on the walk's first page and
honored for 24 hours: a cursor older than that is rejected with an
explicit 400; restart the walk to read under the current boundary.

On a very large session, some pages are too large to read and return a
400; retrying does not help. If the request used `order=desc`, read the
session oldest first from its first page instead (omit `order` and
`page`, then follow `next_page`). Rarely, an oldest-first page returns
this 400 too; contact Anthropic support and quote the `request-id`
response header.

## Path parameters

- `local_session_id: string`

## Query parameters

- `limit: optional number`

  Maximum results (default: 100, max: 1000)

  default: 100, minimum: 1, maximum: 1000

- `order: optional "asc" or "desc"`

  Sort direction. `asc` (oldest-first, default) or `desc`. On very large sessions some pages are too large to read and return a 400, far more often with `desc`; read those sessions with `asc`, starting again from the first page.

  default: asc

  - `"asc"`

  - `"desc"`

- `page: optional string`

  Opaque pagination token from a previous response's `next_page` field. Pass this to retrieve the next page of results. Clients should treat this value as an opaque string and not attempt to parse or interpret its contents, as the format may change without notice.

- `tool_result_max_bytes: optional number`

  Truncate each text item inside a tool result to at most this many bytes (cut on a code-point boundary). Pass `-1` to request the server maximum (approximately 1 MiB); larger values are clamped to it. `0` is not a valid value.

  default: 10000, minimum: -1, maximum: 2147483647

- `tool_use_input_max_bytes: optional number`

  Truncate each tool-use input to at most this many bytes (cut on a code-point boundary so the result is valid UTF-8). Pass `-1` to request the server maximum (approximately 1 MiB); larger values are clamped to it. `0` is not a valid value.

  default: 10000, minimum: -1, maximum: 2147483647

## Headers

- `"anthropic-version": string`

  The version of the Claude API to use. Send an available version on every request. A request that sends any other value, including an empty one, returns a 400 error. This endpoint treats a request that omits this header as version `2023-06-01`; some other Compliance API endpoints return a 400 error instead.

  See [API versions](https://platform.claude.com/docs/en/api/versioning?sdk=http) for the available versions.

- `"x-api-key": optional string`

## Returns

- `data: array of object`

  Transcript turns for this page, in call order: oldest call first by default, newest call first with `order=desc`. The messages of one call carry the call's timestamp and follow each other in transcript order; a page boundary can fall between them.

  - `type: "compliance_local_session_message"`

    default: compliance_local_session_message

  - `id: string`

    Message identifier, prefixed `clsm_`. Stable for as long as the message's turn is retained: identifiers of retained turns do not change as older turns age out of the organization's retention period. The `retention_elapsed` placeholder's identifier is distinct from every retained turn's and changes only when further turns age out.

  - `content: array of Text or ToolUse or ToolResult`

    Content blocks within the message, discriminated on `type` (`text` / `tool_use` / `tool_result`: the same discriminator values as the claude.ai chat-messages endpoint; the tool variants omit `integration_name` and `mcp_server_url`, and `text` carries `truncated`). Extended-thinking content is never included. The request's `system` field is never included; a presence-only marker message is emitted when it was set. The request's `tools[]` definitions are never included as transcript messages. Project-level instructions (such as CLAUDE.md files) appear in the message stream as a user-role context block and are included. Empty when `provenance.type` is `content_unavailable`.

    - `Text object`

      Text content block.

      - `type: "text"`

        default: text

      - `text: string`

        Text content from the user or the assistant

      - `truncated: boolean`

        True when `text` was shortened by the server's fixed per-string bound (approximately 1 MiB), or when ancillary content the block carried (such as citations) was omitted, or when this block stands in for a non-text block whose content is not shown, or when it is an explanatory marker the server inserted (its text enclosed in square brackets, e.g. prefacing client-asserted history). There is no request parameter that raises the per-string bound.

        default: false

    - `ToolUse object`

      Tool invocation requested by the assistant.

      - `type: "tool_use"`

        default: tool_use

      - `id: string or null`

        Tool-use ID, e.g. 'toolu_01AbC...'

      - `input: string`

        Arguments passed to the tool, as a JSON-encoded string. May be shortened (see the `truncated` field); a truncated value is cut mid-document and is not valid JSON.

      - `name: string`

        Name of the tool invoked

      - `truncated: boolean`

        True when `input` was shortened. Pass `tool_use_input_max_bytes=-1` to request the server maximum.

        default: false

    - `ToolResult object`

      Result returned by a tool invocation.

      - `type: "tool_result"`

        default: tool_result

      - `content: array of object`

        Text content returned by the tool. Non-text item types are omitted and signalled via `truncated` with an in-band item-count marker.

        - `type: "text"`

          default: text

        - `text: string`

          Text returned by the tool

      - `is_error: boolean`

        True when the tool reported an error

      - `name: string`

        Name of the tool that produced this result

      - `tool_use_id: string or null`

        ID of the tool_use block this result responds to

      - `truncated: boolean`

        True when one or more text items in `content` were shortened or non-text items were omitted. Pass `tool_result_max_bytes=-1` to request the server maximum.

        default: false

  - `created_at: string`

    When the message was recorded (RFC 3339, UTC)

    format: date-time

  - `model: string or null`

    The model that served this assistant turn, as reported in the `model` field of the underlying Messages API response. Null on user messages and on any assistant message whose `provenance` is set: client-asserted history and synthetic markers were not produced by a model during this session, and for unavailable content the serving model is not known.

  - `provenance: ContentUnavailable or ClientAsserted or SyntheticMarker or null`

    Where this turn's content came from, discriminated on `type`. Null (the common case) means verified content: on an assistant message, content Claude produced during this session; on a user message, content the client sent in a user turn, not necessarily written by a person. `content_unavailable`: the turn's content cannot be returned and `content` is empty; `reason` says why. `client_asserted`: assistant content the client supplied as conversation history; `content` shows what the model received but its authorship is not verified; never on user-role messages. `synthetic_marker`: a transcript marker the endpoint generated rather than content either party sent during the session. Both `client_asserted` and `synthetic_marker` can result from normal request or client processing, not only client modification. Callers should tolerate unrecognized `type` values.

    - `ContentUnavailable object`

      The turn's content cannot be returned; `content` is empty.

      - `type: "content_unavailable"`

        default: content_unavailable

      - `reason: string`

        Why this turn's content cannot be returned, e.g. `not_captured` (the content was not captured for compliance retrieval), `client_aborted` (the client closed the connection or cancelled the request before the response completed, so the response was not captured for this turn; any partial output already streamed to the client is not included; assistant-role turns only), `cmek_key_revoked` (the content is encrypted under the organization's customer-managed key and that key is unavailable), `retention_elapsed` (the content lies past the organization's retention boundary; on the placeholder standing in for every pre-boundary turn), `oversize` (the message exceeds the server's per-message size bound even after per-block truncation), or `not_yet_available` (the turn was recorded less than about four hours ago and storage did not return its content, for example because it has not arrived yet). Callers should tolerate unrecognized values. The content of a `not_yet_available` turn is not guaranteed to arrive: a later read may return its content or a different reason, and a turn still missing after about four hours reads `not_captured`. To check again, read the session again from its first page; a page cursor you already hold may not return this turn again. When the content arrives, its messages can have different `id`s from this placeholder. `not_captured` is not proof that no record was stored: content that the storage layer's access policies withhold also reads `not_captured`, or `not_yet_available` while the turn is recent.

    - `ClientAsserted object`

      Assistant content the client supplied as conversation history
      rather than produced by Claude during this session. `content` shows
      what the model received but its authorship is not verified; this can
      result from normal request or client processing, not only client
      modification. Never on user-role messages.

      - `type: "client_asserted"`

        default: client_asserted

    - `SyntheticMarker object`

      A transcript marker generated by the endpoint rather than sent by
      either party during the session. Marker messages indicate that the
      prompt history diverged from what was captured, that the request's
      `system` field was present but is not shown, or that earlier turns
      that a request re-sent as history were withheld because they cannot
      be dated against the child organization's data-retention period
      (only for organizations with a finite retention period; the request's
      new user input after its last assistant turn is not affected). The
      marker's text names the cause. Markers that report a mismatch with
      captured history can result from normal request or client processing,
      not only client modification.

      - `type: "synthetic_marker"`

        default: synthetic_marker

  - `role: "assistant" or "user"`

    Message role (`user` or `assistant`)

    - `"assistant"`

    - `"user"`

- `next_page: string or null`

  Opaque pagination cursor (prefixed `page_`) for the next page. Null when there is no further page. Treat as an opaque string; the format may change without notice.

- `session: object`

  The local session the messages belong to. `user.email_address` is always null on this endpoint; the messages endpoint does not resolve email addresses.

  - `type: "compliance_local_session"`

    default: compliance_local_session

  - `id: string`

    Local session identifier, prefixed `clls_`. Unique within the parent organization. Treat as an opaque string; the format may change without notice.

  - `created_at: string`

    Timestamp of the session's first retained inference call (RFC 3339, UTC). When a session's activity spans the child organization's retention boundary, calls older than the boundary are no longer reflected, so this value is the timestamp of the earliest retained call: always strictly after the boundary, never the boundary itself.

    format: date-time

  - `organization_uuid: string`

    UUID of the child organization the session belongs to

  - `product_surface: string or null`

    The product the session ran in: `cowork` (Cowork in Claude Desktop on the user's machine); `claude_code` (Claude Code); `claude_science` (Claude Science); `claude_in_chrome` (the Claude in Chrome browser extension's built-in chat); `office_agents/excel`, `office_agents/powerpoint`, `office_agents/word` or `office_agents/outlook` (Claude for Microsoft 365, by app); `office_agents/google_docs`, `office_agents/google_sheets` or `office_agents/google_slides` (the Claude add-ins for Google Docs, Google Sheets, and Google Slides, by app); or `office_agents` alone (Claude for Microsoft 365 or one of the Google add-ins, app not identified). New values appear as coverage expands; treat unrecognized values as opaque. `null` when the surface was not recorded.

  - `tags: map[string]`

    The tags that the session's latest retained inference call was sent with, as each tag key's text mapped to its value's text. A tag change shows after the session's next call. Empty when that call had no tags, such as one made in a project, or when the organization's tags aren't served.

  - `truncated: boolean`

    True when the session has more inference calls than the service can return for one session (100,000). The messages endpoint then returns only the session's earliest calls, up to that many, and ends before the session does; `updated_at` is a lower bound on the latest call and can differ between the list and retrieve endpoints. False for every session within that bound.

    default: false

  - `updated_at: string`

    Timestamp of the session's last retained inference call (RFC 3339, UTC). Always at or after `created_at`. When a session's activity spans the child organization's retention boundary, calls older than the boundary are no longer reflected — but because retention removes only the oldest calls, this value (unlike `created_at`) is unaffected until the entire session has aged out. On the list endpoint this value is a lower bound: for a session still active at a page boundary or the upper end of a `created_at` window it can momentarily lag the session's true last activity. Retrieving the session, or its messages, always reflects the exact latest retained call.

    format: date-time

  - `user: object`

    The authenticated user at the time of the session. Always set; `user.id` is always populated. `user.email_address` is null when the user's account has been deleted or the user is no longer a member of an organization the key may read.

    - `id: string`

      User identifier (tagged ID, prefixed `user_`). Always set, so attribution survives after the user's account is deleted or the user leaves the organizations the key may read.

    - `email_address: string or null`

      User's email address. Null when the user's account has been deleted or the user is no longer a member of an organization the key may read. The messages endpoint does not resolve email addresses; this field is always null there.

  - `workspace_id: string or null`

    Workspace identifier (tagged ID, prefixed `wrkspc_`). Null for sessions not attributed to a workspace.

## Example

```bash
curl https://api.anthropic.com/v1/compliance/apps/sessions/local/$LOCAL_SESSION_ID/messages \
    -H 'anthropic-version: 2026-10-21' \
    -H "Authorization: Bearer $ANTHROPIC_COMPLIANCE_API_KEY"
```

### Response (200)

```json
{
  "data": [
    {
      "id": "clsm_eyJ2IjoxLCJsIjoi…",
      "content": [
        {
          "text": "text",
          "truncated": true,
          "type": "text"
        }
      ],
      "created_at": "2025-03-12T18:22:41.123456Z",
      "model": "claude-opus-5",
      "provenance": null,
      "role": "assistant",
      "type": "compliance_local_session_message"
    }
  ],
  "next_page": "page_eyJ2IjoxLCJmIjoibSIs…",
  "session": {
    "id": "clls_eyJ2IjoxLCJvIjoiOWEx…",
    "created_at": "2025-03-12T18:22:41.123456Z",
    "organization_uuid": "a1b2c3d4-e5f6-4789-a012-3456789abcde",
    "product_surface": "cowork",
    "tags": {
      "foo": "string"
    },
    "truncated": true,
    "type": "compliance_local_session",
    "updated_at": "2025-03-12T18:22:41.123456Z",
    "user": {
      "id": "user_01WxYzAbCdEfGhJkMnPqRsTu",
      "email_address": "jane.doe@example.com"
    },
    "workspace_id": "wrkspc_01SvYKoWVRVHoEbwESNvzYdR"
  }
}
```