---
title: Retrieve remote session messages
url: https://platform.claude.com/docs/en/api/compliance/apps/sessions/remote/messages/list
---

# Retrieve remote session messages

**GET** `/v1/compliance/apps/sessions/remote/{claude_remote_session_id}/messages`

Retrieve one remote session's transcript: user prompts, assistant
responses, and tool calls and results. Thinking blocks and images are
not included. Some notes for the assistant that Claude's apps add to a user's
message, without showing them to the user, are withheld: such a `text` block
is returned empty with `added_as_context: true`. Other added text is returned
in full.

For some products, a session is returned as the messages of the user's chat
instead. Message text that the product did not show the user is left out. See
`truncated` and `content_unavailable`. An entry can also stand for input
outside the chat, such as a task or a reaction. Of a voice call, only what was
saved to the chat is returned. Such a session can gain messages without its
`updated_at` changing, so read it again periodically.

Such a session can also hold the assistant's tool calls, whether or not the
user saw them. A call is an `assistant` entry with `tool_use` blocks, and has
the arguments that the assistant asked for, before any change by the user. Its
result is a `user` entry with `tool_result` blocks and `sent_by_user_id` null,
and can include sensitive data and other people's messages. A block whose
arguments or result are withheld has `truncated` true, and an `assistant`
entry with `content_unavailable` true can stand for withheld calls. Entries
with `role` `control` hold permission requests and answers. Calls and
approvals can be incomplete, and neither an `allow` nor a result proves that a
call ran.

Messages are returned oldest first by default; pass `order=desc` to
reverse. Pagination uses the same `page`/`next_page` scheme as the
list endpoint, with at most `limit` messages per page (default 100,
maximum 1000); keep paginating until `next_page` is null.
`tool_use_input_max_bytes` and `tool_result_max_bytes` cap how many
bytes of each tool-use input and each tool-result text item are
returned; a block shortened by either cap carries `truncated: true`.

The response embeds the session's metadata under `session` alongside
the paginated `data` array. On this endpoint `session.user.email_address`
and `session.started_by_user` are always null; read them from the list
endpoint instead.

Returns 404 while the session is still `pending`, for deleted sessions,
and for sessions outside the organizations the key may read. A
malformed session identifier returns 400.

Returns 403 with the `error_code` `organization_compliance_restricted` in
`error.details` when the session's organization, or the key's own
organization, has compliance settings that do not allow its remote
sessions to be read through the Compliance API. A retry does not help
until those settings change.

## Path parameters

- `claude_remote_session_id: string`

  The remote session identifier (`cse_...`) to retrieve

## Query parameters

- `limit: optional number`

  Maximum results (default: 100, max: 1000)

  default: 100, minimum: 1, maximum: 1000

- `order: optional "asc" or "desc"`

  Sort direction. `asc` (oldest-first) or `desc`.

  default: asc

  - `"asc"`

  - `"desc"`

- `page: optional string`

  Opaque pagination token from a previous response's `next_page` field. Pass this to retrieve the next page of results. Clients should treat this value as an opaque string and not attempt to parse or interpret its contents, as the format may change without notice.

- `tool_result_max_bytes: optional number`

  Truncate each text item inside a tool result to at most this many bytes (cut on a code-point boundary). Pass `-1` to request the server maximum. `0` is not a valid value.

  default: 10000, minimum: -1, maximum: 2147483647

- `tool_use_input_max_bytes: optional number`

  Truncate each tool-use input to at most this many bytes (cut on a code-point boundary so the result is valid UTF-8). Pass `-1` to request the server maximum. `0` is not a valid value.

  default: 10000, minimum: -1, maximum: 2147483647

## Headers

- `"anthropic-version": string`

  The version of the Claude API to use. Send an available version on every request. A request that sends any other value, including an empty one, returns a 400 error. This endpoint treats a request that omits this header as version `2023-06-01`; some other Compliance API endpoints return a 400 error instead.

  See [API versions](https://platform.claude.com/docs/en/api/versioning?sdk=http) for the available versions.

- `"x-api-key": optional string`

## Returns

- `data: array of object`

  Transcript turns for this page, ordered by transcript position. `created_at` is a commit timestamp and may tie or invert under concurrent writes; do not re-sort by it.

  - `id: string`

    Unique identifier for the message, e.g. `csev_abc123`

  - `content: array of Text or ToolUse or ToolResult or Control`

    Content blocks within the message

    - `Text object`

      Text content block.

      - `type: "text"`

        default: text

      - `added_as_context: boolean`

        True when the server recognized this text block, by its exact wording, as a note that a Claude app adds to a user's message for the assistant, and withheld it: `text` is then empty. The match is on the text alone, so it does not prove that an app wrote the block. False does not mean that the user typed the text: other added text, including some of the apps' notes, is exported in full. Always false on assistant messages.

        default: false

      - `text: string`

        Text content from the user or the assistant. Empty when the text is withheld: see `added_as_context`.

      - `truncated: boolean`

        True when `text` exceeded the server-defined maximum (approximately 1 MiB) and was shortened, or is Claude Code's placeholder for content too large to store. On a session that is returned as the messages of the user's chat, also true when part of the message is left out: for example its files, the words before an edit, or wording that an app added for the assistant. In such a `user` message, a paragraph that is exactly `[…]` can stand for words left out. Not every omission has one, and a user can type one, so read this field, not the mark. False does not show that the text is all that the assistant received.

        default: false

    - `ToolUse object`

      Tool invocation requested by the assistant.

      - `type: "tool_use"`

        default: tool_use

      - `id: string or null`

        Tool-use ID, e.g. 'toolu_01AbC...'

      - `input: string`

        Arguments passed to the tool, as a JSON-encoded string. May be shortened — see the `truncated` field

      - `name: string`

        Name of the tool invoked

      - `truncated: boolean`

        True when `input` was shortened. Pass `tool_use_input_max_bytes=-1` to request full content, subject to the server-side maximum. Also true when the arguments are withheld, whatever limit the request sets.

        default: false

    - `ToolResult object`

      Result returned by a tool invocation.

      - `type: "tool_result"`

        default: tool_result

      - `content: array of object`

        Text content returned by the tool. Non-text item types are omitted.

        - `type: "text"`

          default: text

        - `text: string`

          Text returned by the tool

      - `is_error: boolean`

        True when the tool reported an error

      - `name: string`

        Name of the tool that produced this result

      - `tool_use_id: string or null`

        ID of the tool_use block this result responds to

      - `truncated: boolean`

        True when one or more text items in `content` were shortened, or `content` is Claude Code's placeholder for content too large to store. Pass `tool_result_max_bytes=-1` to request the full content of shortened items, subject to the server-side maximum. Also true when the result is withheld, whatever limit the request sets.

        default: false

    - `Control object`

      A control event in a remote session, such as a permission request for a tool
      call, an answer to one, or a request about a tool call on the user's own computer.
      Carries identifiers and decisions only, not the tool's input or output. More
      values may be added to `subtype`, `decided_by`, `scope`, `reason`,
      `approval_basis`, `caller_permission_mode` and `code`.

      - `type: "control"`

        default: control

      - `approval_basis: string or null`

        For `remote_tool_call`: how the request was allowed. `attested` (the server matched the call to an approval from the user's Claude app), `carried` (it was sent as allowed on another basis, which does not show whether a person approved the call) or `ask` (it was not sent as allowed, which includes a request to decline a call or to say what became of it). Null when the server sent the request as the session wrote it; `decision` and `caller_permission_mode` are then null too.

      - `caller_permission_mode: string or null`

        For `remote_tool_call`: the permission mode that the server sent with the request, e.g. `default`, `plan` or `acceptEdits`. It can differ from the session's own. A session that bypasses permissions shows `auto` or a stricter mode.

      - `code: string or null`

        For `remote_tool_result`: why the server refused the request. `no_approval` (it found no approval that matches), `policy_refused` (a policy, setting or limit does not allow it), `trusted_device_required` (it did not confirm that the session is on a trusted device), `unbound` (it did not confirm that the session has a linked computer), `tool_host_no_live_grant`, `bind_surface` or `not_served` (it could not send the request by this route, and the session can have another), `serving_disabled` (it was not sending requests at the time, or the request was canceled), or `invalid_request` or `unsupported_protocol` (it could not read the request).

      - `decided_by: "none" or "service" or "user" or null`

        For `permission_response`: who answered. `user` (sent from the session owner's signed-in Claude app, which does not show that a person was present), `service` (Anthropic decided) or `none` (nobody answered). Null when not known.

        - `"none"`

        - `"service"`

        - `"user"`

      - `decision: "allow" or "deny" or null`

        For `permission_response`: `allow` or `deny`, or null when the server cannot tell what the answer decided. For `remote_tool_call`: `allow` when the request was sent as allowed, `deny` when the session reported that the call was declined, and otherwise null. Null on other events.

        - `"allow"`

        - `"deny"`

      - `host: string or null`

        For `remote_tool_call` and `remote_tool_result`: the name of the computer that the call was for, as the session reported it, or `unknown` on a `remote_tool_result` whose request named none.

      - `input_sha256: string or null`

        For `remote_tool_call`: a SHA-256 hash of the arguments sent with the request, in hexadecimal. Equal arguments have equal hashes. A request to say what became of a call may not have that call's arguments.

      - `reason: "error" or "expired" or "no_user_present" or 3 more or null`

        For `permission_response`: why the call was denied. `expired` (nobody answered in time), `no_user_present` (nobody was there to ask), `error` (the request could not be shown or answered), `policy` (a rule or setting refused the call), `stopped` (the turn was stopped) or `other`. Null on an allow, and when not known.

        - `"error"`

        - `"expired"`

        - `"no_user_present"`

        - `"other"`

        - `"policy"`

        - `"stopped"`

      - `replay: boolean or null`

        True on a copy of an earlier event. Null otherwise, or when not known.

      - `request_id: string or null`

        Identifier shared by a request and its answers. Null when not known or withheld.

      - `scope: "always" or "once" or "other" or 2 more or null`

        For `permission_response`: how far an allow reaches. `once` (this call), `session` (later calls of the tool in this session), `site` (later calls for one website), `always` (the user's other sessions too) or `other` (more than this call, in another way). Null on a deny, and when not known.

        - `"always"`

        - `"once"`

        - `"other"`

        - `"session"`

        - `"site"`

      - `subtype: string`

        `permission_request` (a request for permission to call a tool), `permission_response` (an answer to one), `remote_tool_call` (the server sent the user's computer a request to make a tool call, to decline it, or to say what became of it) or `remote_tool_result` (the server refused such a request). A call can have several of the last two, and none shows whether the computer ran it. A block with another value can have further fields. Keep it rather than treating it as an error.

      - `tool_name: string or null`

        Name of the tool the event concerns. On a `remote_tool_call`, it is the name on the computer, which can differ from the `tool_use` block's `name`. Null when not known or withheld.

      - `tool_use_id: string or null`

        ID of the `tool_use` block this event concerns, e.g. 'toolu_01AbC...'. That block may not be returned. Null when not known or withheld.

      - `truncated: boolean`

        Always false. Every content block has this field.

        default: false

  - `content_unavailable: boolean`

    True when the stored content could not be returned — it could not be decrypted, or it exceeded the server's per-event size bound. `content` is empty in that case; this distinguishes 'no content' from 'content withheld'. Also true on an entry that is not a message and stands in for stored records this endpoint does not return, and, on a session that is returned as the messages of the user's chat, on a message whose text is withheld and on an entry that stands for withheld tool calls.

    default: false

  - `created_at: string`

    When the message was recorded (RFC 3339, UTC)

    format: date-time

  - `delivery: PollEvent or SessionNotice or QueuedNotification or Unknown or null`

    Set on a message the session received outside its own turns, except as noted below; null on every other entry. This is the attribution for a delivered message: key on these fields, not on the message's first text line, which is written for people reading the transcript. An entry that holds several events has one text block per event; `delivery` describes the first event that names a sender. A delivered message whose content is withheld for size keeps its `delivery`. If its content could not be read, a `poll_event` has `delivery` null; other types carry only `type`, with every other field null, or, if stored before 2026-08-17 UTC, may have `delivery` null. Every value was recorded by the server when it delivered the message, never taken from the message text. More types may be added; treat a `type` you do not recognize as `unknown`.

    - `PollEvent object`

      An event delivered to the session, with or without a Poll tool call: another
      person's Slack message, another bot's post, a wake-up, or an event from a
      source the session subscribed to.

      - `type: "poll_event"`

        default: poll_event

      - `authority: "human_other" or "human_principal" or "peer_agent" or "world_event" or null`

        How the session treats the event, as the server classed it. It does not say who sent the event: a Claude session's Slack post is `world_event`. The values are `human_principal` (a person the server trusts to direct the session on its user's behalf), `human_other` (a person not treated as directing the session for this event), `peer_agent` (treated as another agent) and `world_event` (treated as something the session observed rather than was sent). Null when the server recorded none, or a class this version of the API does not list.

        - `"human_other"`

        - `"human_principal"`

        - `"peer_agent"`

        - `"world_event"`

      - `event_kind: string or null`

        What kind of event was delivered, for example `slack_message`.

      - `sender: SlackUser or SlackBot or SubscribedSource or 2 more or null`

        Who sent the event. Null when the server recorded no single sender: for example a wake-up, reactions from several people, or some bot posts.

        - `SlackUser object`

          A Slack user account: usually a person, though an app's bot user has one too.
          On an edit or deletion, it is the message's author.

          - `type: "slack_user"`

            default: slack_user

          - `user_id: string`

            The account's Slack user ID.

        - `SlackBot object`

          A bot on Slack.

          - `type: "slack_bot"`

            default: slack_bot

          - `bot_id: string`

            Its Slack ID.

        - `SubscribedSource object`

          A source the session subscribed to.

          - `type: "subscribed_source"`

            default: subscribed_source

          - `name: string`

            The source's name.

        - `Server object`

          The server itself sent the event.

          - `type: "server"`

            default: server

        - `Unknown object`

          A sender this version of the API does not describe yet.

          - `type: "unknown"`

            default: unknown

      - `sent_at: string or null`

        When the event was sent (RFC 3339, as the server recorded it): when the Slack message was posted, or when an event from a subscribed source was delivered. Null when the server recorded no time.

    - `SessionNotice object`

      A notice from another remote session or from the server.

      - `type: "session_notice"`

        default: session_notice

      - `notice_class: string or null`

        What kind of notice it is, for example `session_message`.

      - `sender_session_id: string or null`

        The sending remote session's identifier, prefixed `cse_`. Null when the server recorded no sender or the recorded sender is not a session identifier.

    - `QueuedNotification object`

      A notification placed in the session's notification queue, such as a
      pull-request comment, whether or not the session has read it.

      - `type: "queued_notification"`

        default: queued_notification

      - `origin: string or null`

        Where the notification came from, for example `github_webhook`.

      - `queued_at: string or null`

        When the notification was queued (RFC 3339, as the server recorded it). Null when the server recorded no time.

    - `Unknown object`

      A message delivered in a way this version of the API does not describe yet.

      - `type: "unknown"`

        default: unknown

  - `role: "assistant" or "control" or "user"`

    Entry role: `user`, `assistant`, or `control` for a control event, such as a permission request, an answer to one, or a request about a tool call on the user's own computer. A `control` entry can hold other blocks too.

    - `"assistant"`

    - `"control"`

    - `"user"`

  - `sent_by_user_id: string or null`

    Identifier of the human account that sent this turn on an agent-owned session. Often null on user-owned sessions, and null there does not mean that the session's `user` sent the turn. Can also be null on an agent-owned session, where several people may take part, when the turn cannot be attributed to one human account (for example, no sender was recorded). On an entry for a permission request or answer, set only where `decided_by` is `user`.

- `next_page: string or null`

  Opaque page token; pass as `page` to retrieve the next page. Null when no rows exist after this page. Treat this value as opaque; do not parse or store it long-term, as the format may change without notice.

- `session: object`

  Session metadata. `started_by_user`, `user.email_address`, `claude_project_id`, and `slack` are always null on this endpoint.

  - `id: string`

    Remote session identifier

  - `agent_id: string or null`

    Identifier of the automated agent that owns the session. Null for user-owned sessions. At most one of `user` and `agent_id` is set.

  - `claude_project_id: string or null`

    ID of the project the session is bound to, as the projects endpoints return it. Null when the session has no project binding.

  - `created_at: string`

    When the session was created (RFC 3339, UTC)

    format: date-time

  - `organization_uuid: string`

    UUID of the organization the session belongs to

  - `product_surface: string or null`

    The Claude product the session was created from. Currently `cowork_remote`, for Cowork sessions started on claude.ai web or mobile, `claude_tag`, for Claude Tag sessions started in Slack, `claude_in_slack_legacy`, for sessions of the earlier Claude in Slack app, and `claude_projects`, for the sessions of a project whose `is_coordinated` is true. More values will appear as other surfaces launch, so treat any unrecognized value as an unclassified surface rather than an error. Null for sessions created before this field was recorded, for surfaces that do not stamp it, and for unrecognized tag values.

  - `scheduled_task_id: string or null`

    ID of the scheduled task whose run started the session, prefixed `trig_`. The task may no longer exist. Null when no task is recorded, even if a task started or ran in the session.

  - `scheduled_task_trigger: "api" or "github_event" or "on_demand" or "scheduled" or null`

    What started the scheduled task's run that created the session: its schedule (`scheduled`), a GitHub event (`github_event`), a call to the task's endpoint (`api`) or a request to run it now (`on_demand`). More values may be added. Set only on sessions returned as the user's chat. Null when not known, and always on the list endpoint.

    - `"api"`

    - `"github_event"`

    - `"on_demand"`

    - `"scheduled"`

  - `slack: object or null`

    A Claude Tag session's Slack conversation: the thread, channel or direct message that the session serves now, or null while that is a thread with no first message yet; otherwise the most recent thread that it served; otherwise the whole channel that it was created for. A whole direct message is not named once its session stops serving it. Null for a session whose `product_surface` is not `claude_tag`, for every session while the list is not narrowed to the products that it serves, and where no conversation is recorded, so null does not show that the session served none. It can change, or become null, while the session exists, and that alone does not move `updated_at`. Always null on the messages endpoint.

    - `channel_id: string`

      Slack's identifier of the channel, e.g. `C0456EFGH`, or of the direct message, e.g. `D0789JKLM`.

    - `thread_id: string or null`

      Slack's identifier of the thread: the `ts` of its first message, e.g. `1700000000.000100`, which Slack and the Activity Feed name `thread_ts`. It is unique only within `channel_id`. Null when the conversation is a whole channel or direct message.

    - `workspace_id: string or null`

      Slack's identifier of the workspace, e.g. `T0123ABCD`, or of the Slack Enterprise Grid, e.g. `E0123ABCD`, where the conversation is recorded under the Grid and not one of its workspaces. Some older workspace identifiers also begin with `E`. Null when neither is recorded.

  - `started_by_user: object or null`

    The user who initiated an agent-owned session (for example, by mentioning Claude in Slack or via a scheduled trigger). Null for user-owned sessions — where the session's `user` started it — and for agent sessions with no human initiator. For initiators no longer a member of an organization the key may read, the object is populated with `email_address` null.

    - `id: string`

      User identifier

    - `email_address: string or null`

      User's email address. Null when the user is no longer a member of an organization the key may read — `id` remains set so attribution is preserved. The messages endpoint does not resolve email addresses; this field is always null there.

  - `status: string`

    Session lifecycle state. One of `active`, `paused`, `archived`, or `failed` — the lifecycle states the owning product surface exposes — plus `pending`, a brief transient state that resolves before any transcript content exists. The list endpoint includes `pending`; the messages endpoint returns 404 for it. Deleted sessions are not returned on either endpoint. Treat unrecognized values as an unknown state rather than an error.

  - `tags: map[string]`

    The tags set on the session itself, as each tag key's text mapped to its value's text. Empty when the session has no tags, while it is in a project, or when its tags aren't served. It can also be empty for a session stored under a customer-managed key, or if the organization's data is kept for a limited time, so empty doesn't always mean that the session has no tags.

  - `updated_at: string`

    When the session was last modified (RFC 3339, UTC)

    format: date-time

  - `user: object or null`

    The user who owns the session. Null for sessions owned by an automated agent rather than a user. At most one of `user` and `agent_id` is set. For users no longer a member of an organization the key may read, the object is populated with `email_address` null.

    - `id: string`

      User identifier

    - `email_address: string or null`

      User's email address. Null when the user is no longer a member of an organization the key may read — `id` remains set so attribution is preserved. The messages endpoint does not resolve email addresses; this field is always null there.

## Example

```bash
curl https://api.anthropic.com/v1/compliance/apps/sessions/remote/$CLAUDE_REMOTE_SESSION_ID/messages \
    -H 'anthropic-version: 2026-10-21' \
    -H "Authorization: Bearer $ANTHROPIC_COMPLIANCE_API_KEY"
```

### Response (200)

```json
{
  "data": [
    {
      "id": "id",
      "content": [
        {
          "added_as_context": true,
          "text": "text",
          "truncated": true,
          "type": "text"
        }
      ],
      "content_unavailable": true,
      "created_at": "2019-12-27T18:11:19.117Z",
      "delivery": {
        "authority": "human_other",
        "event_kind": "event_kind",
        "sender": {
          "type": "slack_user",
          "user_id": "user_id"
        },
        "sent_at": "sent_at",
        "type": "poll_event"
      },
      "role": "assistant",
      "sent_by_user_id": "sent_by_user_id"
    }
  ],
  "next_page": "next_page",
  "session": {
    "id": "id",
    "agent_id": "agent_id",
    "claude_project_id": "claude_project_id",
    "created_at": "2019-12-27T18:11:19.117Z",
    "organization_uuid": "organization_uuid",
    "product_surface": "product_surface",
    "scheduled_task_id": "scheduled_task_id",
    "scheduled_task_trigger": "api",
    "slack": {
      "channel_id": "channel_id",
      "thread_id": "thread_id",
      "workspace_id": "workspace_id"
    },
    "started_by_user": {
      "id": "id",
      "email_address": "email_address"
    },
    "status": "status",
    "tags": {
      "foo": "string"
    },
    "updated_at": "2019-12-27T18:11:19.117Z",
    "user": {
      "id": "id",
      "email_address": "email_address"
    }
  }
}
```