---
title: Roles
url: https://platform.claude.com/docs/en/api/compliance/organizations/roles
---

# Roles

## List Compliance Roles

**GET** `/v1/compliance/organizations/{org_uuid}/roles`

List Compliance Roles

### Path parameters

- `org_uuid: string`

  The organization UUID

### Query parameters

- `limit: optional number`

  Maximum results (default: 500, max: 1000)

  default: 500, minimum: 1, maximum: 1000

- `page: optional string`

  Opaque pagination token from a previous response's `next_page` field. Pass this to retrieve the next page of results. Clients should treat this value as an opaque string and not attempt to parse or interpret its contents, as the format may change without notice.

### Headers

- `"anthropic-version": string`

  The version of the Claude API to use. Send an available version on every request. A request that sends any other value, including an empty one, returns a 400 error. This endpoint treats a request that omits this header as version `2023-06-01`; some other Compliance API endpoints return a 400 error instead.

  See [API versions](https://platform.claude.com/docs/en/api/versioning?sdk=http) for the available versions.

- `"x-api-key": optional string`

### Returns

- `data: array of object`

  List of roles

  - `id: string`

    Role identifier (tagged ID)

  - `created_at: string or null`

    Role creation timestamp (RFC 3339)

    format: date-time

  - `description: string`

    Role description

  - `name: string`

    Role name

  - `updated_at: string or null`

    Role last-updated timestamp (RFC 3339)

    format: date-time

- `has_more: boolean`

  Whether more records exist beyond the current result set

- `next_page: string or null`

  Token to retrieve the next page. Use this as the 'page' parameter in your next request

### Example

```bash
curl https://api.anthropic.com/v1/compliance/organizations/$ORG_UUID/roles \
    -H 'anthropic-version: 2026-10-21' \
    -H "Authorization: Bearer $ANTHROPIC_COMPLIANCE_API_KEY"
```

#### Response (200)

```json
{
  "data": [
    {
      "id": "rbac_role_01SGBg3kEnZrdsVR2QmyJbvD",
      "created_at": "2025-03-12T18:22:41.123456Z",
      "description": "Full administrative access to organization settings and members",
      "name": "Organization Admin",
      "updated_at": "2025-03-14T09:05:17.456789Z"
    }
  ],
  "has_more": true,
  "next_page": "cGFnZV90b2tlbl9leGFtcGxlXzE3MzQ1Njc4OTA="
}
```

## Get Compliance Role

**GET** `/v1/compliance/organizations/{org_uuid}/roles/{role_id}`

Get Compliance Role

### Path parameters

- `org_uuid: string`

  The organization UUID

- `role_id: string`

  The role ID (tagged ID, e.g., rbac_role_abc123)

### Headers

- `"anthropic-version": string`

  The version of the Claude API to use. Send an available version on every request. A request that sends any other value, including an empty one, returns a 400 error. This endpoint treats a request that omits this header as version `2023-06-01`; some other Compliance API endpoints return a 400 error instead.

  See [API versions](https://platform.claude.com/docs/en/api/versioning?sdk=http) for the available versions.

- `"x-api-key": optional string`

### Returns

- `id: string`

  Role identifier (tagged ID)

- `created_at: string or null`

  Role creation timestamp (RFC 3339)

  format: date-time

- `description: string`

  Role description

- `name: string`

  Role name

- `updated_at: string or null`

  Role last-updated timestamp (RFC 3339)

  format: date-time

### Example

```bash
curl https://api.anthropic.com/v1/compliance/organizations/$ORG_UUID/roles/$ROLE_ID \
    -H 'anthropic-version: 2026-10-21' \
    -H "Authorization: Bearer $ANTHROPIC_COMPLIANCE_API_KEY"
```

#### Response (200)

```json
{
  "id": "rbac_role_01SGBg3kEnZrdsVR2QmyJbvD",
  "created_at": "2025-03-12T18:22:41.123456Z",
  "description": "Full administrative access to organization settings and members",
  "name": "Organization Admin",
  "updated_at": "2025-03-14T09:05:17.456789Z"
}
```

## Domain types

### Role Retrieve Response

- `RoleRetrieveResponse object`

  Role information for compliance responses.

  - `id: string`

    Role identifier (tagged ID)

  - `created_at: string or null`

    Role creation timestamp (RFC 3339)

    format: date-time

  - `description: string`

    Role description

  - `name: string`

    Role name

  - `updated_at: string or null`

    Role last-updated timestamp (RFC 3339)

    format: date-time

### Role List Response

- `RoleListResponse object`

  Role information for compliance responses.

  - `id: string`

    Role identifier (tagged ID)

  - `created_at: string or null`

    Role creation timestamp (RFC 3339)

    format: date-time

  - `description: string`

    Role description

  - `name: string`

    Role name

  - `updated_at: string or null`

    Role last-updated timestamp (RFC 3339)

    format: date-time

## Roles › Permissions

### List Compliance Role Permissions

**GET** `/v1/compliance/organizations/{org_uuid}/roles/{role_id}/permissions`

List Compliance Role Permissions

#### Path parameters

- `org_uuid: string`

  The organization UUID

- `role_id: string`

  The role ID (tagged ID, e.g., rbac_role_abc123)

#### Query parameters

- `limit: optional number`

  Maximum results (default: 500, max: 1000)

  default: 500, minimum: 1, maximum: 1000

- `page: optional string`

  Opaque pagination token from a previous response's `next_page` field. Pass this to retrieve the next page of results. Clients should treat this value as an opaque string and not attempt to parse or interpret its contents, as the format may change without notice.

#### Headers

- `"anthropic-version": string`

  The version of the Claude API to use. Send an available version on every request. A request that sends any other value, including an empty one, returns a 400 error. This endpoint treats a request that omits this header as version `2023-06-01`; some other Compliance API endpoints return a 400 error instead.

  See [API versions](https://platform.claude.com/docs/en/api/versioning?sdk=http) for the available versions.

- `"x-api-key": optional string`

#### Returns

- `data: array of object`

  List of permissions

  - `action: string`

    Action permitted on the resource

  - `resource_id: string`

    Identifier of the resource the permission applies to

  - `resource_type: string`

    Type of resource the permission applies to

- `has_more: boolean`

  Whether more records exist beyond the current result set

- `next_page: string or null`

  Token to retrieve the next page. Use this as the 'page' parameter in your next request

#### Example

```bash
curl https://api.anthropic.com/v1/compliance/organizations/$ORG_UUID/roles/$ROLE_ID/permissions \
    -H 'anthropic-version: 2026-10-21' \
    -H "Authorization: Bearer $ANTHROPIC_COMPLIANCE_API_KEY"
```

##### Response (200)

```json
{
  "data": [
    {
      "action": "claude_code",
      "resource_id": "a1b2c3d4-e5f6-4789-a012-3456789abcde",
      "resource_type": "organization"
    }
  ],
  "has_more": true,
  "next_page": "cGFnZV90b2tlbl9leGFtcGxlXzE3MzQ1Njc4OTA="
}
```