---
title: Security Posture
url: https://platform.claude.com/docs/en/api/compliance/organizations/security_posture
---

# Security Posture

## Get an organization's security posture

**GET** `/v1/compliance/organizations/{organization_id}/security_posture`

Get an organization's security controls and their current results.

Returns the organization's security controls, evaluated at the time of the
request, each with its attestation when this endpoint returns one. The controls come
in one `controls` list, which is not paginated. A control can have no entry, for
example when it is about a feature that the organization cannot have, so a missing
control is not a pass.

The `anthropic-version` header is required: a request without it, or with a value
that is not an available version, returns 400.
The endpoint takes no query parameters, so there is no filter, and a request with
any query parameter also returns 400. A request also returns 400 when the Compliance
API is not enabled for the API key's parent organization.
The request returns 404 when `organization_id` names no organization, names one
that the API key cannot read, or names one whose security controls are not
available. A request over a rate limit returns 429.

One error has an `error_code` in `error.details`. A 503 with
`posture_evaluation_failed` means that the evaluation could not be completed.
Wait for the time in the `Retry-After` header before trying again. A 504 means
that the evaluation did not finish in time, and the request can be tried again.

### Path parameters

- `organization_id: string`

  The organization's UUID

### Headers

- `"anthropic-version": string`

  The version of the Claude API to use. A request that omits this header, or sends a value that is not an available version, returns a 400 error.

  See [API versions](https://platform.claude.com/docs/en/api/versioning?sdk=http) for the available versions.

- `"x-api-key": optional string`

### Returns

- `type: "security_posture"`

  Always `security_posture`.

- `comments_status: "available" or "not_enabled" or "not_permitted" or 2 more`

  Whether attestation comments were read. More values can be added; read an unknown one as `unavailable`.

  - `"available"`

    Comments were read, so a null `comment` means that there is none, or that the attestation was saved moments ago.

  - `"not_enabled"`

    This endpoint does not return comments for the organization, so every `comment` is null.

  - `"not_permitted"`

    The API key holds neither `read:compliance_user_data` nor `read:org_audit`, so every `comment` and every `attested_by` is null.

  - `"requires_organization_key"`

    The API key was not created in the organization, for example because it was created for the parent organization, so no comment is read and every `comment` is null. `attested_by` is returned as it is to a key created in the organization. This value does not say whether this endpoint returns comments for the organization. Retrying does not help: only a key created in the organization can read its comments.

  - `"unavailable"`

    Comments could not be read for this response. A later request may succeed, but some causes persist, for example when the organization's customer-managed encryption key cannot be used.

- `controls: array of object`

  The organization's controls, never empty. A control can have no entry, for example when it is about a feature that the organization cannot have, so a missing control is not a pass.

  - `id: string`

    The control's identifier, which is the same for every organization and never changes.

  - `attestation: object or null`

    The attestation of this control. It is still returned after it stops being in effect; see its `state`. Null when nobody has attested, when attestations of this kind are not enabled for the organization, and while the status is `descriptive`, `not_applicable` or `not_evaluated`. It is also null when the attestation stored for the control is of a kind that this endpoint does not return, so null does not prove that nobody has attested.

    - `attested_at: string`

      When the attestation was made.

      format: date-time

    - `attested_by: object or null`

      Who made the attestation. Null when the response's `comments_status` is `not_permitted`, when showing who attested is not enabled for the organization, when the person's account has been deleted, or while Anthropic holds back who attested for every organization.

      - `type: "user_actor"`

        Always `user_actor`.

      - `user_id: string`

        User identifier (tagged ID, prefixed `user_`).

    - `comment: string or null`

      The comment saved with the attestation, of at most 2,000 characters. It is the text of the last save, which can keep words that an earlier administrator wrote. Null if there is none, or if the response's `comments_status` is not `available`.

    - `state: "check_passing" or "in_force" or "review_due" or "setting_changed" or null`

      Whether the attestation is still in effect. The API does not send null. More values can be added; read an unknown one as not in effect.

      - `"check_passing"`

        Not in effect: the automatic check passes.

      - `"in_force"`

        The attestation is in effect.

      - `"review_due"`

        Not in effect: the attestation's end date, also called its review date, has come, so it is due for review.

      - `"setting_changed"`

        Not in effect: the automatic check fails, either on a different value from the one whose risk was accepted, or after the accepted risk was recorded as ended.

  - `current_value: string or null`

    The value read for the control, as display text whose wording can change. It is in English, apart from values taken from the organization's settings, such as its allowed email domains. A list names only the entries that this endpoint recognizes, followed by the number of other entries, if any. Null on a manual control, while the status is `not_evaluated`, and while the status is `not_applicable` because the control applies only when another setting has a certain value.

  - `desired_state: string or null`

    The recommended value, as display text whose wording can change. It is in English, apart from values such as the organization's ID. Null when there is none for this organization.

  - `display_name: string`

    The control's display name, in English.

  - `rating: "descriptive" or "failed" or "not_attested" or "passed"`

    The control's overall result, which follows from `status`. More values can be added; read an unknown one as not passed.

    - `"descriptive"`

      Descriptive: not rated, which includes controls that do not apply or could not be read.

    - `"failed"`

      Failed. Because of an attestation that this endpoint does not return, a control can have this rating while the Security posture page shows it as Passed.

    - `"not_attested"`

      Not attested: a manual control with no attestation in effect.

    - `"passed"`

      Passed. This includes a control with an accepted risk in effect, whether automatic or manual.

  - `section: "capabilities" or "chats_desktop_mdm" or "claude_code_admin_console" or 7 more`

    The section that this control belongs to. More values can be added; treat an unknown one as a section of its own.

    - `"capabilities"`

      Capabilities

    - `"chats_desktop_mdm"`

      Chats: desktop device management

    - `"claude_code_admin_console"`

      Claude Code: admin console

    - `"claude_code_managed_settings"`

      Claude Code: managed settings

    - `"connectors_integrations"`

      Connectors and integrations

    - `"cowork_admin_console"`

      Cowork: admin console

    - `"cowork_desktop_mdm"`

      Cowork: desktop device management

    - `"data_privacy"`

      Data and privacy

    - `"healthy_adoption"`

      Healthy adoption

    - `"identity_access"`

      Identity and access

  - `setting_name: string or null`

    The `name` of the entry in the organization's effective settings that this control reads. Null when it reads no such entry.

  - `status: "attestation_not_enabled" or "attested_accepted_risk" or "attested_completed" or 10 more`

    Why the control has its rating. A manual control is one that only a person can check. An automatic control reads a value from the organization, usually one of its settings, and some are checked against a recommended value. The recommended values are those of the standard profile, which every organization is rated under. More values can be added; count a control with an unknown one by its `rating`.

    - `"attestation_not_enabled"`

      A manual control that nobody in the organization can attest to.

    - `"attested_accepted_risk"`

      A manual control attested as Accepted risk, with the attestation in effect.

    - `"attested_completed"`

      A manual control attested as Completed, with the attestation in effect.

    - `"descriptive"`

      The control is reported for information only.

    - `"exceeds_baseline"`

      The current value is stricter than the recommended value.

    - `"failed"`

      The current value does not meet the recommended value. An attestation that this endpoint does not return can also give a control this status.

    - `"failed_check_accepted_risk"`

      The automatic check fails, and an accepted risk is in effect.

    - `"matches_profile"`

      The current value equals the recommended value.

    - `"not_applicable"`

      The control does not apply to the organization.

    - `"not_attested"`

      A manual control that can be attested to, with no attestation in effect.

    - `"not_evaluated"`

      The setting behind the control, or another setting that decides whether the control applies, could not be read.

    - `"passed"`

      The current value meets the recommended value.

    - `"review"`

      The current value is looser than the recommended value.

- `evaluated_at: string`

  The time at which every control was evaluated.

  format: date-time

- `organization_id: string`

  The organization's UUID.

### Example

```bash
curl https://api.anthropic.com/v1/compliance/organizations/$ORGANIZATION_ID/security_posture \
    -H 'anthropic-version: 2026-10-21' \
    -H "Authorization: Bearer $ANTHROPIC_COMPLIANCE_API_KEY"
```

#### Response (200)

```json
{
  "comments_status": "not_enabled",
  "controls": [
    {
      "id": "sso_enabled",
      "attestation": {
        "attested_at": "2025-03-12T18:22:41.123456Z",
        "attested_by": {
          "type": "user_actor",
          "user_id": "user_01WxYzAbCdEfGhJkMnPqRsTu"
        },
        "comment": null,
        "state": "in_force"
      },
      "current_value": "On",
      "desired_state": "On",
      "display_name": "Single sign-on (SSO)",
      "rating": "passed",
      "section": "identity_access",
      "setting_name": "sso_enabled",
      "status": "passed"
    }
  ],
  "evaluated_at": "2025-03-12T18:22:41.123456Z",
  "organization_id": "a1b2c3d4-e5f6-4789-a012-3456789abcde",
  "type": "security_posture"
}
```

## Domain types

### Security Posture Retrieve Response

- `SecurityPostureRetrieveResponse object`

  An organization's security controls and their results at one moment.

  - `type: "security_posture"`

    Always `security_posture`.

  - `comments_status: "available" or "not_enabled" or "not_permitted" or 2 more`

    Whether attestation comments were read. More values can be added; read an unknown one as `unavailable`.

    - `"available"`

      Comments were read, so a null `comment` means that there is none, or that the attestation was saved moments ago.

    - `"not_enabled"`

      This endpoint does not return comments for the organization, so every `comment` is null.

    - `"not_permitted"`

      The API key holds neither `read:compliance_user_data` nor `read:org_audit`, so every `comment` and every `attested_by` is null.

    - `"requires_organization_key"`

      The API key was not created in the organization, for example because it was created for the parent organization, so no comment is read and every `comment` is null. `attested_by` is returned as it is to a key created in the organization. This value does not say whether this endpoint returns comments for the organization. Retrying does not help: only a key created in the organization can read its comments.

    - `"unavailable"`

      Comments could not be read for this response. A later request may succeed, but some causes persist, for example when the organization's customer-managed encryption key cannot be used.

  - `controls: array of object`

    The organization's controls, never empty. A control can have no entry, for example when it is about a feature that the organization cannot have, so a missing control is not a pass.

    - `id: string`

      The control's identifier, which is the same for every organization and never changes.

    - `attestation: object or null`

      The attestation of this control. It is still returned after it stops being in effect; see its `state`. Null when nobody has attested, when attestations of this kind are not enabled for the organization, and while the status is `descriptive`, `not_applicable` or `not_evaluated`. It is also null when the attestation stored for the control is of a kind that this endpoint does not return, so null does not prove that nobody has attested.

      - `attested_at: string`

        When the attestation was made.

        format: date-time

      - `attested_by: object or null`

        Who made the attestation. Null when the response's `comments_status` is `not_permitted`, when showing who attested is not enabled for the organization, when the person's account has been deleted, or while Anthropic holds back who attested for every organization.

        - `type: "user_actor"`

          Always `user_actor`.

        - `user_id: string`

          User identifier (tagged ID, prefixed `user_`).

      - `comment: string or null`

        The comment saved with the attestation, of at most 2,000 characters. It is the text of the last save, which can keep words that an earlier administrator wrote. Null if there is none, or if the response's `comments_status` is not `available`.

      - `state: "check_passing" or "in_force" or "review_due" or "setting_changed" or null`

        Whether the attestation is still in effect. The API does not send null. More values can be added; read an unknown one as not in effect.

        - `"check_passing"`

          Not in effect: the automatic check passes.

        - `"in_force"`

          The attestation is in effect.

        - `"review_due"`

          Not in effect: the attestation's end date, also called its review date, has come, so it is due for review.

        - `"setting_changed"`

          Not in effect: the automatic check fails, either on a different value from the one whose risk was accepted, or after the accepted risk was recorded as ended.

    - `current_value: string or null`

      The value read for the control, as display text whose wording can change. It is in English, apart from values taken from the organization's settings, such as its allowed email domains. A list names only the entries that this endpoint recognizes, followed by the number of other entries, if any. Null on a manual control, while the status is `not_evaluated`, and while the status is `not_applicable` because the control applies only when another setting has a certain value.

    - `desired_state: string or null`

      The recommended value, as display text whose wording can change. It is in English, apart from values such as the organization's ID. Null when there is none for this organization.

    - `display_name: string`

      The control's display name, in English.

    - `rating: "descriptive" or "failed" or "not_attested" or "passed"`

      The control's overall result, which follows from `status`. More values can be added; read an unknown one as not passed.

      - `"descriptive"`

        Descriptive: not rated, which includes controls that do not apply or could not be read.

      - `"failed"`

        Failed. Because of an attestation that this endpoint does not return, a control can have this rating while the Security posture page shows it as Passed.

      - `"not_attested"`

        Not attested: a manual control with no attestation in effect.

      - `"passed"`

        Passed. This includes a control with an accepted risk in effect, whether automatic or manual.

    - `section: "capabilities" or "chats_desktop_mdm" or "claude_code_admin_console" or 7 more`

      The section that this control belongs to. More values can be added; treat an unknown one as a section of its own.

      - `"capabilities"`

        Capabilities

      - `"chats_desktop_mdm"`

        Chats: desktop device management

      - `"claude_code_admin_console"`

        Claude Code: admin console

      - `"claude_code_managed_settings"`

        Claude Code: managed settings

      - `"connectors_integrations"`

        Connectors and integrations

      - `"cowork_admin_console"`

        Cowork: admin console

      - `"cowork_desktop_mdm"`

        Cowork: desktop device management

      - `"data_privacy"`

        Data and privacy

      - `"healthy_adoption"`

        Healthy adoption

      - `"identity_access"`

        Identity and access

    - `setting_name: string or null`

      The `name` of the entry in the organization's effective settings that this control reads. Null when it reads no such entry.

    - `status: "attestation_not_enabled" or "attested_accepted_risk" or "attested_completed" or 10 more`

      Why the control has its rating. A manual control is one that only a person can check. An automatic control reads a value from the organization, usually one of its settings, and some are checked against a recommended value. The recommended values are those of the standard profile, which every organization is rated under. More values can be added; count a control with an unknown one by its `rating`.

      - `"attestation_not_enabled"`

        A manual control that nobody in the organization can attest to.

      - `"attested_accepted_risk"`

        A manual control attested as Accepted risk, with the attestation in effect.

      - `"attested_completed"`

        A manual control attested as Completed, with the attestation in effect.

      - `"descriptive"`

        The control is reported for information only.

      - `"exceeds_baseline"`

        The current value is stricter than the recommended value.

      - `"failed"`

        The current value does not meet the recommended value. An attestation that this endpoint does not return can also give a control this status.

      - `"failed_check_accepted_risk"`

        The automatic check fails, and an accepted risk is in effect.

      - `"matches_profile"`

        The current value equals the recommended value.

      - `"not_applicable"`

        The control does not apply to the organization.

      - `"not_attested"`

        A manual control that can be attested to, with no attestation in effect.

      - `"not_evaluated"`

        The setting behind the control, or another setting that decides whether the control applies, could not be read.

      - `"passed"`

        The current value meets the recommended value.

      - `"review"`

        The current value is looser than the recommended value.

  - `evaluated_at: string`

    The time at which every control was evaluated.

    format: date-time

  - `organization_id: string`

    The organization's UUID.