---
title: Sessions
url: https://platform.claude.com/docs/en/api/compliance/apps/sessions
---

# Sessions

## Sessions › Local

### List local sessions

**GET** `/v1/compliance/apps/sessions/local`

List local sessions across the organizations the key may read.

Results are ordered by `created_at` descending. Pagination is
forward-only via `next_page`; there is no reverse cursor.

#### Query parameters

- `created_at: optional object`

  - `gt: optional string`

    Only return sessions whose first inference call is strictly after this time (RFC 3339; a UTC offset is required).

    format: date-time

  - `gte: optional string`

    Only return sessions whose first inference call is at or after this time (RFC 3339; a UTC offset is required).

    format: date-time

  - `lt: optional string`

    Only return sessions whose first inference call is strictly before this time (RFC 3339; a UTC offset is required).

    format: date-time

  - `lte: optional string`

    Only return sessions whose first inference call is at or before this time (RFC 3339; a UTC offset is required).

    format: date-time

- `limit: optional number`

  Maximum results (default: 100, max: 500)

  default: 100, minimum: 1, maximum: 500

- `page: optional string`

  Opaque pagination token from a previous response's `next_page` field. Pass this to retrieve the next page of results. Clients should treat this value as an opaque string and not attempt to parse or interpret its contents, as the format may change without notice.

- `updated_at: optional object`

  - `gte: optional string`

    Only return sessions whose last inference call is at or after this time (RFC 3339; a UTC offset is required). Combines with the `created_at` filters and does not change the ordering or pagination. Use it to poll for sessions that have been active since a previous pass — a session that becomes active later can only enter the result, never leave it.

    format: date-time

#### Headers

- `"anthropic-version": string`

  The version of the Claude API to use. Send an available version on every request. A request that sends any other value, including an empty one, returns a 400 error. This endpoint treats a request that omits this header as version `2023-06-01`; some other Compliance API endpoints return a 400 error instead.

  See [API versions](https://platform.claude.com/docs/en/api/versioning?sdk=http) for the available versions.

- `"x-api-key": optional string`

#### Returns

- `data: array of object`

  Page of local sessions, ordered by `created_at` descending; ties are broken by a fixed server-side order. `updated_at` never participates in the ordering; the `updated_at.gte` query parameter filters on it without changing the order or the pagination cursor.

  - `type: "compliance_local_session"`

    default: compliance_local_session

  - `id: string`

    Local session identifier, prefixed `clls_`. Unique within the parent organization. Treat as an opaque string; the format may change without notice.

  - `created_at: string`

    Timestamp of the session's first retained inference call (RFC 3339, UTC). When a session's activity spans the child organization's retention boundary, calls older than the boundary are no longer reflected, so this value is the timestamp of the earliest retained call: always strictly after the boundary, never the boundary itself.

    format: date-time

  - `organization_uuid: string`

    UUID of the child organization the session belongs to

  - `product_surface: string or null`

    The product the session ran in: `cowork` (Cowork in Claude Desktop on the user's machine); `claude_code` (Claude Code); `claude_science` (Claude Science); `claude_in_chrome` (the Claude in Chrome browser extension's built-in chat); `office_agents/excel`, `office_agents/powerpoint`, `office_agents/word` or `office_agents/outlook` (Claude for Microsoft 365, by app); `office_agents/google_docs`, `office_agents/google_sheets` or `office_agents/google_slides` (the Claude add-ins for Google Docs, Google Sheets, and Google Slides, by app); or `office_agents` alone (Claude for Microsoft 365 or one of the Google add-ins, app not identified). New values appear as coverage expands; treat unrecognized values as opaque. `null` when the surface was not recorded.

  - `tags: map[string]`

    The tags that the session's latest retained inference call was sent with, as each tag key's text mapped to its value's text. A tag change shows after the session's next call. Empty when that call had no tags, such as one made in a project, or when the organization's tags aren't served.

  - `truncated: boolean`

    True when the session has more inference calls than the service can return for one session (100,000). The messages endpoint then returns only the session's earliest calls, up to that many, and ends before the session does; `updated_at` is a lower bound on the latest call and can differ between the list and retrieve endpoints. False for every session within that bound.

    default: false

  - `updated_at: string`

    Timestamp of the session's last retained inference call (RFC 3339, UTC). Always at or after `created_at`. When a session's activity spans the child organization's retention boundary, calls older than the boundary are no longer reflected — but because retention removes only the oldest calls, this value (unlike `created_at`) is unaffected until the entire session has aged out. On the list endpoint this value is a lower bound: for a session still active at a page boundary or the upper end of a `created_at` window it can momentarily lag the session's true last activity. Retrieving the session, or its messages, always reflects the exact latest retained call.

    format: date-time

  - `user: object`

    The authenticated user at the time of the session. Always set; `user.id` is always populated. `user.email_address` is null when the user's account has been deleted or the user is no longer a member of an organization the key may read.

    - `id: string`

      User identifier (tagged ID, prefixed `user_`). Always set, so attribution survives after the user's account is deleted or the user leaves the organizations the key may read.

    - `email_address: string or null`

      User's email address. Null when the user's account has been deleted or the user is no longer a member of an organization the key may read. The messages endpoint does not resolve email addresses; this field is always null there.

  - `workspace_id: string or null`

    Workspace identifier (tagged ID, prefixed `wrkspc_`). Null for sessions not attributed to a workspace.

- `next_page: string or null`

  Opaque pagination cursor (prefixed `page_`) for the next page. Null when there is no further page. Treat as an opaque string; the format may change without notice.

#### Example

```bash
curl https://api.anthropic.com/v1/compliance/apps/sessions/local \
    -H 'anthropic-version: 2026-10-21' \
    -H "Authorization: Bearer $ANTHROPIC_COMPLIANCE_API_KEY"
```

##### Response (200)

```json
{
  "data": [
    {
      "type": "compliance_local_session",
      "id": "clls_eyJ2IjoxLCJvIjoiOWEx…",
      "organization_uuid": "9a1e0000-0000-0000-0000-000000000000",
      "workspace_id": "wrkspc_01SvYKoWVRVHoEbwESNvzYdR",
      "user": {
        "id": "user_01GpKpLmNoPqRsTuVwXyZaBc",
        "email_address": "engineer@example.com"
      },
      "product_surface": "cowork",
      "created_at": "2026-07-09T14:02:11Z",
      "updated_at": "2026-07-09T15:47:33Z"
    }
  ]
}
```

### Retrieve a local session

**GET** `/v1/compliance/apps/sessions/local/{local_session_id}`

Retrieve one local session.

The response is the same session object the list endpoint returns,
with `user.email_address` resolved the same way. Retention is
enforced when the response is served: a session whose every
inference call has aged out returns 404.

#### Path parameters

- `local_session_id: string`

#### Headers

- `"anthropic-version": string`

  The version of the Claude API to use. Send an available version on every request. A request that sends any other value, including an empty one, returns a 400 error. This endpoint treats a request that omits this header as version `2023-06-01`; some other Compliance API endpoints return a 400 error instead.

  See [API versions](https://platform.claude.com/docs/en/api/versioning?sdk=http) for the available versions.

- `"x-api-key": optional string`

#### Returns

- `type: "compliance_local_session"`

  default: compliance_local_session

- `id: string`

  Local session identifier, prefixed `clls_`. Unique within the parent organization. Treat as an opaque string; the format may change without notice.

- `created_at: string`

  Timestamp of the session's first retained inference call (RFC 3339, UTC). When a session's activity spans the child organization's retention boundary, calls older than the boundary are no longer reflected, so this value is the timestamp of the earliest retained call: always strictly after the boundary, never the boundary itself.

  format: date-time

- `organization_uuid: string`

  UUID of the child organization the session belongs to

- `product_surface: string or null`

  The product the session ran in: `cowork` (Cowork in Claude Desktop on the user's machine); `claude_code` (Claude Code); `claude_science` (Claude Science); `claude_in_chrome` (the Claude in Chrome browser extension's built-in chat); `office_agents/excel`, `office_agents/powerpoint`, `office_agents/word` or `office_agents/outlook` (Claude for Microsoft 365, by app); `office_agents/google_docs`, `office_agents/google_sheets` or `office_agents/google_slides` (the Claude add-ins for Google Docs, Google Sheets, and Google Slides, by app); or `office_agents` alone (Claude for Microsoft 365 or one of the Google add-ins, app not identified). New values appear as coverage expands; treat unrecognized values as opaque. `null` when the surface was not recorded.

- `tags: map[string]`

  The tags that the session's latest retained inference call was sent with, as each tag key's text mapped to its value's text. A tag change shows after the session's next call. Empty when that call had no tags, such as one made in a project, or when the organization's tags aren't served.

- `truncated: boolean`

  True when the session has more inference calls than the service can return for one session (100,000). The messages endpoint then returns only the session's earliest calls, up to that many, and ends before the session does; `updated_at` is a lower bound on the latest call and can differ between the list and retrieve endpoints. False for every session within that bound.

  default: false

- `updated_at: string`

  Timestamp of the session's last retained inference call (RFC 3339, UTC). Always at or after `created_at`. When a session's activity spans the child organization's retention boundary, calls older than the boundary are no longer reflected — but because retention removes only the oldest calls, this value (unlike `created_at`) is unaffected until the entire session has aged out. On the list endpoint this value is a lower bound: for a session still active at a page boundary or the upper end of a `created_at` window it can momentarily lag the session's true last activity. Retrieving the session, or its messages, always reflects the exact latest retained call.

  format: date-time

- `user: object`

  The authenticated user at the time of the session. Always set; `user.id` is always populated. `user.email_address` is null when the user's account has been deleted or the user is no longer a member of an organization the key may read.

  - `id: string`

    User identifier (tagged ID, prefixed `user_`). Always set, so attribution survives after the user's account is deleted or the user leaves the organizations the key may read.

  - `email_address: string or null`

    User's email address. Null when the user's account has been deleted or the user is no longer a member of an organization the key may read. The messages endpoint does not resolve email addresses; this field is always null there.

- `workspace_id: string or null`

  Workspace identifier (tagged ID, prefixed `wrkspc_`). Null for sessions not attributed to a workspace.

#### Example

```bash
curl https://api.anthropic.com/v1/compliance/apps/sessions/local/$LOCAL_SESSION_ID \
    -H 'anthropic-version: 2026-10-21' \
    -H "Authorization: Bearer $ANTHROPIC_COMPLIANCE_API_KEY"
```

##### Response (200)

```json
{
  "type": "compliance_local_session",
  "id": "clls_eyJ2IjoxLCJvIjoiOWEx…",
  "organization_uuid": "9a1e0000-0000-0000-0000-000000000000",
  "workspace_id": "wrkspc_01SvYKoWVRVHoEbwESNvzYdR",
  "user": {
    "id": "user_01GpKpLmNoPqRsTuVwXyZaBc",
    "email_address": "engineer@example.com"
  },
  "product_surface": "cowork",
  "created_at": "2026-07-09T14:02:11Z",
  "updated_at": "2026-07-09T15:47:33Z"
}
```

## Sessions › Local › Messages

### Retrieve local session messages

**GET** `/v1/compliance/apps/sessions/local/{local_session_id}/messages`

Read one local session's transcript, oldest-first by default.

Retention is enforced read-side: turns at or before the child
organization's retention boundary are never returned; a session
that straddles the boundary carries one leading
`content_unavailable` placeholder (`reason: "retention_elapsed"`)
in their place. The boundary is pinned on the walk's first page and
honored for 24 hours: a cursor older than that is rejected with an
explicit 400; restart the walk to read under the current boundary.

On a very large session, some pages are too large to read and return a
400; retrying does not help. If the request used `order=desc`, read the
session oldest first from its first page instead (omit `order` and
`page`, then follow `next_page`). Rarely, an oldest-first page returns
this 400 too; contact Anthropic support and quote the `request-id`
response header.

#### Path parameters

- `local_session_id: string`

#### Query parameters

- `limit: optional number`

  Maximum results (default: 100, max: 1000)

  default: 100, minimum: 1, maximum: 1000

- `order: optional "asc" or "desc"`

  Sort direction. `asc` (oldest-first, default) or `desc`. On very large sessions some pages are too large to read and return a 400, far more often with `desc`; read those sessions with `asc`, starting again from the first page.

  default: asc

  - `"asc"`

  - `"desc"`

- `page: optional string`

  Opaque pagination token from a previous response's `next_page` field. Pass this to retrieve the next page of results. Clients should treat this value as an opaque string and not attempt to parse or interpret its contents, as the format may change without notice.

- `tool_result_max_bytes: optional number`

  Truncate each text item inside a tool result to at most this many bytes (cut on a code-point boundary). Pass `-1` to request the server maximum (approximately 1 MiB); larger values are clamped to it. `0` is not a valid value.

  default: 10000, minimum: -1, maximum: 2147483647

- `tool_use_input_max_bytes: optional number`

  Truncate each tool-use input to at most this many bytes (cut on a code-point boundary so the result is valid UTF-8). Pass `-1` to request the server maximum (approximately 1 MiB); larger values are clamped to it. `0` is not a valid value.

  default: 10000, minimum: -1, maximum: 2147483647

#### Headers

- `"anthropic-version": string`

  The version of the Claude API to use. Send an available version on every request. A request that sends any other value, including an empty one, returns a 400 error. This endpoint treats a request that omits this header as version `2023-06-01`; some other Compliance API endpoints return a 400 error instead.

  See [API versions](https://platform.claude.com/docs/en/api/versioning?sdk=http) for the available versions.

- `"x-api-key": optional string`

#### Returns

- `data: array of object`

  Transcript turns for this page, in call order: oldest call first by default, newest call first with `order=desc`. The messages of one call carry the call's timestamp and follow each other in transcript order; a page boundary can fall between them.

  - `type: "compliance_local_session_message"`

    default: compliance_local_session_message

  - `id: string`

    Message identifier, prefixed `clsm_`. Stable for as long as the message's turn is retained: identifiers of retained turns do not change as older turns age out of the organization's retention period. The `retention_elapsed` placeholder's identifier is distinct from every retained turn's and changes only when further turns age out.

  - `content: array of Text or ToolUse or ToolResult`

    Content blocks within the message, discriminated on `type` (`text` / `tool_use` / `tool_result`: the same discriminator values as the claude.ai chat-messages endpoint; the tool variants omit `integration_name` and `mcp_server_url`, and `text` carries `truncated`). Extended-thinking content is never included. The request's `system` field is never included; a presence-only marker message is emitted when it was set. The request's `tools[]` definitions are never included as transcript messages. Project-level instructions (such as CLAUDE.md files) appear in the message stream as a user-role context block and are included. Empty when `provenance.type` is `content_unavailable`.

    - `Text object`

      Text content block.

      - `type: "text"`

        default: text

      - `text: string`

        Text content from the user or the assistant

      - `truncated: boolean`

        True when `text` was shortened by the server's fixed per-string bound (approximately 1 MiB), or when ancillary content the block carried (such as citations) was omitted, or when this block stands in for a non-text block whose content is not shown, or when it is an explanatory marker the server inserted (its text enclosed in square brackets, e.g. prefacing client-asserted history). There is no request parameter that raises the per-string bound.

        default: false

    - `ToolUse object`

      Tool invocation requested by the assistant.

      - `type: "tool_use"`

        default: tool_use

      - `id: string or null`

        Tool-use ID, e.g. 'toolu_01AbC...'

      - `input: string`

        Arguments passed to the tool, as a JSON-encoded string. May be shortened (see the `truncated` field); a truncated value is cut mid-document and is not valid JSON.

      - `name: string`

        Name of the tool invoked

      - `truncated: boolean`

        True when `input` was shortened. Pass `tool_use_input_max_bytes=-1` to request the server maximum.

        default: false

    - `ToolResult object`

      Result returned by a tool invocation.

      - `type: "tool_result"`

        default: tool_result

      - `content: array of object`

        Text content returned by the tool. Non-text item types are omitted and signalled via `truncated` with an in-band item-count marker.

        - `type: "text"`

          default: text

        - `text: string`

          Text returned by the tool

      - `is_error: boolean`

        True when the tool reported an error

      - `name: string`

        Name of the tool that produced this result

      - `tool_use_id: string or null`

        ID of the tool_use block this result responds to

      - `truncated: boolean`

        True when one or more text items in `content` were shortened or non-text items were omitted. Pass `tool_result_max_bytes=-1` to request the server maximum.

        default: false

  - `created_at: string`

    When the message was recorded (RFC 3339, UTC)

    format: date-time

  - `model: string or null`

    The model that served this assistant turn, as reported in the `model` field of the underlying Messages API response. Null on user messages and on any assistant message whose `provenance` is set: client-asserted history and synthetic markers were not produced by a model during this session, and for unavailable content the serving model is not known.

  - `provenance: ContentUnavailable or ClientAsserted or SyntheticMarker or null`

    Where this turn's content came from, discriminated on `type`. Null (the common case) means verified content: on an assistant message, content Claude produced during this session; on a user message, content the client sent in a user turn, not necessarily written by a person. `content_unavailable`: the turn's content cannot be returned and `content` is empty; `reason` says why. `client_asserted`: assistant content the client supplied as conversation history; `content` shows what the model received but its authorship is not verified; never on user-role messages. `synthetic_marker`: a transcript marker the endpoint generated rather than content either party sent during the session. Both `client_asserted` and `synthetic_marker` can result from normal request or client processing, not only client modification. Callers should tolerate unrecognized `type` values.

    - `ContentUnavailable object`

      The turn's content cannot be returned; `content` is empty.

      - `type: "content_unavailable"`

        default: content_unavailable

      - `reason: string`

        Why this turn's content cannot be returned, e.g. `not_captured` (the content was not captured for compliance retrieval), `client_aborted` (the client closed the connection or cancelled the request before the response completed, so the response was not captured for this turn; any partial output already streamed to the client is not included; assistant-role turns only), `cmek_key_revoked` (the content is encrypted under the organization's customer-managed key and that key is unavailable), `retention_elapsed` (the content lies past the organization's retention boundary; on the placeholder standing in for every pre-boundary turn), `oversize` (the message exceeds the server's per-message size bound even after per-block truncation), or `not_yet_available` (the turn was recorded less than about four hours ago and storage did not return its content, for example because it has not arrived yet). Callers should tolerate unrecognized values. The content of a `not_yet_available` turn is not guaranteed to arrive: a later read may return its content or a different reason, and a turn still missing after about four hours reads `not_captured`. To check again, read the session again from its first page; a page cursor you already hold may not return this turn again. When the content arrives, its messages can have different `id`s from this placeholder. `not_captured` is not proof that no record was stored: content that the storage layer's access policies withhold also reads `not_captured`, or `not_yet_available` while the turn is recent.

    - `ClientAsserted object`

      Assistant content the client supplied as conversation history
      rather than produced by Claude during this session. `content` shows
      what the model received but its authorship is not verified; this can
      result from normal request or client processing, not only client
      modification. Never on user-role messages.

      - `type: "client_asserted"`

        default: client_asserted

    - `SyntheticMarker object`

      A transcript marker generated by the endpoint rather than sent by
      either party during the session. Marker messages indicate that the
      prompt history diverged from what was captured, that the request's
      `system` field was present but is not shown, or that earlier turns
      that a request re-sent as history were withheld because they cannot
      be dated against the child organization's data-retention period
      (only for organizations with a finite retention period; the request's
      new user input after its last assistant turn is not affected). The
      marker's text names the cause. Markers that report a mismatch with
      captured history can result from normal request or client processing,
      not only client modification.

      - `type: "synthetic_marker"`

        default: synthetic_marker

  - `role: "assistant" or "user"`

    Message role (`user` or `assistant`)

    - `"assistant"`

    - `"user"`

- `next_page: string or null`

  Opaque pagination cursor (prefixed `page_`) for the next page. Null when there is no further page. Treat as an opaque string; the format may change without notice.

- `session: object`

  The local session the messages belong to. `user.email_address` is always null on this endpoint; the messages endpoint does not resolve email addresses.

  - `type: "compliance_local_session"`

    default: compliance_local_session

  - `id: string`

    Local session identifier, prefixed `clls_`. Unique within the parent organization. Treat as an opaque string; the format may change without notice.

  - `created_at: string`

    Timestamp of the session's first retained inference call (RFC 3339, UTC). When a session's activity spans the child organization's retention boundary, calls older than the boundary are no longer reflected, so this value is the timestamp of the earliest retained call: always strictly after the boundary, never the boundary itself.

    format: date-time

  - `organization_uuid: string`

    UUID of the child organization the session belongs to

  - `product_surface: string or null`

    The product the session ran in: `cowork` (Cowork in Claude Desktop on the user's machine); `claude_code` (Claude Code); `claude_science` (Claude Science); `claude_in_chrome` (the Claude in Chrome browser extension's built-in chat); `office_agents/excel`, `office_agents/powerpoint`, `office_agents/word` or `office_agents/outlook` (Claude for Microsoft 365, by app); `office_agents/google_docs`, `office_agents/google_sheets` or `office_agents/google_slides` (the Claude add-ins for Google Docs, Google Sheets, and Google Slides, by app); or `office_agents` alone (Claude for Microsoft 365 or one of the Google add-ins, app not identified). New values appear as coverage expands; treat unrecognized values as opaque. `null` when the surface was not recorded.

  - `tags: map[string]`

    The tags that the session's latest retained inference call was sent with, as each tag key's text mapped to its value's text. A tag change shows after the session's next call. Empty when that call had no tags, such as one made in a project, or when the organization's tags aren't served.

  - `truncated: boolean`

    True when the session has more inference calls than the service can return for one session (100,000). The messages endpoint then returns only the session's earliest calls, up to that many, and ends before the session does; `updated_at` is a lower bound on the latest call and can differ between the list and retrieve endpoints. False for every session within that bound.

    default: false

  - `updated_at: string`

    Timestamp of the session's last retained inference call (RFC 3339, UTC). Always at or after `created_at`. When a session's activity spans the child organization's retention boundary, calls older than the boundary are no longer reflected — but because retention removes only the oldest calls, this value (unlike `created_at`) is unaffected until the entire session has aged out. On the list endpoint this value is a lower bound: for a session still active at a page boundary or the upper end of a `created_at` window it can momentarily lag the session's true last activity. Retrieving the session, or its messages, always reflects the exact latest retained call.

    format: date-time

  - `user: object`

    The authenticated user at the time of the session. Always set; `user.id` is always populated. `user.email_address` is null when the user's account has been deleted or the user is no longer a member of an organization the key may read.

    - `id: string`

      User identifier (tagged ID, prefixed `user_`). Always set, so attribution survives after the user's account is deleted or the user leaves the organizations the key may read.

    - `email_address: string or null`

      User's email address. Null when the user's account has been deleted or the user is no longer a member of an organization the key may read. The messages endpoint does not resolve email addresses; this field is always null there.

  - `workspace_id: string or null`

    Workspace identifier (tagged ID, prefixed `wrkspc_`). Null for sessions not attributed to a workspace.

#### Example

```bash
curl https://api.anthropic.com/v1/compliance/apps/sessions/local/$LOCAL_SESSION_ID/messages \
    -H 'anthropic-version: 2026-10-21' \
    -H "Authorization: Bearer $ANTHROPIC_COMPLIANCE_API_KEY"
```

##### Response (200)

```json
{
  "data": [
    {
      "id": "clsm_eyJ2IjoxLCJsIjoi…",
      "content": [
        {
          "text": "text",
          "truncated": true,
          "type": "text"
        }
      ],
      "created_at": "2025-03-12T18:22:41.123456Z",
      "model": "claude-opus-5",
      "provenance": null,
      "role": "assistant",
      "type": "compliance_local_session_message"
    }
  ],
  "next_page": "page_eyJ2IjoxLCJmIjoibSIs…",
  "session": {
    "id": "clls_eyJ2IjoxLCJvIjoiOWEx…",
    "created_at": "2025-03-12T18:22:41.123456Z",
    "organization_uuid": "a1b2c3d4-e5f6-4789-a012-3456789abcde",
    "product_surface": "cowork",
    "tags": {
      "foo": "string"
    },
    "truncated": true,
    "type": "compliance_local_session",
    "updated_at": "2025-03-12T18:22:41.123456Z",
    "user": {
      "id": "user_01WxYzAbCdEfGhJkMnPqRsTu",
      "email_address": "jane.doe@example.com"
    },
    "workspace_id": "wrkspc_01SvYKoWVRVHoEbwESNvzYdR"
  }
}
```

## Sessions › Remote

### List remote sessions

**GET** `/v1/compliance/apps/sessions/remote`

List remote sessions (Cowork sessions that run in Anthropic-managed
cloud environments) across the organizations the key may read.

Each entry carries session metadata only; retrieve a session's
transcript from the messages endpoint. By default the list spans every
such organization; pass up to 500 `organization_ids[]` values to
narrow it. Pass 1 to 10 `user_ids[]` values to scope the
list to specific users: that filter matches the session's owning user,
so agent-owned sessions are excluded whenever it is set. Bound results
in time with the `created_at` range parameters (`created_at.gte`,
`created_at.gt`, `created_at.lt`, `created_at.lte`; RFC 3339). To list
the sessions with transcript activity since a time, use
`order_by=updated_at` with `updated_at.gte` or `updated_at.gt`.

Results are sorted newest first by `created_at`, or, with
`order_by=updated_at`, least recently active first, with at most `limit`
sessions per page (default 100, maximum 500). Pagination is
forward-only: pass the response's `next_page` value back as `page` to
retrieve the next page, and stop when `next_page` is null.

Returns 403 with the `error_code` `organization_compliance_restricted` in
`error.details` when an organization the request covers, or the key's own
organization, has compliance settings that do not allow its remote
sessions to be listed through the Compliance API. No sessions are
returned, and the error does not say which organization it is.

#### Query parameters

- `created_at: optional object`

  - `gt: optional string`

    Filter remote sessions created after this time (RFC 3339 format). See `created_at.gte` for polling advice.

    format: date-time

  - `gte: optional string`

    Filter remote sessions created at or after this time (RFC 3339 format). A session can join the list some time after its `created_at`, behind sessions already returned, so when polling, start each window well before the previous poll began and deduplicate by `id`. An overlap does not cover every such session; omit the time filters to list those too.

    format: date-time

  - `lt: optional string`

    Filter remote sessions created before this time (RFC 3339 format)

    format: date-time

  - `lte: optional string`

    Filter remote sessions created at or before this time (RFC 3339 format)

    format: date-time

- `limit: optional number`

  Maximum results (default: 100, max: 500)

  default: 100, minimum: 1, maximum: 500

- `order_by: optional "created_at" or "updated_at"`

  Sort key. `created_at` (default) lists the newest sessions first. `updated_at` lists the least recently active first. It requires `updated_at.gte` or `updated_at.gt` on every page, within the last 30 days on the first, and allows no other filter except `organization_ids[]`.

  default: created_at

  - `"created_at"`

  - `"updated_at"`

- `"organization_ids[]": optional array of string`

  Filter to specific child organization identifiers. Omit to enumerate every child organization the key may read.

  maxItems: 500

- `page: optional string`

  Opaque pagination token from a previous response's `next_page` field. Pass this to retrieve the next page of results. Clients should treat this value as an opaque string and not attempt to parse or interpret its contents, as the format may change without notice.

- `"project_ids[]": optional array of string`

  Filter to the sessions of up to 10 projects. Takes only the ID of a project whose `is_coordinated` is true; any other project's ID is a 400. Also a 400 when the projects hold more than 5,000 sessions between them. Requires exactly one organization; cannot be combined with `user_ids[]`.

  maxItems: 10

- `updated_at: optional object`

  - `gt: optional string`

    Filter to sessions with transcript activity after this time, or shortly before it (RFC 3339 format). Requires `order_by=updated_at`.

    format: date-time

  - `gte: optional string`

    Filter to sessions with transcript activity at or after this time, or shortly before it (RFC 3339 format). Requires `order_by=updated_at`.

    format: date-time

- `"user_ids[]": optional array of string`

  Filter to sessions owned by specific users (max 10 per request). Agent-owned sessions are excluded when this filter is set.

  maxItems: 10

#### Headers

- `"anthropic-version": string`

  The version of the Claude API to use. Send an available version on every request. A request that sends any other value, including an empty one, returns a 400 error. This endpoint treats a request that omits this header as version `2023-06-01`; some other Compliance API endpoints return a 400 error instead.

  See [API versions](https://platform.claude.com/docs/en/api/versioning?sdk=http) for the available versions.

- `"x-api-key": optional string`

#### Returns

- `data: array of object`

  - `id: string`

    Remote session identifier

  - `agent_id: string or null`

    Identifier of the automated agent that owns the session. Null for user-owned sessions. At most one of `user` and `agent_id` is set.

  - `claude_project_id: string or null`

    ID of the project the session is bound to, as the projects endpoints return it. Null when the session has no project binding.

  - `created_at: string`

    When the session was created (RFC 3339, UTC)

    format: date-time

  - `organization_uuid: string`

    UUID of the organization the session belongs to

  - `product_surface: string or null`

    The Claude product the session was created from. Currently `cowork_remote`, for Cowork sessions started on claude.ai web or mobile, `claude_tag`, for Claude Tag sessions started in Slack, `claude_in_slack_legacy`, for sessions of the earlier Claude in Slack app, and `claude_projects`, for the sessions of a project whose `is_coordinated` is true. More values will appear as other surfaces launch, so treat any unrecognized value as an unclassified surface rather than an error. Null for sessions created before this field was recorded, for surfaces that do not stamp it, and for unrecognized tag values.

  - `scheduled_task_id: string or null`

    ID of the scheduled task whose run started the session, prefixed `trig_`. The task may no longer exist. Null when no task is recorded, even if a task started or ran in the session.

  - `scheduled_task_trigger: "api" or "github_event" or "on_demand" or "scheduled" or null`

    What started the scheduled task's run that created the session: its schedule (`scheduled`), a GitHub event (`github_event`), a call to the task's endpoint (`api`) or a request to run it now (`on_demand`). More values may be added. Set only on sessions returned as the user's chat. Null when not known, and always on the list endpoint.

    - `"api"`

    - `"github_event"`

    - `"on_demand"`

    - `"scheduled"`

  - `slack: object or null`

    A Claude Tag session's Slack conversation: the thread, channel or direct message that the session serves now, or null while that is a thread with no first message yet; otherwise the most recent thread that it served; otherwise the whole channel that it was created for. A whole direct message is not named once its session stops serving it. Null for a session whose `product_surface` is not `claude_tag`, for every session while the list is not narrowed to the products that it serves, and where no conversation is recorded, so null does not show that the session served none. It can change, or become null, while the session exists, and that alone does not move `updated_at`. Always null on the messages endpoint.

    - `channel_id: string`

      Slack's identifier of the channel, e.g. `C0456EFGH`, or of the direct message, e.g. `D0789JKLM`.

    - `thread_id: string or null`

      Slack's identifier of the thread: the `ts` of its first message, e.g. `1700000000.000100`, which Slack and the Activity Feed name `thread_ts`. It is unique only within `channel_id`. Null when the conversation is a whole channel or direct message.

    - `workspace_id: string or null`

      Slack's identifier of the workspace, e.g. `T0123ABCD`, or of the Slack Enterprise Grid, e.g. `E0123ABCD`, where the conversation is recorded under the Grid and not one of its workspaces. Some older workspace identifiers also begin with `E`. Null when neither is recorded.

  - `started_by_user: object or null`

    The user who initiated an agent-owned session (for example, by mentioning Claude in Slack or via a scheduled trigger). Null for user-owned sessions — where the session's `user` started it — and for agent sessions with no human initiator. For initiators no longer a member of an organization the key may read, the object is populated with `email_address` null.

    - `id: string`

      User identifier

    - `email_address: string or null`

      User's email address. Null when the user is no longer a member of an organization the key may read — `id` remains set so attribution is preserved. The messages endpoint does not resolve email addresses; this field is always null there.

  - `status: string`

    Session lifecycle state. One of `active`, `paused`, `archived`, or `failed` — the lifecycle states the owning product surface exposes — plus `pending`, a brief transient state that resolves before any transcript content exists. The list endpoint includes `pending`; the messages endpoint returns 404 for it. Deleted sessions are not returned on either endpoint. Treat unrecognized values as an unknown state rather than an error.

  - `tags: map[string]`

    The tags set on the session itself, as each tag key's text mapped to its value's text. Empty when the session has no tags, while it is in a project, or when its tags aren't served. It can also be empty for a session stored under a customer-managed key, or if the organization's data is kept for a limited time, so empty doesn't always mean that the session has no tags.

  - `updated_at: string`

    When the session was last modified (RFC 3339, UTC)

    format: date-time

  - `user: object or null`

    The user who owns the session. Null for sessions owned by an automated agent rather than a user. At most one of `user` and `agent_id` is set. For users no longer a member of an organization the key may read, the object is populated with `email_address` null.

    - `id: string`

      User identifier

    - `email_address: string or null`

      User's email address. Null when the user is no longer a member of an organization the key may read — `id` remains set so attribution is preserved. The messages endpoint does not resolve email addresses; this field is always null there.

- `next_page: string or null`

  Opaque page token; pass as `page` to retrieve the next page. Null when no rows exist after this page. Treat this value as opaque; do not parse or store it long-term, as the format may change without notice.

#### Example

```bash
curl https://api.anthropic.com/v1/compliance/apps/sessions/remote \
    -H 'anthropic-version: 2026-10-21' \
    -H "Authorization: Bearer $ANTHROPIC_COMPLIANCE_API_KEY"
```

##### Response (200)

```json
{
  "data": [
    {
      "id": "cse_01A0000000000000000000000",
      "organization_uuid": "00000000-0000-0000-0000-000000000000",
      "user": {
        "id": "user_01A0000000000000000000000",
        "email_address": "user@example.com"
      },
      "status": "active",
      "created_at": "2026-01-02T03:04:05.000000Z",
      "updated_at": "2026-01-02T03:04:05.000000Z",
      "product_surface": "cowork_remote",
      "claude_project_id": "claude_proj_01Nm7PqRsTuVwXyZaBcDeFgH",
      "scheduled_task_id": "trig_01A0000000000000000000000"
    }
  ],
  "next_page": "page_AAE..."
}
```

## Sessions › Remote › Messages

### Retrieve remote session messages

**GET** `/v1/compliance/apps/sessions/remote/{claude_remote_session_id}/messages`

Retrieve one remote session's transcript: user prompts, assistant
responses, and tool calls and results. Thinking blocks and images are
not included. Some notes for the assistant that Claude's apps add to a user's
message, without showing them to the user, are withheld: such a `text` block
is returned empty with `added_as_context: true`. Other added text is returned
in full.

For some products, a session is returned as the messages of the user's chat
instead. Message text that the product did not show the user is left out. See
`truncated` and `content_unavailable`. An entry can also stand for input
outside the chat, such as a task or a reaction. Of a voice call, only what was
saved to the chat is returned. Such a session can gain messages without its
`updated_at` changing, so read it again periodically.

Such a session can also hold the assistant's tool calls, whether or not the
user saw them. A call is an `assistant` entry with `tool_use` blocks, and has
the arguments that the assistant asked for, before any change by the user. Its
result is a `user` entry with `tool_result` blocks and `sent_by_user_id` null,
and can include sensitive data and other people's messages. A block whose
arguments or result are withheld has `truncated` true, and an `assistant`
entry with `content_unavailable` true can stand for withheld calls. Entries
with `role` `control` hold permission requests and answers. Calls and
approvals can be incomplete, and neither an `allow` nor a result proves that a
call ran.

Messages are returned oldest first by default; pass `order=desc` to
reverse. Pagination uses the same `page`/`next_page` scheme as the
list endpoint, with at most `limit` messages per page (default 100,
maximum 1000); keep paginating until `next_page` is null.
`tool_use_input_max_bytes` and `tool_result_max_bytes` cap how many
bytes of each tool-use input and each tool-result text item are
returned; a block shortened by either cap carries `truncated: true`.

The response embeds the session's metadata under `session` alongside
the paginated `data` array. On this endpoint `session.user.email_address`
and `session.started_by_user` are always null; read them from the list
endpoint instead.

Returns 404 while the session is still `pending`, for deleted sessions,
and for sessions outside the organizations the key may read. A
malformed session identifier returns 400.

Returns 403 with the `error_code` `organization_compliance_restricted` in
`error.details` when the session's organization, or the key's own
organization, has compliance settings that do not allow its remote
sessions to be read through the Compliance API. A retry does not help
until those settings change.

#### Path parameters

- `claude_remote_session_id: string`

  The remote session identifier (`cse_...`) to retrieve

#### Query parameters

- `limit: optional number`

  Maximum results (default: 100, max: 1000)

  default: 100, minimum: 1, maximum: 1000

- `order: optional "asc" or "desc"`

  Sort direction. `asc` (oldest-first) or `desc`.

  default: asc

  - `"asc"`

  - `"desc"`

- `page: optional string`

  Opaque pagination token from a previous response's `next_page` field. Pass this to retrieve the next page of results. Clients should treat this value as an opaque string and not attempt to parse or interpret its contents, as the format may change without notice.

- `tool_result_max_bytes: optional number`

  Truncate each text item inside a tool result to at most this many bytes (cut on a code-point boundary). Pass `-1` to request the server maximum. `0` is not a valid value.

  default: 10000, minimum: -1, maximum: 2147483647

- `tool_use_input_max_bytes: optional number`

  Truncate each tool-use input to at most this many bytes (cut on a code-point boundary so the result is valid UTF-8). Pass `-1` to request the server maximum. `0` is not a valid value.

  default: 10000, minimum: -1, maximum: 2147483647

#### Headers

- `"anthropic-version": string`

  The version of the Claude API to use. Send an available version on every request. A request that sends any other value, including an empty one, returns a 400 error. This endpoint treats a request that omits this header as version `2023-06-01`; some other Compliance API endpoints return a 400 error instead.

  See [API versions](https://platform.claude.com/docs/en/api/versioning?sdk=http) for the available versions.

- `"x-api-key": optional string`

#### Returns

- `data: array of object`

  Transcript turns for this page, ordered by transcript position. `created_at` is a commit timestamp and may tie or invert under concurrent writes; do not re-sort by it.

  - `id: string`

    Unique identifier for the message, e.g. `csev_abc123`

  - `content: array of Text or ToolUse or ToolResult or Control`

    Content blocks within the message

    - `Text object`

      Text content block.

      - `type: "text"`

        default: text

      - `added_as_context: boolean`

        True when the server recognized this text block, by its exact wording, as a note that a Claude app adds to a user's message for the assistant, and withheld it: `text` is then empty. The match is on the text alone, so it does not prove that an app wrote the block. False does not mean that the user typed the text: other added text, including some of the apps' notes, is exported in full. Always false on assistant messages.

        default: false

      - `text: string`

        Text content from the user or the assistant. Empty when the text is withheld: see `added_as_context`.

      - `truncated: boolean`

        True when `text` exceeded the server-defined maximum (approximately 1 MiB) and was shortened, or is Claude Code's placeholder for content too large to store. On a session that is returned as the messages of the user's chat, also true when part of the message is left out: for example its files, the words before an edit, or wording that an app added for the assistant. In such a `user` message, a paragraph that is exactly `[…]` can stand for words left out. Not every omission has one, and a user can type one, so read this field, not the mark. False does not show that the text is all that the assistant received.

        default: false

    - `ToolUse object`

      Tool invocation requested by the assistant.

      - `type: "tool_use"`

        default: tool_use

      - `id: string or null`

        Tool-use ID, e.g. 'toolu_01AbC...'

      - `input: string`

        Arguments passed to the tool, as a JSON-encoded string. May be shortened — see the `truncated` field

      - `name: string`

        Name of the tool invoked

      - `truncated: boolean`

        True when `input` was shortened. Pass `tool_use_input_max_bytes=-1` to request full content, subject to the server-side maximum. Also true when the arguments are withheld, whatever limit the request sets.

        default: false

    - `ToolResult object`

      Result returned by a tool invocation.

      - `type: "tool_result"`

        default: tool_result

      - `content: array of object`

        Text content returned by the tool. Non-text item types are omitted.

        - `type: "text"`

          default: text

        - `text: string`

          Text returned by the tool

      - `is_error: boolean`

        True when the tool reported an error

      - `name: string`

        Name of the tool that produced this result

      - `tool_use_id: string or null`

        ID of the tool_use block this result responds to

      - `truncated: boolean`

        True when one or more text items in `content` were shortened, or `content` is Claude Code's placeholder for content too large to store. Pass `tool_result_max_bytes=-1` to request the full content of shortened items, subject to the server-side maximum. Also true when the result is withheld, whatever limit the request sets.

        default: false

    - `Control object`

      A control event in a remote session, such as a permission request for a tool
      call, an answer to one, or a request about a tool call on the user's own computer.
      Carries identifiers and decisions only, not the tool's input or output. More
      values may be added to `subtype`, `decided_by`, `scope`, `reason`,
      `approval_basis`, `caller_permission_mode` and `code`.

      - `type: "control"`

        default: control

      - `approval_basis: string or null`

        For `remote_tool_call`: how the request was allowed. `attested` (the server matched the call to an approval from the user's Claude app), `carried` (it was sent as allowed on another basis, which does not show whether a person approved the call) or `ask` (it was not sent as allowed, which includes a request to decline a call or to say what became of it). Null when the server sent the request as the session wrote it; `decision` and `caller_permission_mode` are then null too.

      - `caller_permission_mode: string or null`

        For `remote_tool_call`: the permission mode that the server sent with the request, e.g. `default`, `plan` or `acceptEdits`. It can differ from the session's own. A session that bypasses permissions shows `auto` or a stricter mode.

      - `code: string or null`

        For `remote_tool_result`: why the server refused the request. `no_approval` (it found no approval that matches), `policy_refused` (a policy, setting or limit does not allow it), `trusted_device_required` (it did not confirm that the session is on a trusted device), `unbound` (it did not confirm that the session has a linked computer), `tool_host_no_live_grant`, `bind_surface` or `not_served` (it could not send the request by this route, and the session can have another), `serving_disabled` (it was not sending requests at the time, or the request was canceled), or `invalid_request` or `unsupported_protocol` (it could not read the request).

      - `decided_by: "none" or "service" or "user" or null`

        For `permission_response`: who answered. `user` (sent from the session owner's signed-in Claude app, which does not show that a person was present), `service` (Anthropic decided) or `none` (nobody answered). Null when not known.

        - `"none"`

        - `"service"`

        - `"user"`

      - `decision: "allow" or "deny" or null`

        For `permission_response`: `allow` or `deny`, or null when the server cannot tell what the answer decided. For `remote_tool_call`: `allow` when the request was sent as allowed, `deny` when the session reported that the call was declined, and otherwise null. Null on other events.

        - `"allow"`

        - `"deny"`

      - `host: string or null`

        For `remote_tool_call` and `remote_tool_result`: the name of the computer that the call was for, as the session reported it, or `unknown` on a `remote_tool_result` whose request named none.

      - `input_sha256: string or null`

        For `remote_tool_call`: a SHA-256 hash of the arguments sent with the request, in hexadecimal. Equal arguments have equal hashes. A request to say what became of a call may not have that call's arguments.

      - `reason: "error" or "expired" or "no_user_present" or 3 more or null`

        For `permission_response`: why the call was denied. `expired` (nobody answered in time), `no_user_present` (nobody was there to ask), `error` (the request could not be shown or answered), `policy` (a rule or setting refused the call), `stopped` (the turn was stopped) or `other`. Null on an allow, and when not known.

        - `"error"`

        - `"expired"`

        - `"no_user_present"`

        - `"other"`

        - `"policy"`

        - `"stopped"`

      - `replay: boolean or null`

        True on a copy of an earlier event. Null otherwise, or when not known.

      - `request_id: string or null`

        Identifier shared by a request and its answers. Null when not known or withheld.

      - `scope: "always" or "once" or "other" or 2 more or null`

        For `permission_response`: how far an allow reaches. `once` (this call), `session` (later calls of the tool in this session), `site` (later calls for one website), `always` (the user's other sessions too) or `other` (more than this call, in another way). Null on a deny, and when not known.

        - `"always"`

        - `"once"`

        - `"other"`

        - `"session"`

        - `"site"`

      - `subtype: string`

        `permission_request` (a request for permission to call a tool), `permission_response` (an answer to one), `remote_tool_call` (the server sent the user's computer a request to make a tool call, to decline it, or to say what became of it) or `remote_tool_result` (the server refused such a request). A call can have several of the last two, and none shows whether the computer ran it. A block with another value can have further fields. Keep it rather than treating it as an error.

      - `tool_name: string or null`

        Name of the tool the event concerns. On a `remote_tool_call`, it is the name on the computer, which can differ from the `tool_use` block's `name`. Null when not known or withheld.

      - `tool_use_id: string or null`

        ID of the `tool_use` block this event concerns, e.g. 'toolu_01AbC...'. That block may not be returned. Null when not known or withheld.

      - `truncated: boolean`

        Always false. Every content block has this field.

        default: false

  - `content_unavailable: boolean`

    True when the stored content could not be returned — it could not be decrypted, or it exceeded the server's per-event size bound. `content` is empty in that case; this distinguishes 'no content' from 'content withheld'. Also true on an entry that is not a message and stands in for stored records this endpoint does not return, and, on a session that is returned as the messages of the user's chat, on a message whose text is withheld and on an entry that stands for withheld tool calls.

    default: false

  - `created_at: string`

    When the message was recorded (RFC 3339, UTC)

    format: date-time

  - `delivery: PollEvent or SessionNotice or QueuedNotification or Unknown or null`

    Set on a message the session received outside its own turns, except as noted below; null on every other entry. This is the attribution for a delivered message: key on these fields, not on the message's first text line, which is written for people reading the transcript. An entry that holds several events has one text block per event; `delivery` describes the first event that names a sender. A delivered message whose content is withheld for size keeps its `delivery`. If its content could not be read, a `poll_event` has `delivery` null; other types carry only `type`, with every other field null, or, if stored before 2026-08-17 UTC, may have `delivery` null. Every value was recorded by the server when it delivered the message, never taken from the message text. More types may be added; treat a `type` you do not recognize as `unknown`.

    - `PollEvent object`

      An event delivered to the session, with or without a Poll tool call: another
      person's Slack message, another bot's post, a wake-up, or an event from a
      source the session subscribed to.

      - `type: "poll_event"`

        default: poll_event

      - `authority: "human_other" or "human_principal" or "peer_agent" or "world_event" or null`

        How the session treats the event, as the server classed it. It does not say who sent the event: a Claude session's Slack post is `world_event`. The values are `human_principal` (a person the server trusts to direct the session on its user's behalf), `human_other` (a person not treated as directing the session for this event), `peer_agent` (treated as another agent) and `world_event` (treated as something the session observed rather than was sent). Null when the server recorded none, or a class this version of the API does not list.

        - `"human_other"`

        - `"human_principal"`

        - `"peer_agent"`

        - `"world_event"`

      - `event_kind: string or null`

        What kind of event was delivered, for example `slack_message`.

      - `sender: SlackUser or SlackBot or SubscribedSource or 2 more or null`

        Who sent the event. Null when the server recorded no single sender: for example a wake-up, reactions from several people, or some bot posts.

        - `SlackUser object`

          A Slack user account: usually a person, though an app's bot user has one too.
          On an edit or deletion, it is the message's author.

          - `type: "slack_user"`

            default: slack_user

          - `user_id: string`

            The account's Slack user ID.

        - `SlackBot object`

          A bot on Slack.

          - `type: "slack_bot"`

            default: slack_bot

          - `bot_id: string`

            Its Slack ID.

        - `SubscribedSource object`

          A source the session subscribed to.

          - `type: "subscribed_source"`

            default: subscribed_source

          - `name: string`

            The source's name.

        - `Server object`

          The server itself sent the event.

          - `type: "server"`

            default: server

        - `Unknown object`

          A sender this version of the API does not describe yet.

          - `type: "unknown"`

            default: unknown

      - `sent_at: string or null`

        When the event was sent (RFC 3339, as the server recorded it): when the Slack message was posted, or when an event from a subscribed source was delivered. Null when the server recorded no time.

    - `SessionNotice object`

      A notice from another remote session or from the server.

      - `type: "session_notice"`

        default: session_notice

      - `notice_class: string or null`

        What kind of notice it is, for example `session_message`.

      - `sender_session_id: string or null`

        The sending remote session's identifier, prefixed `cse_`. Null when the server recorded no sender or the recorded sender is not a session identifier.

    - `QueuedNotification object`

      A notification placed in the session's notification queue, such as a
      pull-request comment, whether or not the session has read it.

      - `type: "queued_notification"`

        default: queued_notification

      - `origin: string or null`

        Where the notification came from, for example `github_webhook`.

      - `queued_at: string or null`

        When the notification was queued (RFC 3339, as the server recorded it). Null when the server recorded no time.

    - `Unknown object`

      A message delivered in a way this version of the API does not describe yet.

      - `type: "unknown"`

        default: unknown

  - `role: "assistant" or "control" or "user"`

    Entry role: `user`, `assistant`, or `control` for a control event, such as a permission request, an answer to one, or a request about a tool call on the user's own computer. A `control` entry can hold other blocks too.

    - `"assistant"`

    - `"control"`

    - `"user"`

  - `sent_by_user_id: string or null`

    Identifier of the human account that sent this turn on an agent-owned session. Often null on user-owned sessions, and null there does not mean that the session's `user` sent the turn. Can also be null on an agent-owned session, where several people may take part, when the turn cannot be attributed to one human account (for example, no sender was recorded). On an entry for a permission request or answer, set only where `decided_by` is `user`.

- `next_page: string or null`

  Opaque page token; pass as `page` to retrieve the next page. Null when no rows exist after this page. Treat this value as opaque; do not parse or store it long-term, as the format may change without notice.

- `session: object`

  Session metadata. `started_by_user`, `user.email_address`, `claude_project_id`, and `slack` are always null on this endpoint.

  - `id: string`

    Remote session identifier

  - `agent_id: string or null`

    Identifier of the automated agent that owns the session. Null for user-owned sessions. At most one of `user` and `agent_id` is set.

  - `claude_project_id: string or null`

    ID of the project the session is bound to, as the projects endpoints return it. Null when the session has no project binding.

  - `created_at: string`

    When the session was created (RFC 3339, UTC)

    format: date-time

  - `organization_uuid: string`

    UUID of the organization the session belongs to

  - `product_surface: string or null`

    The Claude product the session was created from. Currently `cowork_remote`, for Cowork sessions started on claude.ai web or mobile, `claude_tag`, for Claude Tag sessions started in Slack, `claude_in_slack_legacy`, for sessions of the earlier Claude in Slack app, and `claude_projects`, for the sessions of a project whose `is_coordinated` is true. More values will appear as other surfaces launch, so treat any unrecognized value as an unclassified surface rather than an error. Null for sessions created before this field was recorded, for surfaces that do not stamp it, and for unrecognized tag values.

  - `scheduled_task_id: string or null`

    ID of the scheduled task whose run started the session, prefixed `trig_`. The task may no longer exist. Null when no task is recorded, even if a task started or ran in the session.

  - `scheduled_task_trigger: "api" or "github_event" or "on_demand" or "scheduled" or null`

    What started the scheduled task's run that created the session: its schedule (`scheduled`), a GitHub event (`github_event`), a call to the task's endpoint (`api`) or a request to run it now (`on_demand`). More values may be added. Set only on sessions returned as the user's chat. Null when not known, and always on the list endpoint.

    - `"api"`

    - `"github_event"`

    - `"on_demand"`

    - `"scheduled"`

  - `slack: object or null`

    A Claude Tag session's Slack conversation: the thread, channel or direct message that the session serves now, or null while that is a thread with no first message yet; otherwise the most recent thread that it served; otherwise the whole channel that it was created for. A whole direct message is not named once its session stops serving it. Null for a session whose `product_surface` is not `claude_tag`, for every session while the list is not narrowed to the products that it serves, and where no conversation is recorded, so null does not show that the session served none. It can change, or become null, while the session exists, and that alone does not move `updated_at`. Always null on the messages endpoint.

    - `channel_id: string`

      Slack's identifier of the channel, e.g. `C0456EFGH`, or of the direct message, e.g. `D0789JKLM`.

    - `thread_id: string or null`

      Slack's identifier of the thread: the `ts` of its first message, e.g. `1700000000.000100`, which Slack and the Activity Feed name `thread_ts`. It is unique only within `channel_id`. Null when the conversation is a whole channel or direct message.

    - `workspace_id: string or null`

      Slack's identifier of the workspace, e.g. `T0123ABCD`, or of the Slack Enterprise Grid, e.g. `E0123ABCD`, where the conversation is recorded under the Grid and not one of its workspaces. Some older workspace identifiers also begin with `E`. Null when neither is recorded.

  - `started_by_user: object or null`

    The user who initiated an agent-owned session (for example, by mentioning Claude in Slack or via a scheduled trigger). Null for user-owned sessions — where the session's `user` started it — and for agent sessions with no human initiator. For initiators no longer a member of an organization the key may read, the object is populated with `email_address` null.

    - `id: string`

      User identifier

    - `email_address: string or null`

      User's email address. Null when the user is no longer a member of an organization the key may read — `id` remains set so attribution is preserved. The messages endpoint does not resolve email addresses; this field is always null there.

  - `status: string`

    Session lifecycle state. One of `active`, `paused`, `archived`, or `failed` — the lifecycle states the owning product surface exposes — plus `pending`, a brief transient state that resolves before any transcript content exists. The list endpoint includes `pending`; the messages endpoint returns 404 for it. Deleted sessions are not returned on either endpoint. Treat unrecognized values as an unknown state rather than an error.

  - `tags: map[string]`

    The tags set on the session itself, as each tag key's text mapped to its value's text. Empty when the session has no tags, while it is in a project, or when its tags aren't served. It can also be empty for a session stored under a customer-managed key, or if the organization's data is kept for a limited time, so empty doesn't always mean that the session has no tags.

  - `updated_at: string`

    When the session was last modified (RFC 3339, UTC)

    format: date-time

  - `user: object or null`

    The user who owns the session. Null for sessions owned by an automated agent rather than a user. At most one of `user` and `agent_id` is set. For users no longer a member of an organization the key may read, the object is populated with `email_address` null.

    - `id: string`

      User identifier

    - `email_address: string or null`

      User's email address. Null when the user is no longer a member of an organization the key may read — `id` remains set so attribution is preserved. The messages endpoint does not resolve email addresses; this field is always null there.

#### Example

```bash
curl https://api.anthropic.com/v1/compliance/apps/sessions/remote/$CLAUDE_REMOTE_SESSION_ID/messages \
    -H 'anthropic-version: 2026-10-21' \
    -H "Authorization: Bearer $ANTHROPIC_COMPLIANCE_API_KEY"
```

##### Response (200)

```json
{
  "data": [
    {
      "id": "id",
      "content": [
        {
          "added_as_context": true,
          "text": "text",
          "truncated": true,
          "type": "text"
        }
      ],
      "content_unavailable": true,
      "created_at": "2019-12-27T18:11:19.117Z",
      "delivery": {
        "authority": "human_other",
        "event_kind": "event_kind",
        "sender": {
          "type": "slack_user",
          "user_id": "user_id"
        },
        "sent_at": "sent_at",
        "type": "poll_event"
      },
      "role": "assistant",
      "sent_by_user_id": "sent_by_user_id"
    }
  ],
  "next_page": "next_page",
  "session": {
    "id": "id",
    "agent_id": "agent_id",
    "claude_project_id": "claude_project_id",
    "created_at": "2019-12-27T18:11:19.117Z",
    "organization_uuid": "organization_uuid",
    "product_surface": "product_surface",
    "scheduled_task_id": "scheduled_task_id",
    "scheduled_task_trigger": "api",
    "slack": {
      "channel_id": "channel_id",
      "thread_id": "thread_id",
      "workspace_id": "workspace_id"
    },
    "started_by_user": {
      "id": "id",
      "email_address": "email_address"
    },
    "status": "status",
    "tags": {
      "foo": "string"
    },
    "updated_at": "2019-12-27T18:11:19.117Z",
    "user": {
      "id": "id",
      "email_address": "email_address"
    }
  }
}
```