---
title: Settings
url: https://platform.claude.com/docs/en/api/compliance/organizations/settings
---

# Settings

## Get effective organization settings

**GET** `/v1/compliance/organizations/{organization_id}/settings`

Retrieve the effective settings for an organization.

Returns the settings currently in force for the given organization — the
enforced state after all policies are applied, which may differ from what
is configured in the admin console. Limits from a member's role are not
reflected. Settings an organization's
administrators cannot change (for example, ones controlled by Anthropic
policy or not available to the organization) are omitted from the list.
Settings that report a compliance arrangement with Anthropic are the
exception. The HIPAA compliance and Access Transparency settings are always
included. The API zero data retention setting is reported for Claude Console
organizations. The Claude Code zero data retention, customer-managed
encryption keys (CMEK) and US-only inference settings are reported for
Claude Enterprise organizations, as are the HIPAA configuration for Claude
Code and Cowork and the unified HIPAA configuration
(hipaa_full_configuration_enabled).
Each reports whether the arrangement is in place at the
organization level; a retention setting on an individual workspace is not
reflected.

The organization must belong to the API key's organization hierarchy;
unknown organizations and organizations outside the hierarchy return 404.
The verified_domains, identity_providers, organization_creation_blocked,
connector_domain_guard_enabled and centralized_management_enabled settings
describe the whole parent organization and are returned only to API keys
that are not restricted to a single organization. The
organization_creation_blocked and connector_domain_guard_enabled settings are
true only while the parent organization has a verified domain. The
compliance_api_logging_enabled setting reports whether compliance logging is
on for this organization, and is omitted on plans without the Compliance API.
The smart_reports_attribution_enabled setting can be omitted when the API key
was not created in the requested organization; its absence does not mean it is off.

### Path parameters

- `organization_id: string`

  The organization's UUID

### Headers

- `"anthropic-version": string`

  The version of the Claude API to use. Send an available version on every request. A request that sends any other value, including an empty one, returns a 400 error. This endpoint treats a request that omits this header as version `2023-06-01`; some other Compliance API endpoints return a 400 error instead.

  See [API versions](https://platform.claude.com/docs/en/api/versioning?sdk=http) for the available versions.

- `"x-api-key": optional string`

### Returns

- `type: optional "effective_organization_settings"`

  default: effective_organization_settings

- `api_keys: array of object`

  Compliance API keys configured for the organization hierarchy, ordered by creation time ascending. Key secret values are never included.

  - `type: optional "compliance_api_key"`

    default: compliance_api_key

  - `id: string`

    Unique identifier for the API key.

  - `created_at: string`

    When the key was created.

    format: date-time

  - `created_by_id: string or null`

    Identifier of the user who created the key, or null when the key was created by automation or its creator's account no longer exists.

  - `is_active: boolean`

    Whether the key is currently active. A deactivated key is listed for audit visibility but cannot authenticate requests.

  - `name: string`

    The name given to the API key when it was created.

  - `scopes: array of string`

    The permission scopes granted to the key.

  - `expires_at: optional string or null`

    When the key will stop authenticating, or null when the key does not expire.

    format: date-time

- `organization_id: string`

- `settings: array of Boolean or Integer or String or 11 more`

  - `Boolean object`

    A setting whose enforced value is a single true/false flag.

    The words in quotes after "Admin setting" are the setting's label in organization
    settings. Labels can change, and can differ between organizations.

    - `type: optional "boolean"`

      default: boolean

    - `name: "access_transparency_enabled" or "ai_powered_artifacts_enabled" or "analytics_api_enabled" or 134 more`

      - `"access_transparency_enabled"`

        Whether Access Transparency is on for the whole organization. When false, it can still be on for individual workspaces.

      - `"ai_powered_artifacts_enabled"`

        Whether artifacts can use Claude. Admin setting: "AI-powered artifacts".

      - `"analytics_api_enabled"`

        Whether the Analytics API is on. Admin setting: "Analytics API".

      - `"api_workbench_feedback_collection_enabled"`

        Whether members of a Claude Console organization can rate responses in the Workbench and share that feedback with Anthropic.

      - `"api_zero_data_retention_enabled"`

        Whether Anthropic has turned on zero data retention for the Claude Console organization. This value might not apply to workspaces that have their own retention setting.

      - `"artifact_app_full_access_enabled"`

        Whether artifacts installed as apps can ask members for full access to their computer.

      - `"artifact_app_permissions_enabled"`

        Whether artifacts installed as apps can ask members for permission to use desktop features, such as notifications and keyboard shortcuts.

      - `"artifact_connectors_enabled"`

        Whether artifacts can use connectors. Admin setting: "Enable artifact connectors".

      - `"artifact_external_sharing_enabled"`

        Whether members can share artifacts by public link. When false, an admin can still allow a public link for a single artifact. Admin setting: "External sharing".

      - `"artifact_install_as_app_enabled"`

        Whether members can install artifacts as apps in Claude Desktop.

      - `"artifact_motion_record_enabled"`

        Whether members can record their screen, camera, and microphone and add the recording to a Motion artifact. Admin setting: "Record in Motion".

      - `"artifact_organization_wide_sharing_enabled"`

        Whether members can share artifacts with the whole organization. Admin setting: "Organization-wide sharing".

      - `"artifact_outside_organization_invites_enabled"`

        Whether members can invite people outside the organization to an artifact by email. A separate setting controls invitations within the parent organization. Admin setting: "Email invitations outside your organization".

      - `"artifact_presence_enabled"`

        Whether people can see who is viewing an artifact. Admin setting: "Viewer activity".

      - `"artifact_publishing_enabled"`

        Whether members can create, edit, and share artifacts. When false, some existing artifacts and links still work. Admin setting: "Artifacts".

      - `"artifact_type_dashboards_enabled"`

        Whether members can create artifacts of Anthropic's built-in Data type, such as dashboards. Admin setting: "Data", under "Artifact types".

      - `"artifact_type_design_enabled"`

        Whether members can create artifacts of Anthropic's built-in Design type. For standalone Claude Design, see `claude_design_enabled`. Admin setting: "Design", under "Artifact types".

      - `"artifact_type_docs_enabled"`

        Whether members can create artifacts of Anthropic's built-in Docs type. Admin setting: "Docs", under "Artifact types".

      - `"artifact_type_motion_enabled"`

        Whether members can create artifacts of Anthropic's built-in Motion type. Admin setting: "Motion", under "Artifact types".

      - `"artifact_type_sheets_enabled"`

        Whether members can create artifacts of Anthropic's built-in Sheets type. Admin setting: "Sheets", under "Artifact types".

      - `"artifact_type_slides_enabled"`

        Whether members can create artifacts of Anthropic's built-in Slides type. Admin setting: "Slides", under "Artifact types".

      - `"artifact_type_whiteboard_enabled"`

        Whether members can create artifacts of Anthropic's built-in Whiteboard type. Admin setting: "Whiteboard", under "Artifact types".

      - `"ask_your_org_enabled"`

        Whether members can search across the organization's connected sources. Admin setting: "Ask your org", or the organization's own name for it.

      - `"browser_captcha_attempts_enabled"`

        Whether members can have Claude try to solve CAPTCHAs and other human verification challenges when it works in a browser.

      - `"browser_sign_in_code_lookup_enabled"`

        Whether members can have Claude find and use one-time sign-in codes when it works in a browser.

      - `"built_in_browser_data_import_enabled"`

        Whether members can import cookies and site data from other browsers into the built-in browser. Admin setting: "Import cookies from other browsers".

      - `"built_in_browser_enabled"`

        Whether Claude can use the built-in browser of the Claude desktop app to open websites. Admin setting: "Built-in browser".

      - `"centralized_management_enabled"`

        Whether the parent organization is enrolled in Centralized Management.

      - `"chat_cowork_unified_enabled"`

        Whether unified Chat and Cowork is on. Admin setting: "Chat and Cowork unified".

      - `"chat_enabled"`

        Whether members can use chat. This setting also controls whether they can use projects outside Cowork. Admin setting: "Chat".

      - `"claude_academy_inference_enabled"`

        Whether members can use Claude in Claude Academy. Admin setting: "Claude in Academy".

      - `"claude_ai_ccr_support_sharing_enabled"`

        Whether the Anthropic support access setting for Claude Code sessions is on.

      - `"claude_ai_chat_external_sharing_enabled"`

        Whether members can share chats with people outside the organization.

      - `"claude_ai_chat_org_sharing_enabled"`

        Whether members can share a chat with everyone in the organization, unless another restriction prevents it. Admin setting: "Share chats with everyone in your organization".

      - `"claude_ai_chat_sharing_enabled"`

        Whether members can share chats. Admin setting: "Share chats".

      - `"claude_ai_feedback_collection_enabled"`

        Whether members can rate Claude's responses and share that feedback with Anthropic. Admin setting: "Rate chats".

      - `"claude_ai_integration_sharing_enabled"`

        Whether members can share chats that use connectors. Admin setting: "Share chats that use connectors".

      - `"claude_ai_skill_plugins_scanning_enabled"`

        Whether skills and plugins are scanned for security concerns when they are uploaded. A member's own uploads are not scanned if their custom role does not include scanning.

      - `"claude_code_desktop_bypass_permissions_enabled"`

        A former admin setting for Claude Code's bypass permissions mode. False does not mean that the mode is blocked. To block it, set `permissions.disableBypassPermissionsMode` to `disable` in Claude Code's managed settings.

      - `"claude_code_desktop_enabled"`

        Whether members can use Claude Code in the Claude desktop app. Admin setting: "Desktop", for Claude Code.

      - `"claude_code_fast_mode_enabled"`

        Whether members can use fast mode in Claude Code. Admin setting: "Fast mode".

      - `"claude_code_managed_settings_group_based"`

        Whether groups of members have their own Claude Code managed settings, in place of one configuration for the organization.

      - `"claude_code_metrics_logging_enabled"`

        Whether Claude Code sends usage metrics for the organization's analytics. Admin setting: "Claude Code analytics".

      - `"claude_code_personal_environments_disabled"`

        Whether members are blocked from creating personal Anthropic-hosted environments for Claude Code and from starting cloud sessions or scheduled tasks in them. Admin setting: "Allow members to create personal environments". The value is true when that setting is off.

      - `"claude_code_remote_control_enabled"`

        Whether members can use claude.ai or the Claude mobile app to continue Claude Code sessions that run on their computer. Admin setting: "Remote Control".

      - `"claude_code_review_enabled"`

        Whether Claude can review the organization's pull requests through Code Review. When false, members can still start reviews from Claude Code. Admin setting: "Allow code review".

      - `"claude_code_review_tips_enabled"`

        Whether Claude adds tips about Code Review to pull requests. Admin setting: "Show tips on pull requests".

      - `"claude_code_routines_enabled"`

        Whether members can create scheduled and webhook-triggered tasks that run Claude Code in the cloud. Turning this setting off also turns off Cowork's scheduled tasks in the cloud. Claude Tag's scheduled tasks can still run. Admin setting: "Scheduled tasks".

      - `"claude_code_security_enabled"`

        Whether Claude Security is on. Admin setting: "Turn on for your organization", for Claude Security.

      - `"claude_code_trusted_devices_required"`

        Whether members must verify each new device before it can connect remotely to Claude on their computer. Admin setting: "Require trusted devices".

      - `"claude_code_web_enabled"`

        Whether members can use Claude Code in cloud sessions. Admin setting: "Cloud sessions".

      - `"claude_code_workflows_enabled"`

        Whether members can run dynamic workflows in Claude Code. Admin setting: "Dynamic workflows".

      - `"claude_data_certified_queries_enabled"`

        Whether the organization can certify Claude Data queries and artifacts as trusted. Before queries can be certified, an admin must also choose a plugin to store them. Claude can read the stored queries wherever that plugin is installed, even when this setting is false. Admin setting: "Certified queries", under "Data".

      - `"claude_data_live_sharing_enabled"`

        Whether an editor can let viewers in the organization run a Data artifact's queries with the editor's connector access. Those viewers can see the results without their own access to the data source. Access Transparency or organization-wide zero data retention might block this feature even when the setting is true. Admin setting: "Live sharing", under "Data".

      - `"claude_design_enabled"`

        Whether members can access the projects that they have in standalone Claude Design. For designs that are artifacts, see `artifact_type_design_enabled`. Admin setting: "Enable for your organization", for Claude Design.

      - `"claude_desktop_organization_required"`

        Whether members who also belong to another organization must switch to this one when they sign in to Claude Desktop. Device management or another organization's settings can prevent the switch. This setting does not stop people from signing in with another account. Admin setting: "Require this organization in Claude Desktop".

      - `"claude_enterprise_claude_code_zero_data_retention_enabled"`

        Whether zero data retention applies to Claude Code.

      - `"claude_for_apple_watch_enabled"`

        Whether members can use Claude for Apple Watch. Admin setting: "Claude for Apple Watch".

      - `"claude_in_chrome_enabled"`

        Whether members can use Claude in Chrome. Admin setting: "Claude in Chrome".

      - `"claude_in_slack_direct_messages_enabled"`

        Whether members can send direct messages to Claude Tag. Admin setting: "Allow direct messages", for Claude Tag.

      - `"claude_in_slack_enabled"`

        Whether members can use Claude Tag. Admin setting: "Claude Tag".

      - `"claude_in_slack_verified_domain_required"`

        Whether a member's Slack email address must be on a verified domain before they can connect Slack to their Claude account in this organization. Admin setting: "Restrict to your verified domains", for Claude Tag.

      - `"claude_science_auto_mode_enabled"`

        Whether members can use auto mode in the standalone Claude Science desktop app. In auto mode, Claude approves its own actions.

      - `"claude_science_custom_connectors_enabled"`

        Whether members can add custom connectors in the standalone Claude Science desktop app.

      - `"claude_science_custom_skills_enabled"`

        Whether members can add custom skills in the standalone Claude Science desktop app.

      - `"claude_science_enabled"`

        Whether the standalone Claude Science desktop app is on. Even when false, members might be able to use Claude Science in Claude.

      - `"claude_science_local_work_import_enabled"`

        Whether members can import Claude Science work into their account in the organization. This setting applies to work saved on their computer under another sign-in.

      - `"claude_science_managed_network_allowlist_enabled"`

        Whether the organization manages the network allowlist for the standalone Claude Science desktop app. If false, each member manages their own allowlist.

      - `"claude_science_memory_enabled"`

        Whether memory is on in the standalone Claude Science desktop app.

      - `"claude_science_modal_enabled"`

        Whether members can connect Modal cloud compute in the standalone Claude Science desktop app.

      - `"claude_science_scientific_model_endpoints_enabled"`

        Whether members can use scientific model endpoints in the standalone Claude Science desktop app.

      - `"claude_science_ssh_hosts_enabled"`

        Whether members can use SSH hosts with Claude Science.

      - `"cmek_enabled"`

        Whether the organization uses a customer-managed encryption key (CMEK). Admin setting: "Encryption keys".

      - `"code_execution_enabled"`

        Whether Claude can run code in the cloud and create files in chats. Cowork and Claude Code have their own settings. Admin setting: "Cloud code execution and file creation".

      - `"code_execution_network_egress_enabled"`

        Whether code that Claude runs in chats has network access. The value is false when code execution is off for chats, even if Cowork has network access. Admin setting: "Network access".

      - `"compliance_api_logging_enabled"`

        Whether the organization's activities are recorded for the Compliance API. Admin setting: "Compliance API".

      - `"computer_access_enabled"`

        Whether members can let Claude access their computer's files, apps, and browser from scheduled tasks, Claude on the web, or the Claude mobile apps. For Claude Code Remote Control, see `claude_code_remote_control_enabled`. Admin setting: "Computer access".

      - `"connector_domain_guard_enabled"`

        Whether only the enterprise's Claude accounts can connect a service by signing in to it with an email address on a verified domain. This restriction applies to supported connectors. Admin setting: "Restrict verified-domain connectors to your enterprise".

      - `"connector_file_downloads_enabled"`

        Whether members can get files from connectors.

      - `"connector_file_uploads_enabled"`

        Whether members can send files to connectors.

      - `"connector_requests_enabled"`

        Whether members can ask for connectors that the organization does not have. Admin setting: "Let members request connectors".

      - `"connector_tools_default_always_allow"`

        Whether members can choose "Always allow" for a connector tool. Even when false, connector tools can run without approval in some places, such as scheduled tasks. Some organizations do not have an admin switch for this setting. For Cowork and cloud sessions, see also `cowork_mcp_always_allow_enabled`.

      - `"content_redaction_enabled"`

        Whether content redaction applies to the organization. This does not mean that Claude removes sensitive data from conversations. Admins cannot change this setting directly. It depends on arrangements with Anthropic, such as the HIPAA configuration or organization-wide zero data retention.

      - `"cowork_act_without_asking_mode_enabled"`

        Whether members can let Claude act without asking for approval in Cowork. In unified Chat and Cowork, this setting applies to scheduled tasks and the built-in browser. Admin setting: "Allow 'Skip all approvals' mode".

      - `"cowork_auto_mode_enabled"`

        Whether members can let Claude approve its own actions after a safety check. This setting applies to Cowork and to unified Chat and Cowork. Admin setting: "Allow Auto mode".

      - `"cowork_enabled"`

        Whether members can use Cowork as a separate product. For unified Chat and Cowork, see `chat_cowork_unified_enabled`. Admin setting: "Enable for your organization", for Cowork.

      - `"cowork_live_artifacts_enabled"`

        Whether members can use and share Live Artifacts, which are pages that Cowork saves on a member's computer. Admin setting: "Live Artifacts in Cowork".

      - `"cowork_mcp_always_allow_enabled"`

        Whether members can choose "Always allow" for connector tools that can make changes. This setting applies to Cowork, cloud sessions, and unified Chat and Cowork. Even when false, scheduled tasks can run these tools without approval. Admin setting: "Allow 'Always allow' for connector tools".

      - `"cowork_otlp_export_configured"`

        Whether an OpenTelemetry endpoint is set for Cowork monitoring.

      - `"desktop_extension_allowlist_enabled"`

        Whether members can install only the desktop extensions on the organization's allowlist. Admin setting: "Desktop extension allowlist".

      - `"directory_sync_enabled"`

        Whether directory sync (SCIM) is on.

      - `"discoverability_enabled"`

        Whether people can find the organization by their email domain and either join or ask to join. `discoverable_domains` lists the eligible domains. Admin setting: "Discoverable", in the list of domains.

      - `"efficient_mode_enabled"`

        Whether efficient mode is on for unified Chat and Cowork.

      - `"email_updates_from_anthropic_enabled"`

        Whether the organization allows Anthropic to email its members about new features, tips, and offers. This setting does not apply to Owners and Primary Owners, or to other email, such as account notices and event invitations. The value does not reflect a member's own choice to unsubscribe. Admin setting: "Email updates from Anthropic".

      - `"frontier_data_use_enabled"`

        Whether the frontier services data use setting is on.

      - `"group_skill_sharing_enabled"`

        Whether members can share skills and plugins with groups.

      - `"hipaa_claude_code_cowork_restrictions_enabled"`

        Whether the HIPAA configuration also applies to Claude Code and Cowork in local mode.

      - `"hipaa_compliance_enabled"`

        Whether the organization has the HIPAA configuration. Admin setting: "HIPAA configuration".

      - `"hipaa_full_configuration_enabled"`

        Whether the HIPAA configuration also applies to unified Claude, Claude Code cloud sessions, and other cloud features. The value is false while zero data retention applies to Claude Code. Admin setting: "Unified HIPAA configuration".

      - `"inference_hooks_enabled"`

        Whether Inference hooks are allowed for the organization. To see whether prompts are inspected, check `inference_hooks_configuration`. Admin setting: "Allow for your organization", under "Inference hooks".

      - `"inline_visualizations_enabled"`

        Whether Claude can show interactive charts and diagrams in a conversation. Admin setting: "Inline visualizations".

      - `"invite_link_enabled"`

        Whether people can join with an invite link. Admin setting: "Invite link".

      - `"ip_allowlist_enabled"`

        Whether access is limited to the addresses in `ip_allowlist_ip_ranges`. Admin setting: "IP allowlist".

      - `"join_request_auto_approval_enabled"`

        Whether people can join without an admin's approval when a member invites them or when they find the organization. Admin setting: "New member approval".

      - `"location_metadata_enabled"`

        Whether Claude can use members' approximate location (city or region). Admin setting: "Location metadata".

      - `"managed_mobile_apps_enabled"`

        Whether the organization allows Claude for Intune. True does not mean that the app is set up. Admin setting: "Mobile app restriction".

      - `"member_invites_enabled"`

        Whether members can invite people by email. Admin setting: "Member invites".

      - `"member_usage_dashboard_visible"`

        Whether members can see their own spend by product, model, and skill. Admin setting: "Member analytics".

      - `"member_usage_ring_enabled"`

        Whether members see a ring in the chat and Cowork message box when they're close to their own usage or spend limit. The ring shows how much of that limit they've used. This setting doesn't apply to the mobile apps. Admin setting: "Usage ring in the message box".

      - `"memory_enabled"`

        Whether Claude remembers context from each member's own past chats. This setting does not apply to searching past chats. Admin setting: "Enable memory for your team".

      - `"office_agents_otlp_export_configured"`

        Whether an OpenTelemetry endpoint is set for Office agents monitoring.

      - `"org_wide_skill_sharing_enabled"`

        Whether members can share skills with the whole organization. If the response has `claude_ai_skill_publish_policy`, use that setting instead.

      - `"organization_creation_blocked"`

        Whether people with an email address on a verified domain are blocked from creating organizations, including personal accounts. Admin setting: "Restrict organization creation".

      - `"organization_instructions_configured"`

        Whether the organization has saved instructions for Claude that apply to every member. The response does not include the instructions. Admin setting: "Organization instructions".

      - `"product_feedback_enabled"`

        Whether the organization allows members to share product feedback with Anthropic and receive user research invitations. Even when true, feedback can be blocked for other reasons, such as a customer-managed encryption key. Admin setting: "Product feedback and research" in Claude Team and Enterprise, and "Product feedback" in the Claude Console. To see whether members can rate Claude's responses, check `claude_ai_feedback_collection_enabled`.

      - `"project_sharing_enabled"`

        Whether members can share projects. Admin setting: "Share projects".

      - `"public_mobile_apps_enabled"`

        Whether the organization allows Claude's mobile apps, such as Claude for iOS and Claude for Android. This value does not apply to Claude for Intune. Admin setting: "Mobile app restriction".

      - `"public_projects_enabled"`

        Whether members can share projects with everyone in the organization. Admin setting: "Public projects".

      - `"scim_welcome_email_enabled"`

        Whether members get a welcome email when directory sync adds them. Admin setting: "Send a welcome email to new members".

      - `"security_posture_page_enabled"`

        Whether the Security Center page in organization settings is on.

      - `"skill_sharing_enabled"`

        Whether members can share skills and plugins with specific people.

      - `"skills_enabled"`

        Whether members can use skills in Claude, and whether Claude Code can sync skills and plugins from Claude. When false, Claude Code can still use skills and plugins on a member's computer, and plugins can still work in some organizations.

      - `"skills_over_mcp_enabled"`

        Whether members can use the skills that connectors serve.

      - `"smart_reports_attribution_enabled"`

        Whether Smart Reports can show which member ran a session. Even when false, a name can appear in a report. The value can be true while Smart Reports are off, because it also applies to earlier reports. Admin setting: "Allow attribution to individual org members".

      - `"smart_reports_enabled"`

        Whether Smart Reports are on. These reports show how the organization uses Claude.

      - `"sso_claude_ai_enforced"`

        Whether single sign-on is required for Claude on every verified domain. Admin setting: "Require SSO for Claude".

      - `"sso_console_enforced"`

        Whether single sign-on is required for the Claude Console on every verified domain. Admin setting: "Require SSO for Console".

      - `"sso_enabled"`

        Whether single sign-on (SSO) is on. Admin setting: "Single sign-on (SSO)".

      - `"sso_seat_tier_assignment_enabled"`

        Whether members get their seat tier from their identity provider groups. Admin setting: "Assign seat tiers to IdP groups".

      - `"support_contact_always_include_admins_owners"`

        Whether admins and owners are automatically included among the members who can contact Anthropic's support team. Admin setting: "Always include admins and owners".

      - `"support_contacts_enabled"`

        Whether designated members can contact Anthropic's support team when the AI support agent cannot help. Admin setting: "Message the Anthropic team".

      - `"third_party_interactive_content_enabled"`

        Whether Claude can show maps, images, and other visual content from third-party services. Admin setting: "Interactive content".

      - `"us_only_inference_enabled"`

        Whether inference runs only in the United States. Admin setting: "US-only inference".

      - `"user_skill_creation_enabled"`

        Whether members can upload or create their own skills and plugins in Claude. This setting does not apply to Claude Code skills and plugins stored on a member's computer. Admin setting: "User-created skills".

      - `"voice_mode_enabled"`

        Whether the organization's setting for voice mode is on.

      - `"web_search_enabled"`

        Whether Claude can search the web in chat and Cowork. This setting does not apply to Claude Code. Admin setting: "Web search".

      - `"work_across_apps_enabled"`

        Whether Claude can share context between apps such as Excel and PowerPoint. Admin setting: "Let Claude work across apps".

    - `value: boolean`

  - `Integer object`

    A setting whose enforced value is a whole number; null means no limit
    or value is in force.

    - `type: optional "integer"`

      default: integer

    - `name: "account_session_duration_seconds" or "claude_code_managed_settings_version" or "claude_in_slack_session_retention_days" or "security_posture_comparison_window_days"`

      - `"account_session_duration_seconds"`

        The number of seconds after which members must sign in again. Admin setting: "Shortened session length".

      - `"claude_code_managed_settings_version"`

        The version number of the organization's Claude Code managed settings. The response does not include the managed settings themselves. Admin setting: "Managed settings".

      - `"claude_in_slack_session_retention_days"`

        The number of days without activity after which Claude Tag sessions can be deleted, even while Claude Tag is off. Some sessions are kept longer. The value is null while this setting is off. Admin setting: "Retention policy", for Claude Tag.

      - `"security_posture_comparison_window_days"`

        How many days of changes Security Center is set to show (7 or 30).

    - `value: number or null`

  - `String object`

    A setting whose enforced value is a single string; null means no value
    is configured.

    - `type: optional "string"`

      default: string

    - `name: "claude_code_default_worker_environment_id" or "claude_code_default_worker_pool_id" or "claude_code_review_level" or 4 more`

      - `"claude_code_default_worker_environment_id"`

        The ID of the default environment for Claude Code cloud sessions. Admin setting: "Default environment".

      - `"claude_code_default_worker_pool_id"`

        The ID of the default pool of self-hosted runners for Claude Code cloud sessions. Admin setting: "Default environment".

      - `"claude_code_review_level"`

        The default level for Claude's code reviews (`low`, `medium`, or `high`). It applies to repositories that do not have their own review level.

      - `"claude_data_certified_queries_plugin_id"`

        The ID of the plugin chosen to store the organization's Claude Data certified queries. The ID is returned even when certified queries are turned off or the plugin has been deleted. The value is null if no plugin is chosen or its ID was not recorded.

      - `"claude_in_chrome_default_site_policy"`

        Whether sites are allowed or blocked by default when Claude uses a browser. With `allow`, Claude can use all sites except those in `claude_in_chrome_blocked_sites`. With `block`, Claude can use only the sites in `claude_in_chrome_allowed_sites`. Admin setting: "Default for all sites".

      - `"claude_in_slack_access_mode"`

        Who can use Claude Tag: anyone in a connected workspace, such as Slack (`open`), members who linked their Claude account (`require_linked`), or members whose role allows it (`require_permission`).

      - `"code_execution_domain_allowlist_template"`

        Which domains code execution can reach in chats and Cowork. `custom` allows the domains in `code_execution_domain_allowlist`. `package_managers` allows those domains and package managers. `full_egress` allows all domains. The value is null while network access is off. Admin setting: "Domain allowlist".

    - `value: string or null`

  - `StringList object`

    A setting whose enforced value is a list of strings.

    - `type: optional "string_list"`

      default: string_list

    - `name: "allowed_invite_domains" or "claude_in_chrome_allowed_sites" or "claude_in_chrome_blocked_sites" or 5 more`

      - `"allowed_invite_domains"`

        The email domains allowed for invitations. Some Claude Console organizations can also invite people from other domains. Admin setting in Claude Team and Enterprise: "Allowed email domains".

      - `"claude_in_chrome_allowed_sites"`

        The sites that Claude's browsers can use while `claude_in_chrome_default_site_policy` is `block`. Admin setting: "Allowed sites".

      - `"claude_in_chrome_blocked_sites"`

        The sites that Claude's browsers cannot use. `claude_in_chrome_default_site_policy` can block other sites too. Admin setting: "Blocked sites".

      - `"code_execution_domain_allowlist"`

        The domains that admins added to the allowlist for code execution in chats and Cowork. This list is empty while network access is off. Admin setting: "Additional allowed domains".

      - `"disabled_admin_request_types"`

        The kinds of request that members cannot send to their admins, such as `enable_connector`.

      - `"discoverable_domains"`

        The email domains whose users can find the organization. These users can join or ask to join. Admin setting: "Discoverable", in the list of domains.

      - `"ip_allowlist_ip_ranges"`

        The IP addresses and ranges that can access the organization. Empty while the allowlist is off. Admin setting: "IP allowlist".

      - `"support_contact_designated_groups"`

        The IDs of the groups whose members can contact Anthropic's support team. Admin setting: "Message the Anthropic team".

    - `value: array of string`

  - `ProvisioningMode object`

    How organization members are provisioned, resolved to the enforced mode.

    A configured mode is reported only while the mechanism that enforces it is
    active: just-in-time modes require single sign-on to be enabled, and SCIM
    modes require directory sync to be enabled. Otherwise `login_only` is
    reported, regardless of any stored configuration.

    - `type: optional "provisioning_mode"`

      default: provisioning_mode

    - `value: "jit_advanced" or "jit_permissive" or "login_only" or 2 more`

      How organization members are provisioned under SSO.

      - `"jit_advanced"`

      - `"jit_permissive"`

      - `"login_only"`

      - `"scim_advanced"`

      - `"scim_permissive"`

    - `name: optional "sso_provisioning_mode"`

      default: sso_provisioning_mode

  - `SkillPublishPolicy object`

    What happens when a member publishes a skill or plugin to the organization:
    `open` publishes it without review, `review` holds it for an administrator's
    approval, and `off` refuses it. A member's role can limit this further. Admin
    setting: "Publishing".

    - `type: optional "skill_publish_policy"`

      default: skill_publish_policy

    - `value: "off" or "open" or "review"`

      - `"off"`

      - `"open"`

      - `"review"`

    - `name: optional "claude_ai_skill_publish_policy"`

      default: claude_ai_skill_publish_policy

  - `CoworkOtlpContentCapture object`

    The kinds of content that Cowork's OpenTelemetry export may include. An empty
    list means none. Null means the organization has not saved a list, so each device's
    own configuration decides, or Cowork's default where a device has none.
    `assistantResponses` is always listed when `userPrompts` is.

    - `type: optional "cowork_otlp_content_capture"`

      default: cowork_otlp_content_capture

    - `value: array of "assistantResponses" or "rawApiBodies" or "toolContent" or 2 more or null`

      - `"assistantResponses"`

      - `"rawApiBodies"`

      - `"toolContent"`

      - `"toolDetails"`

      - `"userPrompts"`

    - `name: optional "cowork_otlp_content_capture"`

      default: cowork_otlp_content_capture

  - `DataRetention object`

    The data retention periods in force, keyed by the type of data they
    apply to.

    A key of `all` covers every data type and is exclusive: when present it
    is the only key. A missing key means no organization-level
    administrator-configured retention period is in force for that data type;
    Anthropic's service defaults may still apply.

    - `type: optional "data_retention"`

      default: data_retention

    - `value: map[Fixed or Indefinite]`

      - `Fixed object`

        A fixed retention window measured from each item's last activity.

        - `type: optional "fixed"`

          default: fixed

        - `duration: number`

        - `timescale: "day" or "month"`

          - `"day"`

          - `"month"`

      - `Indefinite object`

        An indefinite retention period: data is kept with no time limit.

        - `type: optional "indefinite"`

          default: indefinite

    - `name: optional "data_retention_periods"`

      default: data_retention_periods

  - `InferenceHooksConfiguration object`

    The organization's Inference hooks configuration. Present only while
    `inference_hooks_enabled` is true and an endpoint has been saved. When it is
    absent, no prompt is inspected.

    - `type: optional "inference_hooks_configuration"`

      default: inference_hooks_configuration

    - `value: object`

      How Inference hooks inspect the organization's prompts. Roles excluded from
      inspection are not reflected here. The endpoint address, request headers,
      signing secret and blocked prompt message are never included.

      - `circuit_breaker_tripped: boolean`

        Whether repeated endpoint failures have paused calls to the endpoint. While true, each prompt that would be inspected is handled as one that got no verdict.

      - `deny_message_enabled: boolean`

        Whether the blocked prompt message is turned on. When on, the administrator's message, or a default when none is configured, is added to the error shown for a denied request.

      - `enabled: boolean`

        Whether the organization's endpoint is asked for verdicts. Prompts are inspected only while `validate_prompts` is also true. False while the circuit breaker is tripped.

      - `fail_mode: "fail_closed" or "fail_open"`

        Whether a request that gets no verdict is allowed (`fail_open`) or blocked (`fail_closed`).

        - `"fail_closed"`

        - `"fail_open"`

      - `prompt_verdict_timeout_ms: number`

        The longest wait for a verdict on a prompt, in milliseconds.

      - `rbac_inclusion_enabled: boolean`

        Whether only members of selected custom roles are inspected. While true, requests not tied to a member, such as those made with an API key, are not inspected.

      - `rollout_percentage: number`

        The percentage of requests that are inspected, from 0 to 100.

      - `shadow_mode: boolean`

        Whether verdicts are only recorded. While true, requests are never blocked, whatever `fail_mode` says.

      - `validate_prompts: boolean`

        Whether prompts are inspected while `enabled` is true.

      - `validate_tool_calls: boolean`

        Whether the tool calls of an inspected request also wait for a verdict before they run. False while `validate_prompts` is false.

    - `name: optional "inference_hooks_configuration"`

      default: inference_hooks_configuration

  - `PurviewBlockedSensitivityLabels object`

    The organization's own list of blocked Microsoft Purview sensitivity labels.
    Labels blocked for the same tenant in another way, such as by another organization,
    are not included. Where label blocking is not available, listed labels may not be
    blocked.

    - `type: optional "purview_blocked_sensitivity_labels"`

      default: purview_blocked_sensitivity_labels

    - `value: array of object`

      - `entra_tenant_id: string`

        The ID of the Microsoft Entra tenant that the label belongs to.

      - `label_id: string`

        The label's ID in Microsoft Purview.

    - `name: optional "purview_blocked_sensitivity_labels"`

      default: purview_blocked_sensitivity_labels

  - `VerifiedDomains object`

    The domains verified for the organization's parent organization. The
    same for every organization under that parent, and returned only to API
    keys that are not restricted to a single organization.

    - `type: optional "verified_domains"`

      default: verified_domains

    - `value: array of object`

      - `domain: string`

        The verified domain name.

      - `idp_connection_ids: array of string`

        IDs of the IdP connections this domain routes single sign-on to, in the order they were added to the domain. Each matches an `id` in the identity_providers setting, and can be used only while its single sign-on is enabled. Empty if the domain routes to none.

      - `sso_claude_ai_enforced: boolean`

        Whether single sign-on is required to sign in to Claude.ai with an email address on this domain.

      - `sso_console_enforced: boolean`

        Whether single sign-on is required to sign in to the Claude Console with an email address on this domain.

    - `name: optional "verified_domains"`

      default: verified_domains

  - `IdentityProviders object`

    The IdP connections of the organization's parent organization, oldest
    first. The same for every organization under that parent, and returned
    only to API keys that are not restricted to a single organization.

    - `type: optional "identity_providers"`

      default: identity_providers

    - `value: array of object`

      - `id: string`

        Unique identifier for the IdP connection.

      - `directory_sync_enabled: boolean`

        Whether directory sync through this IdP connection is enabled.

      - `shown_at_sign_in: boolean`

        Whether the sign-in page lists this IdP connection while its single sign-on is enabled. When false, people can still sign in by starting from the identity provider.

      - `sso_enabled: boolean`

        Whether single sign-on through this IdP connection is enabled.

      - `sso_restricted_to_scim_directory_members: boolean`

        Whether sign-in with this IdP connection is limited to the people its SCIM directory lists as active, apart from primary owners and parent organization owners.

    - `name: optional "identity_providers"`

      default: identity_providers

  - `DefaultModel object`

    The organization-wide default model. A custom role's own default replaces it for
    that role's members, and efficient mode or the model router replaces it in unified
    Chat and Cowork. Even when the default is enforced, the model and effort level that
    a member starts with can also depend on the product and on other settings. Omitted
    when there is no single organization-wide default or it is not a publicly available
    model.

    - `type: optional "default_model"`

      default: default_model

    - `value: object`

      The model and effort level that new conversations start with.

      - `api_name: string or null`

        The default model, or null when the organization uses the model Anthropic recommends.

      - `effort_level: "high" or "low" or "max" or 2 more or null`

        The effort level set for the default model, or null when the model's own default applies.

        - `"high"`

        - `"low"`

        - `"max"`

        - `"medium"`

        - `"xhigh"`

      - `effort_level_enforced: boolean`

        Whether `effort_level` applies to new conversations that use the default model, even if the member previously chose a different level.

      - `enforced: boolean`

        Whether the default model applies to new conversations even for members who chose another model before.

    - `name: optional "default_model"`

      default: default_model

  - `ModelAccess object`

    The organization-wide access setting for each model that is publicly available
    without separate approval. What a member can use also depends on their custom
    roles, on offers the organization redeemed, and on efficient mode and the model
    router in unified Chat and Cowork. Members who have the model router turned on can
    use some models in Chat and Cowork at any effort level, even if this setting turns
    those models off or limits their effort. Other products and features can have
    similar exceptions.

    - `type: optional "model_access"`

      default: model_access

    - `value: array of object`

      - `api_name: string`

        The model.

      - `enabled: boolean`

        Whether the model is turned on for the organization.

      - `max_effort_level: "high" or "low" or "max" or 2 more or null`

        The organization-wide limit on the effort level for the model, or null when none is set.

        - `"high"`

        - `"low"`

        - `"max"`

        - `"medium"`

        - `"xhigh"`

    - `name: optional "model_access"`

      default: model_access

### Example

```bash
curl https://api.anthropic.com/v1/compliance/organizations/$ORGANIZATION_ID/settings \
    -H 'anthropic-version: 2026-10-21' \
    -H "Authorization: Bearer $ANTHROPIC_COMPLIANCE_API_KEY"
```

#### Response (200)

```json
{
  "api_keys": [
    {
      "id": "id",
      "created_at": "2019-12-27T18:11:19.117Z",
      "created_by_id": "created_by_id",
      "is_active": true,
      "name": "name",
      "scopes": [
        "string"
      ],
      "expires_at": "2019-12-27T18:11:19.117Z",
      "type": "compliance_api_key"
    }
  ],
  "organization_id": "organization_id",
  "settings": [
    {
      "name": "access_transparency_enabled",
      "value": true,
      "type": "boolean"
    }
  ],
  "type": "effective_organization_settings"
}
```

## Domain types

### Setting Retrieve Response

- `SettingRetrieveResponse object`

  The resolved settings in force for one organization at read time.

  Settings appear at most once each, in a fixed relative order, and values
  reflect the enforced state. Limits from a member's role are not reflected.
  A setting the organization's administrators
  cannot change — for example, one controlled by Anthropic policy or not
  available to the organization — is omitted from the list. Settings that
  report a compliance arrangement with Anthropic are the exception. The HIPAA
  compliance and Access Transparency settings are always included. The API
  zero data retention setting is reported for Claude Console organizations.
  The Claude Code zero data retention, customer-managed encryption keys (CMEK)
  and US-only inference settings are reported for Claude Enterprise
  organizations, as are the HIPAA configuration for Claude Code and Cowork and
  the unified HIPAA configuration (hipaa_full_configuration_enabled).
  Each reports whether the arrangement is in place at the organization level;
  a retention setting on an individual workspace is not reflected.

  The smart_reports_attribution_enabled setting can also be omitted when the API key
  was not created in the requested organization; its absence does not mean it is off.

  - `type: optional "effective_organization_settings"`

    default: effective_organization_settings

  - `api_keys: array of object`

    Compliance API keys configured for the organization hierarchy, ordered by creation time ascending. Key secret values are never included.

    - `type: optional "compliance_api_key"`

      default: compliance_api_key

    - `id: string`

      Unique identifier for the API key.

    - `created_at: string`

      When the key was created.

      format: date-time

    - `created_by_id: string or null`

      Identifier of the user who created the key, or null when the key was created by automation or its creator's account no longer exists.

    - `is_active: boolean`

      Whether the key is currently active. A deactivated key is listed for audit visibility but cannot authenticate requests.

    - `name: string`

      The name given to the API key when it was created.

    - `scopes: array of string`

      The permission scopes granted to the key.

    - `expires_at: optional string or null`

      When the key will stop authenticating, or null when the key does not expire.

      format: date-time

  - `organization_id: string`

  - `settings: array of Boolean or Integer or String or 11 more`

    - `Boolean object`

      A setting whose enforced value is a single true/false flag.

      The words in quotes after "Admin setting" are the setting's label in organization
      settings. Labels can change, and can differ between organizations.

      - `type: optional "boolean"`

        default: boolean

      - `name: "access_transparency_enabled" or "ai_powered_artifacts_enabled" or "analytics_api_enabled" or 134 more`

        - `"access_transparency_enabled"`

          Whether Access Transparency is on for the whole organization. When false, it can still be on for individual workspaces.

        - `"ai_powered_artifacts_enabled"`

          Whether artifacts can use Claude. Admin setting: "AI-powered artifacts".

        - `"analytics_api_enabled"`

          Whether the Analytics API is on. Admin setting: "Analytics API".

        - `"api_workbench_feedback_collection_enabled"`

          Whether members of a Claude Console organization can rate responses in the Workbench and share that feedback with Anthropic.

        - `"api_zero_data_retention_enabled"`

          Whether Anthropic has turned on zero data retention for the Claude Console organization. This value might not apply to workspaces that have their own retention setting.

        - `"artifact_app_full_access_enabled"`

          Whether artifacts installed as apps can ask members for full access to their computer.

        - `"artifact_app_permissions_enabled"`

          Whether artifacts installed as apps can ask members for permission to use desktop features, such as notifications and keyboard shortcuts.

        - `"artifact_connectors_enabled"`

          Whether artifacts can use connectors. Admin setting: "Enable artifact connectors".

        - `"artifact_external_sharing_enabled"`

          Whether members can share artifacts by public link. When false, an admin can still allow a public link for a single artifact. Admin setting: "External sharing".

        - `"artifact_install_as_app_enabled"`

          Whether members can install artifacts as apps in Claude Desktop.

        - `"artifact_motion_record_enabled"`

          Whether members can record their screen, camera, and microphone and add the recording to a Motion artifact. Admin setting: "Record in Motion".

        - `"artifact_organization_wide_sharing_enabled"`

          Whether members can share artifacts with the whole organization. Admin setting: "Organization-wide sharing".

        - `"artifact_outside_organization_invites_enabled"`

          Whether members can invite people outside the organization to an artifact by email. A separate setting controls invitations within the parent organization. Admin setting: "Email invitations outside your organization".

        - `"artifact_presence_enabled"`

          Whether people can see who is viewing an artifact. Admin setting: "Viewer activity".

        - `"artifact_publishing_enabled"`

          Whether members can create, edit, and share artifacts. When false, some existing artifacts and links still work. Admin setting: "Artifacts".

        - `"artifact_type_dashboards_enabled"`

          Whether members can create artifacts of Anthropic's built-in Data type, such as dashboards. Admin setting: "Data", under "Artifact types".

        - `"artifact_type_design_enabled"`

          Whether members can create artifacts of Anthropic's built-in Design type. For standalone Claude Design, see `claude_design_enabled`. Admin setting: "Design", under "Artifact types".

        - `"artifact_type_docs_enabled"`

          Whether members can create artifacts of Anthropic's built-in Docs type. Admin setting: "Docs", under "Artifact types".

        - `"artifact_type_motion_enabled"`

          Whether members can create artifacts of Anthropic's built-in Motion type. Admin setting: "Motion", under "Artifact types".

        - `"artifact_type_sheets_enabled"`

          Whether members can create artifacts of Anthropic's built-in Sheets type. Admin setting: "Sheets", under "Artifact types".

        - `"artifact_type_slides_enabled"`

          Whether members can create artifacts of Anthropic's built-in Slides type. Admin setting: "Slides", under "Artifact types".

        - `"artifact_type_whiteboard_enabled"`

          Whether members can create artifacts of Anthropic's built-in Whiteboard type. Admin setting: "Whiteboard", under "Artifact types".

        - `"ask_your_org_enabled"`

          Whether members can search across the organization's connected sources. Admin setting: "Ask your org", or the organization's own name for it.

        - `"browser_captcha_attempts_enabled"`

          Whether members can have Claude try to solve CAPTCHAs and other human verification challenges when it works in a browser.

        - `"browser_sign_in_code_lookup_enabled"`

          Whether members can have Claude find and use one-time sign-in codes when it works in a browser.

        - `"built_in_browser_data_import_enabled"`

          Whether members can import cookies and site data from other browsers into the built-in browser. Admin setting: "Import cookies from other browsers".

        - `"built_in_browser_enabled"`

          Whether Claude can use the built-in browser of the Claude desktop app to open websites. Admin setting: "Built-in browser".

        - `"centralized_management_enabled"`

          Whether the parent organization is enrolled in Centralized Management.

        - `"chat_cowork_unified_enabled"`

          Whether unified Chat and Cowork is on. Admin setting: "Chat and Cowork unified".

        - `"chat_enabled"`

          Whether members can use chat. This setting also controls whether they can use projects outside Cowork. Admin setting: "Chat".

        - `"claude_academy_inference_enabled"`

          Whether members can use Claude in Claude Academy. Admin setting: "Claude in Academy".

        - `"claude_ai_ccr_support_sharing_enabled"`

          Whether the Anthropic support access setting for Claude Code sessions is on.

        - `"claude_ai_chat_external_sharing_enabled"`

          Whether members can share chats with people outside the organization.

        - `"claude_ai_chat_org_sharing_enabled"`

          Whether members can share a chat with everyone in the organization, unless another restriction prevents it. Admin setting: "Share chats with everyone in your organization".

        - `"claude_ai_chat_sharing_enabled"`

          Whether members can share chats. Admin setting: "Share chats".

        - `"claude_ai_feedback_collection_enabled"`

          Whether members can rate Claude's responses and share that feedback with Anthropic. Admin setting: "Rate chats".

        - `"claude_ai_integration_sharing_enabled"`

          Whether members can share chats that use connectors. Admin setting: "Share chats that use connectors".

        - `"claude_ai_skill_plugins_scanning_enabled"`

          Whether skills and plugins are scanned for security concerns when they are uploaded. A member's own uploads are not scanned if their custom role does not include scanning.

        - `"claude_code_desktop_bypass_permissions_enabled"`

          A former admin setting for Claude Code's bypass permissions mode. False does not mean that the mode is blocked. To block it, set `permissions.disableBypassPermissionsMode` to `disable` in Claude Code's managed settings.

        - `"claude_code_desktop_enabled"`

          Whether members can use Claude Code in the Claude desktop app. Admin setting: "Desktop", for Claude Code.

        - `"claude_code_fast_mode_enabled"`

          Whether members can use fast mode in Claude Code. Admin setting: "Fast mode".

        - `"claude_code_managed_settings_group_based"`

          Whether groups of members have their own Claude Code managed settings, in place of one configuration for the organization.

        - `"claude_code_metrics_logging_enabled"`

          Whether Claude Code sends usage metrics for the organization's analytics. Admin setting: "Claude Code analytics".

        - `"claude_code_personal_environments_disabled"`

          Whether members are blocked from creating personal Anthropic-hosted environments for Claude Code and from starting cloud sessions or scheduled tasks in them. Admin setting: "Allow members to create personal environments". The value is true when that setting is off.

        - `"claude_code_remote_control_enabled"`

          Whether members can use claude.ai or the Claude mobile app to continue Claude Code sessions that run on their computer. Admin setting: "Remote Control".

        - `"claude_code_review_enabled"`

          Whether Claude can review the organization's pull requests through Code Review. When false, members can still start reviews from Claude Code. Admin setting: "Allow code review".

        - `"claude_code_review_tips_enabled"`

          Whether Claude adds tips about Code Review to pull requests. Admin setting: "Show tips on pull requests".

        - `"claude_code_routines_enabled"`

          Whether members can create scheduled and webhook-triggered tasks that run Claude Code in the cloud. Turning this setting off also turns off Cowork's scheduled tasks in the cloud. Claude Tag's scheduled tasks can still run. Admin setting: "Scheduled tasks".

        - `"claude_code_security_enabled"`

          Whether Claude Security is on. Admin setting: "Turn on for your organization", for Claude Security.

        - `"claude_code_trusted_devices_required"`

          Whether members must verify each new device before it can connect remotely to Claude on their computer. Admin setting: "Require trusted devices".

        - `"claude_code_web_enabled"`

          Whether members can use Claude Code in cloud sessions. Admin setting: "Cloud sessions".

        - `"claude_code_workflows_enabled"`

          Whether members can run dynamic workflows in Claude Code. Admin setting: "Dynamic workflows".

        - `"claude_data_certified_queries_enabled"`

          Whether the organization can certify Claude Data queries and artifacts as trusted. Before queries can be certified, an admin must also choose a plugin to store them. Claude can read the stored queries wherever that plugin is installed, even when this setting is false. Admin setting: "Certified queries", under "Data".

        - `"claude_data_live_sharing_enabled"`

          Whether an editor can let viewers in the organization run a Data artifact's queries with the editor's connector access. Those viewers can see the results without their own access to the data source. Access Transparency or organization-wide zero data retention might block this feature even when the setting is true. Admin setting: "Live sharing", under "Data".

        - `"claude_design_enabled"`

          Whether members can access the projects that they have in standalone Claude Design. For designs that are artifacts, see `artifact_type_design_enabled`. Admin setting: "Enable for your organization", for Claude Design.

        - `"claude_desktop_organization_required"`

          Whether members who also belong to another organization must switch to this one when they sign in to Claude Desktop. Device management or another organization's settings can prevent the switch. This setting does not stop people from signing in with another account. Admin setting: "Require this organization in Claude Desktop".

        - `"claude_enterprise_claude_code_zero_data_retention_enabled"`

          Whether zero data retention applies to Claude Code.

        - `"claude_for_apple_watch_enabled"`

          Whether members can use Claude for Apple Watch. Admin setting: "Claude for Apple Watch".

        - `"claude_in_chrome_enabled"`

          Whether members can use Claude in Chrome. Admin setting: "Claude in Chrome".

        - `"claude_in_slack_direct_messages_enabled"`

          Whether members can send direct messages to Claude Tag. Admin setting: "Allow direct messages", for Claude Tag.

        - `"claude_in_slack_enabled"`

          Whether members can use Claude Tag. Admin setting: "Claude Tag".

        - `"claude_in_slack_verified_domain_required"`

          Whether a member's Slack email address must be on a verified domain before they can connect Slack to their Claude account in this organization. Admin setting: "Restrict to your verified domains", for Claude Tag.

        - `"claude_science_auto_mode_enabled"`

          Whether members can use auto mode in the standalone Claude Science desktop app. In auto mode, Claude approves its own actions.

        - `"claude_science_custom_connectors_enabled"`

          Whether members can add custom connectors in the standalone Claude Science desktop app.

        - `"claude_science_custom_skills_enabled"`

          Whether members can add custom skills in the standalone Claude Science desktop app.

        - `"claude_science_enabled"`

          Whether the standalone Claude Science desktop app is on. Even when false, members might be able to use Claude Science in Claude.

        - `"claude_science_local_work_import_enabled"`

          Whether members can import Claude Science work into their account in the organization. This setting applies to work saved on their computer under another sign-in.

        - `"claude_science_managed_network_allowlist_enabled"`

          Whether the organization manages the network allowlist for the standalone Claude Science desktop app. If false, each member manages their own allowlist.

        - `"claude_science_memory_enabled"`

          Whether memory is on in the standalone Claude Science desktop app.

        - `"claude_science_modal_enabled"`

          Whether members can connect Modal cloud compute in the standalone Claude Science desktop app.

        - `"claude_science_scientific_model_endpoints_enabled"`

          Whether members can use scientific model endpoints in the standalone Claude Science desktop app.

        - `"claude_science_ssh_hosts_enabled"`

          Whether members can use SSH hosts with Claude Science.

        - `"cmek_enabled"`

          Whether the organization uses a customer-managed encryption key (CMEK). Admin setting: "Encryption keys".

        - `"code_execution_enabled"`

          Whether Claude can run code in the cloud and create files in chats. Cowork and Claude Code have their own settings. Admin setting: "Cloud code execution and file creation".

        - `"code_execution_network_egress_enabled"`

          Whether code that Claude runs in chats has network access. The value is false when code execution is off for chats, even if Cowork has network access. Admin setting: "Network access".

        - `"compliance_api_logging_enabled"`

          Whether the organization's activities are recorded for the Compliance API. Admin setting: "Compliance API".

        - `"computer_access_enabled"`

          Whether members can let Claude access their computer's files, apps, and browser from scheduled tasks, Claude on the web, or the Claude mobile apps. For Claude Code Remote Control, see `claude_code_remote_control_enabled`. Admin setting: "Computer access".

        - `"connector_domain_guard_enabled"`

          Whether only the enterprise's Claude accounts can connect a service by signing in to it with an email address on a verified domain. This restriction applies to supported connectors. Admin setting: "Restrict verified-domain connectors to your enterprise".

        - `"connector_file_downloads_enabled"`

          Whether members can get files from connectors.

        - `"connector_file_uploads_enabled"`

          Whether members can send files to connectors.

        - `"connector_requests_enabled"`

          Whether members can ask for connectors that the organization does not have. Admin setting: "Let members request connectors".

        - `"connector_tools_default_always_allow"`

          Whether members can choose "Always allow" for a connector tool. Even when false, connector tools can run without approval in some places, such as scheduled tasks. Some organizations do not have an admin switch for this setting. For Cowork and cloud sessions, see also `cowork_mcp_always_allow_enabled`.

        - `"content_redaction_enabled"`

          Whether content redaction applies to the organization. This does not mean that Claude removes sensitive data from conversations. Admins cannot change this setting directly. It depends on arrangements with Anthropic, such as the HIPAA configuration or organization-wide zero data retention.

        - `"cowork_act_without_asking_mode_enabled"`

          Whether members can let Claude act without asking for approval in Cowork. In unified Chat and Cowork, this setting applies to scheduled tasks and the built-in browser. Admin setting: "Allow 'Skip all approvals' mode".

        - `"cowork_auto_mode_enabled"`

          Whether members can let Claude approve its own actions after a safety check. This setting applies to Cowork and to unified Chat and Cowork. Admin setting: "Allow Auto mode".

        - `"cowork_enabled"`

          Whether members can use Cowork as a separate product. For unified Chat and Cowork, see `chat_cowork_unified_enabled`. Admin setting: "Enable for your organization", for Cowork.

        - `"cowork_live_artifacts_enabled"`

          Whether members can use and share Live Artifacts, which are pages that Cowork saves on a member's computer. Admin setting: "Live Artifacts in Cowork".

        - `"cowork_mcp_always_allow_enabled"`

          Whether members can choose "Always allow" for connector tools that can make changes. This setting applies to Cowork, cloud sessions, and unified Chat and Cowork. Even when false, scheduled tasks can run these tools without approval. Admin setting: "Allow 'Always allow' for connector tools".

        - `"cowork_otlp_export_configured"`

          Whether an OpenTelemetry endpoint is set for Cowork monitoring.

        - `"desktop_extension_allowlist_enabled"`

          Whether members can install only the desktop extensions on the organization's allowlist. Admin setting: "Desktop extension allowlist".

        - `"directory_sync_enabled"`

          Whether directory sync (SCIM) is on.

        - `"discoverability_enabled"`

          Whether people can find the organization by their email domain and either join or ask to join. `discoverable_domains` lists the eligible domains. Admin setting: "Discoverable", in the list of domains.

        - `"efficient_mode_enabled"`

          Whether efficient mode is on for unified Chat and Cowork.

        - `"email_updates_from_anthropic_enabled"`

          Whether the organization allows Anthropic to email its members about new features, tips, and offers. This setting does not apply to Owners and Primary Owners, or to other email, such as account notices and event invitations. The value does not reflect a member's own choice to unsubscribe. Admin setting: "Email updates from Anthropic".

        - `"frontier_data_use_enabled"`

          Whether the frontier services data use setting is on.

        - `"group_skill_sharing_enabled"`

          Whether members can share skills and plugins with groups.

        - `"hipaa_claude_code_cowork_restrictions_enabled"`

          Whether the HIPAA configuration also applies to Claude Code and Cowork in local mode.

        - `"hipaa_compliance_enabled"`

          Whether the organization has the HIPAA configuration. Admin setting: "HIPAA configuration".

        - `"hipaa_full_configuration_enabled"`

          Whether the HIPAA configuration also applies to unified Claude, Claude Code cloud sessions, and other cloud features. The value is false while zero data retention applies to Claude Code. Admin setting: "Unified HIPAA configuration".

        - `"inference_hooks_enabled"`

          Whether Inference hooks are allowed for the organization. To see whether prompts are inspected, check `inference_hooks_configuration`. Admin setting: "Allow for your organization", under "Inference hooks".

        - `"inline_visualizations_enabled"`

          Whether Claude can show interactive charts and diagrams in a conversation. Admin setting: "Inline visualizations".

        - `"invite_link_enabled"`

          Whether people can join with an invite link. Admin setting: "Invite link".

        - `"ip_allowlist_enabled"`

          Whether access is limited to the addresses in `ip_allowlist_ip_ranges`. Admin setting: "IP allowlist".

        - `"join_request_auto_approval_enabled"`

          Whether people can join without an admin's approval when a member invites them or when they find the organization. Admin setting: "New member approval".

        - `"location_metadata_enabled"`

          Whether Claude can use members' approximate location (city or region). Admin setting: "Location metadata".

        - `"managed_mobile_apps_enabled"`

          Whether the organization allows Claude for Intune. True does not mean that the app is set up. Admin setting: "Mobile app restriction".

        - `"member_invites_enabled"`

          Whether members can invite people by email. Admin setting: "Member invites".

        - `"member_usage_dashboard_visible"`

          Whether members can see their own spend by product, model, and skill. Admin setting: "Member analytics".

        - `"member_usage_ring_enabled"`

          Whether members see a ring in the chat and Cowork message box when they're close to their own usage or spend limit. The ring shows how much of that limit they've used. This setting doesn't apply to the mobile apps. Admin setting: "Usage ring in the message box".

        - `"memory_enabled"`

          Whether Claude remembers context from each member's own past chats. This setting does not apply to searching past chats. Admin setting: "Enable memory for your team".

        - `"office_agents_otlp_export_configured"`

          Whether an OpenTelemetry endpoint is set for Office agents monitoring.

        - `"org_wide_skill_sharing_enabled"`

          Whether members can share skills with the whole organization. If the response has `claude_ai_skill_publish_policy`, use that setting instead.

        - `"organization_creation_blocked"`

          Whether people with an email address on a verified domain are blocked from creating organizations, including personal accounts. Admin setting: "Restrict organization creation".

        - `"organization_instructions_configured"`

          Whether the organization has saved instructions for Claude that apply to every member. The response does not include the instructions. Admin setting: "Organization instructions".

        - `"product_feedback_enabled"`

          Whether the organization allows members to share product feedback with Anthropic and receive user research invitations. Even when true, feedback can be blocked for other reasons, such as a customer-managed encryption key. Admin setting: "Product feedback and research" in Claude Team and Enterprise, and "Product feedback" in the Claude Console. To see whether members can rate Claude's responses, check `claude_ai_feedback_collection_enabled`.

        - `"project_sharing_enabled"`

          Whether members can share projects. Admin setting: "Share projects".

        - `"public_mobile_apps_enabled"`

          Whether the organization allows Claude's mobile apps, such as Claude for iOS and Claude for Android. This value does not apply to Claude for Intune. Admin setting: "Mobile app restriction".

        - `"public_projects_enabled"`

          Whether members can share projects with everyone in the organization. Admin setting: "Public projects".

        - `"scim_welcome_email_enabled"`

          Whether members get a welcome email when directory sync adds them. Admin setting: "Send a welcome email to new members".

        - `"security_posture_page_enabled"`

          Whether the Security Center page in organization settings is on.

        - `"skill_sharing_enabled"`

          Whether members can share skills and plugins with specific people.

        - `"skills_enabled"`

          Whether members can use skills in Claude, and whether Claude Code can sync skills and plugins from Claude. When false, Claude Code can still use skills and plugins on a member's computer, and plugins can still work in some organizations.

        - `"skills_over_mcp_enabled"`

          Whether members can use the skills that connectors serve.

        - `"smart_reports_attribution_enabled"`

          Whether Smart Reports can show which member ran a session. Even when false, a name can appear in a report. The value can be true while Smart Reports are off, because it also applies to earlier reports. Admin setting: "Allow attribution to individual org members".

        - `"smart_reports_enabled"`

          Whether Smart Reports are on. These reports show how the organization uses Claude.

        - `"sso_claude_ai_enforced"`

          Whether single sign-on is required for Claude on every verified domain. Admin setting: "Require SSO for Claude".

        - `"sso_console_enforced"`

          Whether single sign-on is required for the Claude Console on every verified domain. Admin setting: "Require SSO for Console".

        - `"sso_enabled"`

          Whether single sign-on (SSO) is on. Admin setting: "Single sign-on (SSO)".

        - `"sso_seat_tier_assignment_enabled"`

          Whether members get their seat tier from their identity provider groups. Admin setting: "Assign seat tiers to IdP groups".

        - `"support_contact_always_include_admins_owners"`

          Whether admins and owners are automatically included among the members who can contact Anthropic's support team. Admin setting: "Always include admins and owners".

        - `"support_contacts_enabled"`

          Whether designated members can contact Anthropic's support team when the AI support agent cannot help. Admin setting: "Message the Anthropic team".

        - `"third_party_interactive_content_enabled"`

          Whether Claude can show maps, images, and other visual content from third-party services. Admin setting: "Interactive content".

        - `"us_only_inference_enabled"`

          Whether inference runs only in the United States. Admin setting: "US-only inference".

        - `"user_skill_creation_enabled"`

          Whether members can upload or create their own skills and plugins in Claude. This setting does not apply to Claude Code skills and plugins stored on a member's computer. Admin setting: "User-created skills".

        - `"voice_mode_enabled"`

          Whether the organization's setting for voice mode is on.

        - `"web_search_enabled"`

          Whether Claude can search the web in chat and Cowork. This setting does not apply to Claude Code. Admin setting: "Web search".

        - `"work_across_apps_enabled"`

          Whether Claude can share context between apps such as Excel and PowerPoint. Admin setting: "Let Claude work across apps".

      - `value: boolean`

    - `Integer object`

      A setting whose enforced value is a whole number; null means no limit
      or value is in force.

      - `type: optional "integer"`

        default: integer

      - `name: "account_session_duration_seconds" or "claude_code_managed_settings_version" or "claude_in_slack_session_retention_days" or "security_posture_comparison_window_days"`

        - `"account_session_duration_seconds"`

          The number of seconds after which members must sign in again. Admin setting: "Shortened session length".

        - `"claude_code_managed_settings_version"`

          The version number of the organization's Claude Code managed settings. The response does not include the managed settings themselves. Admin setting: "Managed settings".

        - `"claude_in_slack_session_retention_days"`

          The number of days without activity after which Claude Tag sessions can be deleted, even while Claude Tag is off. Some sessions are kept longer. The value is null while this setting is off. Admin setting: "Retention policy", for Claude Tag.

        - `"security_posture_comparison_window_days"`

          How many days of changes Security Center is set to show (7 or 30).

      - `value: number or null`

    - `String object`

      A setting whose enforced value is a single string; null means no value
      is configured.

      - `type: optional "string"`

        default: string

      - `name: "claude_code_default_worker_environment_id" or "claude_code_default_worker_pool_id" or "claude_code_review_level" or 4 more`

        - `"claude_code_default_worker_environment_id"`

          The ID of the default environment for Claude Code cloud sessions. Admin setting: "Default environment".

        - `"claude_code_default_worker_pool_id"`

          The ID of the default pool of self-hosted runners for Claude Code cloud sessions. Admin setting: "Default environment".

        - `"claude_code_review_level"`

          The default level for Claude's code reviews (`low`, `medium`, or `high`). It applies to repositories that do not have their own review level.

        - `"claude_data_certified_queries_plugin_id"`

          The ID of the plugin chosen to store the organization's Claude Data certified queries. The ID is returned even when certified queries are turned off or the plugin has been deleted. The value is null if no plugin is chosen or its ID was not recorded.

        - `"claude_in_chrome_default_site_policy"`

          Whether sites are allowed or blocked by default when Claude uses a browser. With `allow`, Claude can use all sites except those in `claude_in_chrome_blocked_sites`. With `block`, Claude can use only the sites in `claude_in_chrome_allowed_sites`. Admin setting: "Default for all sites".

        - `"claude_in_slack_access_mode"`

          Who can use Claude Tag: anyone in a connected workspace, such as Slack (`open`), members who linked their Claude account (`require_linked`), or members whose role allows it (`require_permission`).

        - `"code_execution_domain_allowlist_template"`

          Which domains code execution can reach in chats and Cowork. `custom` allows the domains in `code_execution_domain_allowlist`. `package_managers` allows those domains and package managers. `full_egress` allows all domains. The value is null while network access is off. Admin setting: "Domain allowlist".

      - `value: string or null`

    - `StringList object`

      A setting whose enforced value is a list of strings.

      - `type: optional "string_list"`

        default: string_list

      - `name: "allowed_invite_domains" or "claude_in_chrome_allowed_sites" or "claude_in_chrome_blocked_sites" or 5 more`

        - `"allowed_invite_domains"`

          The email domains allowed for invitations. Some Claude Console organizations can also invite people from other domains. Admin setting in Claude Team and Enterprise: "Allowed email domains".

        - `"claude_in_chrome_allowed_sites"`

          The sites that Claude's browsers can use while `claude_in_chrome_default_site_policy` is `block`. Admin setting: "Allowed sites".

        - `"claude_in_chrome_blocked_sites"`

          The sites that Claude's browsers cannot use. `claude_in_chrome_default_site_policy` can block other sites too. Admin setting: "Blocked sites".

        - `"code_execution_domain_allowlist"`

          The domains that admins added to the allowlist for code execution in chats and Cowork. This list is empty while network access is off. Admin setting: "Additional allowed domains".

        - `"disabled_admin_request_types"`

          The kinds of request that members cannot send to their admins, such as `enable_connector`.

        - `"discoverable_domains"`

          The email domains whose users can find the organization. These users can join or ask to join. Admin setting: "Discoverable", in the list of domains.

        - `"ip_allowlist_ip_ranges"`

          The IP addresses and ranges that can access the organization. Empty while the allowlist is off. Admin setting: "IP allowlist".

        - `"support_contact_designated_groups"`

          The IDs of the groups whose members can contact Anthropic's support team. Admin setting: "Message the Anthropic team".

      - `value: array of string`

    - `ProvisioningMode object`

      How organization members are provisioned, resolved to the enforced mode.

      A configured mode is reported only while the mechanism that enforces it is
      active: just-in-time modes require single sign-on to be enabled, and SCIM
      modes require directory sync to be enabled. Otherwise `login_only` is
      reported, regardless of any stored configuration.

      - `type: optional "provisioning_mode"`

        default: provisioning_mode

      - `value: "jit_advanced" or "jit_permissive" or "login_only" or 2 more`

        How organization members are provisioned under SSO.

        - `"jit_advanced"`

        - `"jit_permissive"`

        - `"login_only"`

        - `"scim_advanced"`

        - `"scim_permissive"`

      - `name: optional "sso_provisioning_mode"`

        default: sso_provisioning_mode

    - `SkillPublishPolicy object`

      What happens when a member publishes a skill or plugin to the organization:
      `open` publishes it without review, `review` holds it for an administrator's
      approval, and `off` refuses it. A member's role can limit this further. Admin
      setting: "Publishing".

      - `type: optional "skill_publish_policy"`

        default: skill_publish_policy

      - `value: "off" or "open" or "review"`

        - `"off"`

        - `"open"`

        - `"review"`

      - `name: optional "claude_ai_skill_publish_policy"`

        default: claude_ai_skill_publish_policy

    - `CoworkOtlpContentCapture object`

      The kinds of content that Cowork's OpenTelemetry export may include. An empty
      list means none. Null means the organization has not saved a list, so each device's
      own configuration decides, or Cowork's default where a device has none.
      `assistantResponses` is always listed when `userPrompts` is.

      - `type: optional "cowork_otlp_content_capture"`

        default: cowork_otlp_content_capture

      - `value: array of "assistantResponses" or "rawApiBodies" or "toolContent" or 2 more or null`

        - `"assistantResponses"`

        - `"rawApiBodies"`

        - `"toolContent"`

        - `"toolDetails"`

        - `"userPrompts"`

      - `name: optional "cowork_otlp_content_capture"`

        default: cowork_otlp_content_capture

    - `DataRetention object`

      The data retention periods in force, keyed by the type of data they
      apply to.

      A key of `all` covers every data type and is exclusive: when present it
      is the only key. A missing key means no organization-level
      administrator-configured retention period is in force for that data type;
      Anthropic's service defaults may still apply.

      - `type: optional "data_retention"`

        default: data_retention

      - `value: map[Fixed or Indefinite]`

        - `Fixed object`

          A fixed retention window measured from each item's last activity.

          - `type: optional "fixed"`

            default: fixed

          - `duration: number`

          - `timescale: "day" or "month"`

            - `"day"`

            - `"month"`

        - `Indefinite object`

          An indefinite retention period: data is kept with no time limit.

          - `type: optional "indefinite"`

            default: indefinite

      - `name: optional "data_retention_periods"`

        default: data_retention_periods

    - `InferenceHooksConfiguration object`

      The organization's Inference hooks configuration. Present only while
      `inference_hooks_enabled` is true and an endpoint has been saved. When it is
      absent, no prompt is inspected.

      - `type: optional "inference_hooks_configuration"`

        default: inference_hooks_configuration

      - `value: object`

        How Inference hooks inspect the organization's prompts. Roles excluded from
        inspection are not reflected here. The endpoint address, request headers,
        signing secret and blocked prompt message are never included.

        - `circuit_breaker_tripped: boolean`

          Whether repeated endpoint failures have paused calls to the endpoint. While true, each prompt that would be inspected is handled as one that got no verdict.

        - `deny_message_enabled: boolean`

          Whether the blocked prompt message is turned on. When on, the administrator's message, or a default when none is configured, is added to the error shown for a denied request.

        - `enabled: boolean`

          Whether the organization's endpoint is asked for verdicts. Prompts are inspected only while `validate_prompts` is also true. False while the circuit breaker is tripped.

        - `fail_mode: "fail_closed" or "fail_open"`

          Whether a request that gets no verdict is allowed (`fail_open`) or blocked (`fail_closed`).

          - `"fail_closed"`

          - `"fail_open"`

        - `prompt_verdict_timeout_ms: number`

          The longest wait for a verdict on a prompt, in milliseconds.

        - `rbac_inclusion_enabled: boolean`

          Whether only members of selected custom roles are inspected. While true, requests not tied to a member, such as those made with an API key, are not inspected.

        - `rollout_percentage: number`

          The percentage of requests that are inspected, from 0 to 100.

        - `shadow_mode: boolean`

          Whether verdicts are only recorded. While true, requests are never blocked, whatever `fail_mode` says.

        - `validate_prompts: boolean`

          Whether prompts are inspected while `enabled` is true.

        - `validate_tool_calls: boolean`

          Whether the tool calls of an inspected request also wait for a verdict before they run. False while `validate_prompts` is false.

      - `name: optional "inference_hooks_configuration"`

        default: inference_hooks_configuration

    - `PurviewBlockedSensitivityLabels object`

      The organization's own list of blocked Microsoft Purview sensitivity labels.
      Labels blocked for the same tenant in another way, such as by another organization,
      are not included. Where label blocking is not available, listed labels may not be
      blocked.

      - `type: optional "purview_blocked_sensitivity_labels"`

        default: purview_blocked_sensitivity_labels

      - `value: array of object`

        - `entra_tenant_id: string`

          The ID of the Microsoft Entra tenant that the label belongs to.

        - `label_id: string`

          The label's ID in Microsoft Purview.

      - `name: optional "purview_blocked_sensitivity_labels"`

        default: purview_blocked_sensitivity_labels

    - `VerifiedDomains object`

      The domains verified for the organization's parent organization. The
      same for every organization under that parent, and returned only to API
      keys that are not restricted to a single organization.

      - `type: optional "verified_domains"`

        default: verified_domains

      - `value: array of object`

        - `domain: string`

          The verified domain name.

        - `idp_connection_ids: array of string`

          IDs of the IdP connections this domain routes single sign-on to, in the order they were added to the domain. Each matches an `id` in the identity_providers setting, and can be used only while its single sign-on is enabled. Empty if the domain routes to none.

        - `sso_claude_ai_enforced: boolean`

          Whether single sign-on is required to sign in to Claude.ai with an email address on this domain.

        - `sso_console_enforced: boolean`

          Whether single sign-on is required to sign in to the Claude Console with an email address on this domain.

      - `name: optional "verified_domains"`

        default: verified_domains

    - `IdentityProviders object`

      The IdP connections of the organization's parent organization, oldest
      first. The same for every organization under that parent, and returned
      only to API keys that are not restricted to a single organization.

      - `type: optional "identity_providers"`

        default: identity_providers

      - `value: array of object`

        - `id: string`

          Unique identifier for the IdP connection.

        - `directory_sync_enabled: boolean`

          Whether directory sync through this IdP connection is enabled.

        - `shown_at_sign_in: boolean`

          Whether the sign-in page lists this IdP connection while its single sign-on is enabled. When false, people can still sign in by starting from the identity provider.

        - `sso_enabled: boolean`

          Whether single sign-on through this IdP connection is enabled.

        - `sso_restricted_to_scim_directory_members: boolean`

          Whether sign-in with this IdP connection is limited to the people its SCIM directory lists as active, apart from primary owners and parent organization owners.

      - `name: optional "identity_providers"`

        default: identity_providers

    - `DefaultModel object`

      The organization-wide default model. A custom role's own default replaces it for
      that role's members, and efficient mode or the model router replaces it in unified
      Chat and Cowork. Even when the default is enforced, the model and effort level that
      a member starts with can also depend on the product and on other settings. Omitted
      when there is no single organization-wide default or it is not a publicly available
      model.

      - `type: optional "default_model"`

        default: default_model

      - `value: object`

        The model and effort level that new conversations start with.

        - `api_name: string or null`

          The default model, or null when the organization uses the model Anthropic recommends.

        - `effort_level: "high" or "low" or "max" or 2 more or null`

          The effort level set for the default model, or null when the model's own default applies.

          - `"high"`

          - `"low"`

          - `"max"`

          - `"medium"`

          - `"xhigh"`

        - `effort_level_enforced: boolean`

          Whether `effort_level` applies to new conversations that use the default model, even if the member previously chose a different level.

        - `enforced: boolean`

          Whether the default model applies to new conversations even for members who chose another model before.

      - `name: optional "default_model"`

        default: default_model

    - `ModelAccess object`

      The organization-wide access setting for each model that is publicly available
      without separate approval. What a member can use also depends on their custom
      roles, on offers the organization redeemed, and on efficient mode and the model
      router in unified Chat and Cowork. Members who have the model router turned on can
      use some models in Chat and Cowork at any effort level, even if this setting turns
      those models off or limits their effort. Other products and features can have
      similar exceptions.

      - `type: optional "model_access"`

        default: model_access

      - `value: array of object`

        - `api_name: string`

          The model.

        - `enabled: boolean`

          Whether the model is turned on for the organization.

        - `max_effort_level: "high" or "low" or "max" or 2 more or null`

          The organization-wide limit on the effort level for the model, or null when none is set.

          - `"high"`

          - `"low"`

          - `"max"`

          - `"medium"`

          - `"xhigh"`

      - `name: optional "model_access"`

        default: model_access