---
title: User Preferences
url: https://platform.claude.com/docs/en/api/compliance/organizations/user_preferences
---

# User Preferences

## List organization members' personal preferences

**GET** `/v1/compliance/organizations/{org_uuid}/user_preferences`

This endpoint is in beta.

List the personal preferences of an organization's current members.

Returns each member's "Instructions for Claude" and Cowork "Global
instructions" text. Both are account-level settings: the same text is
returned under every Enterprise organization the member belongs to.
Any other organization, such as a Console organization or one on the
Team plan, returns a 404. Members are
listed in the order they joined the organization, oldest first; use
`limit` and `page` to paginate. A page may hold fewer than `limit`
rows, or none at all, without being the last page: the server bounds
the work it does per request. Follow `next_page` until it is `null`.

Both values are withheld for a member whose personal account was subject
to a domain claim and who chose to start fresh or did not respond to the
claim by its deadline. This includes text they saved later. The member is
treated as having set neither value. The same applies to a member who
started moving their account's data into an organization before
September 1, 2026 (UTC), even if the move didn't finish.

### Path parameters

- `org_uuid: string`

  The organization's UUID

### Query parameters

- `include_unset: optional boolean`

  When true, list every current member, with `null` for each value they have not set. By default only members with at least one value set are listed.

  default: false

- `limit: optional number`

  Maximum results (default: 20, max: 100)

  default: 20, minimum: 1, maximum: 100

- `page: optional string`

  Opaque pagination token from a previous response's `next_page` field. Pass this to retrieve the next page of results. Clients should treat this value as an opaque string and not attempt to parse or interpret its contents, as the format may change without notice.

- `"user_ids[]": optional array of string`

  Restrict the list to these users (max 10 per request). An entry that does not name a current member of the organization matches nothing. Omit to list every eligible member. Enumerate IDs via `GET /v1/compliance/organizations/{org_uuid}/users`.

  maxItems: 10

### Headers

- `"anthropic-version": string`

  The version of the Claude API to use. Send an available version on every request. A request that sends any other value, including an empty one, returns a 400 error. This endpoint treats a request that omits this header as version `2023-06-01`; some other Compliance API endpoints return a 400 error instead.

  See [API versions](https://platform.claude.com/docs/en/api/versioning?sdk=http) for the available versions.

- `"x-api-key": optional string`

### Returns

- `data: array of object`

  Current organization members in the order they joined the organization, oldest first. By default only members with at least one value set are listed; with `include_unset=true` every member is.

  - `conversation_preferences: string or null`

    The member's "Instructions for Claude" text from their personal settings, with leading and trailing whitespace removed. This field is `null` if the member hasn't set the text or has cleared it. The field is also `null` if the API withholds the text after a domain claim or an account move.

  - `cowork_global_instructions: string or null`

    The member's "Global instructions" text for Cowork, Claude's desktop agent, with leading and trailing whitespace removed. This field is `null` if the member hasn't set the text or has cleared it. The field is also `null` if the API withholds the text after a domain claim or an account move.

  - `user: object`

    The organization member.

    - `id: string`

      User identifier

    - `email_address: string`

      User's current email address

- `has_more: boolean`

  Whether there is a further page to request. A page can hold fewer records than `limit`, or none, and still have more: the server bounds the work it does per request.

- `next_page: string or null`

  Token to retrieve the next page. Use this as the 'page' parameter in your next request; `null` on the last page.

### Example

```bash
curl https://api.anthropic.com/v1/compliance/organizations/$ORG_UUID/user_preferences \
    -H 'anthropic-version: 2026-10-21' \
    -H "Authorization: Bearer $ANTHROPIC_COMPLIANCE_API_KEY"
```

#### Response (200)

```json
{
  "data": [
    {
      "conversation_preferences": "Always answer in British English.",
      "cowork_global_instructions": "Prefer short status updates.",
      "user": {
        "id": "user_01WxYzAbCdEfGhJkMnPqRsTu",
        "email_address": "jane.doe@example.com"
      }
    }
  ],
  "has_more": true,
  "next_page": "cGFnZV90b2tlbl9leGFtcGxlXzE3MzQ1Njc4OTA="
}
```

## Domain types

### User Preference List Response

- `UserPreferenceListResponse object`

  The personal preferences a member of the organization has written in their settings.

  - `conversation_preferences: string or null`

    The member's "Instructions for Claude" text from their personal settings, with leading and trailing whitespace removed. This field is `null` if the member hasn't set the text or has cleared it. The field is also `null` if the API withholds the text after a domain claim or an account move.

  - `cowork_global_instructions: string or null`

    The member's "Global instructions" text for Cowork, Claude's desktop agent, with leading and trailing whitespace removed. This field is `null` if the member hasn't set the text or has cleared it. The field is also `null` if the API withholds the text after a domain claim or an account move.

  - `user: object`

    The organization member.

    - `id: string`

      User identifier

    - `email_address: string`

      User's current email address