---
title: Users
url: https://platform.claude.com/docs/en/api/compliance/organizations/users
---

# Users

## List organization users

**GET** `/v1/compliance/organizations/{org_uuid}/users`

List current user members of an organization.

### Path parameters

- `org_uuid: string`

  The organization UUID

### Query parameters

- `limit: optional number`

  Maximum results (default: 500, max: 1000)

  default: 500, minimum: 1, maximum: 1000

- `page: optional string`

  Opaque pagination token from a previous response's `next_page` field. Pass this to retrieve the next page of results. Clients should treat this value as an opaque string and not attempt to parse or interpret its contents, as the format may change without notice.

### Headers

- `"anthropic-version": string`

  The version of the Claude API to use. Send an available version on every request. A request that sends any other value, including an empty one, returns a 400 error. This endpoint treats a request that omits this header as version `2023-06-01`; some other Compliance API endpoints return a 400 error instead.

  See [API versions](https://platform.claude.com/docs/en/api/versioning?sdk=http) for the available versions.

- `"x-api-key": optional string`

### Returns

- `data: array of object`

  List of current organization members sorted by organization join date ascending

  - `id: string`

    User identifier (tagged ID)

  - `created_at: string`

    User account creation timestamp

    format: date-time

  - `email: string`

    User's current email address

  - `full_name: string`

    User's current full name

  - `organization_role: "admin" or "billing" or "claude_code_user" or 8 more`

    User's built-in role within the organization. This is distinct from any custom RBAC roles that may also be assigned.

    - `"admin"`

    - `"billing"`

    - `"claude_code_user"`

    - `"developer"`

    - `"managed"`

    - `"membership_admin"`

    - `"owner"`

    - `"parent_org_admin"`

    - `"parent_org_owner"`

    - `"primary_owner"`

    - `"user"`

- `has_more: boolean`

  Whether more records exist beyond the current result set

- `next_page: string or null`

  Token to retrieve the next page. Use this as the 'page' parameter in your next request

### Example

```bash
curl https://api.anthropic.com/v1/compliance/organizations/$ORG_UUID/users \
    -H 'anthropic-version: 2026-10-21' \
    -H "Authorization: Bearer $ANTHROPIC_COMPLIANCE_API_KEY"
```

#### Response (200)

```json
{
  "data": [
    {
      "id": "user_01WxYzAbCdEfGhJkMnPqRsTu",
      "created_at": "2025-03-12T18:22:41.123456Z",
      "email": "jane.doe@example.com",
      "full_name": "Jane Doe",
      "organization_role": "admin"
    }
  ],
  "has_more": true,
  "next_page": "cGFnZV90b2tlbl9leGFtcGxlXzE3MzQ1Njc4OTA="
}
```

## Domain types

### User List Response

- `UserListResponse object`

  User member information for compliance responses.

  - `id: string`

    User identifier (tagged ID)

  - `created_at: string`

    User account creation timestamp

    format: date-time

  - `email: string`

    User's current email address

  - `full_name: string`

    User's current full name

  - `organization_role: "admin" or "billing" or "claude_code_user" or 8 more`

    User's built-in role within the organization. This is distinct from any custom RBAC roles that may also be assigned.

    - `"admin"`

    - `"billing"`

    - `"claude_code_user"`

    - `"developer"`

    - `"managed"`

    - `"membership_admin"`

    - `"owner"`

    - `"parent_org_admin"`

    - `"parent_org_owner"`

    - `"primary_owner"`

    - `"user"`